Case study | Claude Platform

Adalat AI makes India’s court system accessible to millions with Claude

Industry:
Beneficial Deployments
Company size:
Small
Product:
Claude Platform
Location:
India

50–200% productivity gains

across engineering teams with Claude Code

National WhatsApp helpline launched,

providing multilingual legal information to a country of 1 billion people

Nonprofits
Nonprofits

Turn limited resources into lasting impact. Generate grant proposals, track program outcomes, and free your team to focus on serving your community.

Read more
Claude Code
Claude Code

Anthropic's agentic coding tool. Claude Code understands your codebase, edits files, runs commands, and helps you ship faster.

Read more

Adalat AI is a legal-tech nonprofit building justice technology for courts across India and the Global South, supporting judges and court staff with real-time multilingual speech-to-text and AI-powered translation with Adalat’s models. With Claude, Adalat AI accelerated its engineering capacity and launched India’s first AI-powered national case information helpline on WhatsApp—giving ordinary families the ability to understand their own court cases, in their own language, for the first time.

With Claude, Adalat AI accomplished:

  • 50–200% productivity gains across engineering teams with Claude Code
  • Production-ready products deployed to real users in under 30 days, built by a single engineer using Claude Code
  • Claude API intelligence layer implemented in 2 days; first working prototype in 1 week
  • Bug resolution dropped from half-day investigations to under two hours
  • National WhatsApp helpline provides multilingual legal information across the country

The challenge: A justice system overwhelmed by delay

India has more than 50 million pending court cases. The average case takes more than 12 years to resolve. At the current pace, clearing the backlog could take centuries.

“India’s court backlog isn’t an abstract statistic, it shapes everyday life for millions of families,” said Adalat AI co-founder and CEO Utkarsh Saxena. “With over 50 million pending cases and average resolution times exceeding 12 years, justice often arrives too late to matter.”

The consequences are personal: people awaiting trial spending years in jail without conviction, farmers unable to reclaim seized land, and workers waiting for unpaid wages. With 76% of India’s prison population consisting of people awaiting trial, the burden falls hardest on the poor and marginalized. India has roughly 20 judges per million people, compared to 150–200 in developed countries. “Even saving 30 minutes a day per judge, multiplied across 4,000+ courtrooms, is equivalent to adding hundreds of judges to the system without hiring a single one,” said Saxena.

Beyond the courtrooms, litigants face a deep information access crisis. Most court portals have non-intuitive navigation, multiple CAPTCHAs, and content overwhelmingly in English—effectively unusable for low-income or non-English-speaking communities. Families often have no idea what is happening in their own cases.

Choosing Claude for privacy standards

Adalat AI evaluated multiple models before selecting Claude Sonnet 4.5 and Haiku 4.5. “Claude consistently produced summaries that were both faithful to the source and genuinely readable for non-lawyers,” said Arghya Bhattacharya, Co-founder and CTO. “Other models either oversimplified, losing critical nuance, or reproduced the complexity without making it accessible.” Claude’s disciplined reasoning—staying within the document without speculating or providing legal advice—was noticeably stronger than alternatives.

“In our world, institutional trust compounds slowly and collapses quickly,” Bhattacharya said. “We chose Claude in part because Anthropic’s approach to data handling and privacy aligned with the trust standards we need to maintain with our government and judicial partners.”

The solution: Claude Code for engineering speed, Claude’s API for accessible justice

Adalat AI turned to Claude on two fronts: Claude Code to accelerate internal engineering, and the Claude API to power a national WhatsApp helpline that puts court case information directly into litigants’ hands.

A national helpline on WhatsApp. The WhatsApp chatbot, built on the Claude API, is India’s first AI-powered national case information helpline. Anyone in the country can search for their court case, check its status, review case history, see the next hearing date, and download orders—through a platform more than 500 million people in India already use daily.

Claude’s critical role is summarization and translation. Court orders are often lengthy, written in formal English legal jargon, and impenetrable to non-lawyers. A perfectly accurate English summary doesn’t help a Kannada-speaking farmer. Claude summarizes documents into clear, actionable takeaways and translates them into the user’s chosen language—currently English, Hindi, Kannada, and Malayalam.

“When you take a 15-page court order written in English legal jargon, and Claude summarizes it into three clear paragraphs in Kannada or Hindi explaining what was decided, what the litigant needs to do, and when their next hearing is, you’re transforming court records from inaccessible legal artifacts into actionable information,” Saxena said. “For the first time, a litigant can understand their own case without depending entirely on their lawyer or a paid intermediary.”

Accelerating engineering with Claude Code. The core engineering team uses Claude Code for architecture validation, feature development, rapid bug resolution, and an additional layer of code review. Adalat’s Zero-to-One Initiatives team—a rapid prototyping arm—staffs each initiative with a single engineer, with Claude Code as their force multiplier. The team runs 3 to 4 parallel initiatives simultaneously, each delivering fully functional products within 30 days.

“Not mockups or wireframes, actual working products that we put in front of court users to get real feedback,” Bhattacharya said. “This means we skip the intermediate step of showing designs. Our users can play around with a living product and give us concrete, grounded feedback.”

The results: Faster engineering, accessible justice at national scale

With Claude Code, Adalat AI’s engineering teams are seeing between 50 and 200% productivity gains. “For a philanthropy-funded nonprofit, that’s an extraordinary multiplier on donor dollars,” Bhattacharya said.

The rapid prototyping team, which is shipping multiple new product lines simultaneously, is seeing gains of up to 200%, moving at the pace of a team three times its size. The core platform and engineering teams, which maintain and actively develop the product running in 20% of all courts in India every day, are seeing around 50% gains, consistently delivering output equivalent to a team 50% larger.

“Claude Code has been an absolute revolution internally,” says Bhattacharya. “As a nonprofit you’re constrained in how many engineers you can hire, and the fact that you can boost productivity per engineer versus hiring more engineers is a huge resource optimization.”

Combined with test-driven development practices, the result is a more robust codebase with fewer issues reaching production. Bug resolution dropped from half-day investigations to under two hours. The Claude API integration for the chatbot was implemented in 2 days, with the first working prototype operational within 1 week.

“The biggest implementation challenge wasn’t actually Claude,” Bhattacharya said. “It was the surrounding infrastructure: integrating with India’s fragmented court data systems, handling the WhatsApp Business API, managing multilingual flows, and building the case identification layer that sits upstream of the LLM. Claude was the part that ‘just worked.’”

Early user feedback has been strong. “They’re very surprised that this is accessible on WhatsApp,” said Saxena. “The idea that they can chat on WhatsApp and get the actual document and then also get it translated and summarized has been transformative.”

Looking ahead, Adalat AI plans to expand language support to 10 or more Indian languages and deepen integrations with state court systems. The team is already in conversations about expansion to Ghana, Kenya, and Zambia. “If the chatbot proves itself in India, the model is replicable across the Global South,” Saxena said. “The Anthropic partnership could scale with us into common-law jurisdictions serving over two billion people.”

‍

“For a philanthropy-funded nonprofit, that’s an extraordinary multiplier on donor dollars.”
Arghya BhattacharyaCo-founder and CTO