Case study | Claude

Advantage Solutions gives frontline managers 70,000 hours back with Claude

Industry:
Retail Services
Company size:
Large
Partner:
Tenex
Location:
North America

70,000+ labor hours redirected per year

from manual compliance checks to teammate training and floor presence

Scaled from 150 to thousands of users,

from executive-led pilot to enterprise rollout

If you’ve ever taken a free sample at a grocery store, an Advantage Solutions teammate probably handed it to you. Advantage is a provider of retail solutions for consumer packaged goods (CPG) brands and retailers across North America, serving as a link between 4,000 CPG manufacturers and the retailers where their products are sold. Its 60,000 frontline teammates demo products and restock shelves overnight across more than 90% of US zip codes. After an enterprise AI diagnostic in Q1 2026, Advantage began deploying Claude Enterprise across workforce operations, finance, and corporate communications to redirect manual hours toward training and customer-facing work.

With Claude, Advantage Solutions:

  • Is on track to redirect an estimated 70,000+ labor hours a year from manual event manager compliance checks to teammate training and floor presence
  • Validated Claude through a 150-person executive-led pilot before scaling to thousands of users across the company
  • Compressed a recurring weekly 10-hour finance forecast validation workflow to under 30 minutes
  • Built a dynamic store-routing model in Claude Code now used in live client pitches
  • Activated 50+ business unit champions building Claude solutions across finance, retail merchandising, and other functions
  • Trained 150+ senior executives and leaders on Claude, including the CEO, with governance running through a CEO-sponsored steering committee
  • Surfaced 100+ AI use cases organically across the business, up from 50 at the time of the diagnostic

The challenge

Turning scattered AI pilots into operational scale

Going into 2026, Advantage had AI experiments running in pockets across the company without a central owner. One demo business unit had automated 90% of its scheduling for thousands of daily shifts, but most teams were still experimenting independently.

The cost was diffuse. Advantage manages roughly 70 million labor hours a year across frontline operations like in-store product demonstrations, retail merchandising routes, and overnight shelf restocking. Tasks that take 20 or 30 minutes per event manager per shift, multiplied across thousands of locations, add up to hours that could be going to training, retention, and customer-facing work instead.

In early 2026, Advantage commissioned an enterprise AI diagnostic with Tenex, an AI transformation firm. The diagnostic surfaced more than 50 active AI use cases at varying levels of maturity and made clear that Advantage needed governance, fluency, and a clearer set of priorities.

“We needed a central force that was actually thinking about where we were spending time and resources, in order to deploy that in the organization,” said Bethany Miles, Chief AI Officer. “We want to get rid of some of the truly redundant manual tasks, and think about how we upskill our teammates to spend more time on training and being out on the store floor.”

Claude Enterprise
Claude Enterprise

Put Claude to work across your organization. Help everyone think deeper, do more, and build securely.

Read more

The solution

Choosing Claude, starting at the top

Working with Tenex, Advantage chose Claude as one of the platforms to build around. “Our team worked closely with Advantage to explore single-player and multi-player AI opportunities,” said Arman Hezarkhani, Managing Partner at Tenex. “With their scale and reach, Advantage needed a platform with enterprise-grade power and reliability. Claude was one of the leading models we could stand up quickly at their scale.”

Advantage made two organizing decisions. The first was governance: the company stood up an AI office reporting into a CEO-sponsored group of C-suite executives that meets regularly to review the portfolio. The second was sequencing. “We needed to meet people where they were in their AI learning journey. We chose to invest in AI fluency starting from the top of the organization,” Miles said. The executive leadership team would go through Claude training before anyone else.

“Every major shift in this industry has separated the companies that moved with intention from the ones that waited to see what happened. We chose to move with intention,” said Dave Peacock, CEO of Advantage Solutions. “We chose to start at the top, because you can’t ask an organization to transform if its leaders haven’t done the work themselves.”

Peacock is equally direct about what AI is for. “The way I think about AI is simple: it’s an enabler,” he said. “It enables our teammates to do more meaningful work, our leaders to make faster and better decisions, and increasingly, it’s going to enable us to show up for our customers in ways that truly set Advantage apart.”

After the executive team finished, the company ran a three-hour Claude session for the next layer of senior leaders. From there, a growing network of business unit champions began emerging across the pilot, building Claude solutions for their own functions. The pilot itself launched with 150 people. Tenex helped design the curriculum: a 101 orientation on chat, a 201 module on Claude Cowork for multi-source workflows, and a 301 module on Claude Code.

Inside the pilot, super-users emerged quickly. One member of the retail merchandising team built a store-routing model in Claude Code that is now starting to appear in client pitches. It’s also actively being piloted to engage current clients and sharpen their retail execution strategy. Advantage is turning the prototype into a deployable solution.

A finance super-user, Ash Gupta, Director of Financial Planning and Analysis at Advantage, was spending about 10 hours every forecast cycle on slides, commentary, and validation. He automated the assembly work in Claude, compressing it to under 30 minutes. “Claude took all of that off our plate,” said Gupta. “Now we’re doing what finance is supposed to do: finding the insight and driving the decision. That’s a meaningful shift for a team supporting a business of this size.”

The biggest workforce operations build is in event management. Each shift, an event manager overseeing in-store product demos checks off supply availability and compliance items with highlighters and paper, a 20-to-30-minute task. Advantage is building a tool, in part using Claude Code, that lets the manager take a photo of the cart setup and get a verified compliance check in minutes. Across the network, the company projects the automation will reclaim over 70,000 labor hours a year. “It means they could be on the floor more with our teammates, helping other teammates get training,” Miles added. “It’s giving us more meaningful work.”

Cowork
Cowork

Give Claude access to your local files and let it complete tasks autonomously. Agentic capabilities for non-technical knowledge work.

Read more
“Claude took all of that off our plate. Now we’re doing what finance is supposed to do: finding the insight and driving the decision.”
Ash Gupta, Director of Financial Planning and Analysis, Advantage Solutions

The outcome

70,000 hours back, and a path to enterprise scale

The event manager compliance tool is on track to redirect over 70,000 labor hours a year from manual checks toward training and floor presence across the network. The retail merchandising routing model that started as one super-user’s weekend project is now in client pitches. The finance forecast validation automation has compressed a 10-hour-per-week workload to under 30 minutes.

“Seventy thousand hours is not an abstraction,” said George Johnson, Chief Operating Officer of Workforce Operations and Demonstration Services at Advantage. “That’s real people, real shifts, and real time that was going to paperwork and is now going back to our teammates. Those teammates are now training faster, staying longer, and being present on the floor. That’s not an efficiency story. That’s a people story. That’s what this is all about.”

A related workforce operations push targets time to first shift for new hires. “There’s a gap between saying yes to Advantage and starting your first shift, and we want to close it,” Miles said. “The sooner someone’s trained and on the floor, the better it is for them, and the better we show up for our clients.” Claude Code is being used alongside Tenex to redesign communication channels with new hires and compress that timeline.

Claude Cowork has also become part of how the company communicates, including the company’s first-ever shareholder letter this spring, which Peacock closed with a public AI diligence statement on Claude’s role in refining it. Miles is applying the same pattern in the CEO office building out Claude Cowork as a working assistant that takes on day-to-day execution so she and Peacock can spend more time on higher-order work. “For anything that’s pulling files, synthesizing, or creating workflows, that’s where I use Claude Cowork,” Miles said.

Looking ahead

Advantage is now scaling Claude Enterprise from the 150-person pilot to thousands of users across the company. The rollout has expanded through marketing, communications, and other functions, and will continue through the end of 2026. Workforce operations remains the largest area of focus, and Advantage intends to apply Claude to operational opportunities across the business.

The company is also looking beyond internal productivity. “We see a lot of potential here,” Miles said. “It’s really opened the eyes of our leadership team, who have been really impressed with what Claude and Anthropic can do.”

Claude Code

Anthropic's agentic coding tool. Claude Code understands your codebase, edits files, runs commands, and helps you ship faster.

Read more
“70,000 hours is not an abstraction. That’s real people, real shifts, and real time that was going to paperwork and is now going back to our teammates.”
George Johnson Chief Operating Officer of Workforce Operations and Demonstration Services, Advantage Solutions