Case study | Claude Platform

AES accelerates renewable energy adoption with Claude on Google Cloud

Industry:
Software
Company size:
Large
Product:
Claude Platform
Partner:
Google
Location:
North America

96% faster

audit results generation

10-20% increase

in audit accuracy

AES, a global energy company, uses Claude on Google Cloud to automate safety audits and accelerate their mission of transforming the future of energy. By leveraging Claude’s advanced natural language processing capabilities via Google Cloud, AES has:

  • Increased audit accuracy by 10-20%
  • Generated audit results 96% faster
  • Reduced audit costs by 99%

The challenge of scaling renewable energy asset management

As AES transitioned to renewable energy, their success created a new challenge: how to efficiently manage and maintain a vastly more complex network of power-generating assets. Dr. Sean Otto, Senior Director of Data Science and Analytics at AES, explained the scale of this challenge, saying, “With traditional power plants, you might have one large turbine generating a gigawatt of power. But with wind energy, each turbine only generates 1.5 megawatts, so you need 75 to match that output. Instead of maintaining one piece of equipment, we’re now managing 75 separate assets.”

This exponential growth in assets required a complete reimagining of AES’ safety and maintenance processes. The company conducts about 1,550 internal safety audits annually, typically performed by employees whose primary roles are not auditing. These audits, which could take up to two weeks to complete, were becoming an unsustainable drain on time and resources. AES needed an innovative solution that could dramatically reduce the effort required for audits while maintaining or improving their accuracy.

Why AES chose Claude on Google Cloud

For AES, Claude’s capabilities and Google Cloud’s robust infrastructure were key to scaling their safety audit solution securely and efficiently. Security was paramount. Running Claude on Google Cloud provided the enterprise-grade security AES needed for their sensitive data. As Dr. Marwan Sherri, Data Scientist at AES, noted, “Integrating Google Cloud with Claude made it easier to get approval to start API calls. Because it’s already integrated and all security issues are addressed.”

Another critical factor was performance. Sherri highlighted the importance of speed and accuracy, saying, “Claude is accurate and quick. We need this process to be 100 times faster than a human.” Claude’s ability to follow instructions precisely was essential for AES’ multi-agent framework, and its support for higher API call volumes enabled better synchronization of their agent system.

Integration was seamless since AES was already using Google Cloud. As Sherri explained, “We’re very familiar with Google Cloud. To launch anything through Google Cloud, we need an API call integration so we can integrate the tool inside Google Cloud with the project-based configuration to solve related issues like permission levels or the service account.” This familiarity accelerated development and deployment of their AI-powered safety solution.

How Claude on Google Cloud powers AES’s AI auditor

AES developed an AI-powered auditing system using Claude on Google Cloud to automate their internal safety audit process. The system consists of three layers of AI agents:

  1. Document processing agents that analyze audit documents and create tasks
  2. Task breakdown agents that simplify complex audit tasks
  3. Report generation agents that compile results and produce final audit reports

This multi-agent system powered by Claude on Google Cloud can process hundreds of pages of safety documentation, evaluate compliance, and generate comprehensive audit reports.

By using Google, AES leverages Google Cloud’s infrastructure for seamless deployment and scaling.

Transforming safety and efficiency

AES improved their safety operations by integrating Claude on Google Cloud into their audit processes. Audit reports that took two weeks to complete can now be generated in about an hour. This 99% reduction in audit time allows AES to conduct more frequent and thorough safety checks across their expanding renewable energy assets.

The increased speed hasn’t compromised quality. AES has seen a 10-20% improvement in audit accuracy. Dr. Sherri noted, “These agents can’t make mistakes due to their focus on details.” This accuracy contributes to AES’ core value of safety, ensuring reliable protection for employees and assets.

The cost savings have been equally impressive, with audit expenses reduced by 99%. This reduction allows AES to allocate resources more effectively, potentially enabling greater investment in renewable energy expansion and innovation.

Looking forward to AI’s role in accelerating renewable energy

AES sees generative AI as a transformative force in the energy industry. Otto emphasized, “The power of GenAI is in process improvement.” By using Claude to automate complex processes like safety audits, AES can redirect their focus to innovation and expansion in renewable energy.

Dr. Otto envisions AI driving positive change in a traditionally conservative industry, explaining, “AI is important because it’s driving innovation and pushing people to question traditional ways of doing things. We’re reimagining processes that have been unchanged for decades.” With Claude’s advanced capabilities on Google Cloud, AES aims to streamline operations, manage more renewable assets efficiently, and ultimately accelerate the world’s transition to sustainable energy.