Case Study

Reinventing commercial underwriting

Results

  • 8: AIG business lines using Claude¹

AIG Lexington’s Middle Market Property business, a large and fast-growing area of the company, saw:¹

  • +30%: Quoted submissions
  • -55%: Time-to-quote
  • +40%: Submissions bound

Background

AIG is a leading global insurance organization that helps businesses and individuals in over 200 countries and jurisdictions protect their assets and manage risks. In 2023, AIG recognized that its underwriting process was slowed by the manual effort of taking in and reviewing data from insurance brokers, clients and third parties across many formats. It didn’t have the resources to review every applicable submission, which it believed represented missed opportunities for growth, so it set out to embed AI at the core of its underwriting business.

Impact

AIG collaborated with Anthropic to build workflows in a highly regulated industry. Beginning with the Claude 2.0 model, the company created Underwriting by AIG Assist with the intent to process and analyze data from every submission received in the lines of business where it is deployed. Underwriters used to spend weeks gathering data before starting a risk summary; now they can begin each review with a curated risk summary and full audit trail generated by Claude.

Where deployed, Underwriting by AIG Assist cut submission review time by more than 90% and enabled review of 100% of applicable submissions. In AIG’s Lexington Middle Market Property business, one of the company’s largest businesses in North America, Underwriting by AIG Assist enabled underwriters to review over 30% more submissions and quote them 55% faster as of March 31, 2026.

Over the last year, AIG has expanded Underwriting by AIG Assist to eight lines of business and is continuing to scale it across the company. The company also extended Claude to its claims organization. In early pilots, Claims by AIG Assist cut the time it takes AIG to respond to clients after a claim is filed from days to hours, and reduced coverage reviews from hours to minutes. Additionally, AIG is exploring providing access to Claude Code to its software engineers, deployed through Claude Enterprise together with the governance controls a regulated insurer requires.

Another area of exploration for AIG is enabling teams of purpose-built agents that could amplify what its underwriting teams can do, built and deployed with Anthropic’s help. For example, in one scenario under consideration, an agent takes in submissions and extracts data, another checks risk against underwriting guidelines, a third benchmarks pricing against portfolio targets, and a collaboration agent pulls their work together—with underwriters overseeing every decision.

  1. As of March 31, 2026
“The way we think about AI and the work we do with partners like Anthropic is simple: it has to create value for clients and colleagues. Every workflow we build should help our colleagues work faster, smarter and more consistently, while improving the experience and outcomes for our clients. That means better speed, sharper underwriting, more responsive claims service, faster turnaround times and greater confidence for the people and businesses we serve.”
Eric AndersenPresident & CEO, AIG