Case study | Claude Platform

AirOps doubles team productivity and ships agents in weeks with Claude

Industry:
Software
Company size:
Startup
Location:
North America

2x productivity across the team

Internal consensus from org-wide Claude Enterprise and Claude Code adoption

Prototype to production in weeks

Agent SDK eliminated orchestration overhead, accelerating development velocity

AirOps helps marketing teams at Ramp, Kayak, Chime, Carta, and Rippling understand how their brand shows up in AI search and create content to win more visibility. Claude powers both sides of the platform—generating long-form content that meets a rigorous quality bar, and evaluating it before it ships. AirOps works with customers to measure AI visibility, find high-impact content opportunities, and produce outputs at scale. In the last year, AirOps 5x’d its revenue and doubled internal productivity, with engineering moving from prototype to production in weeks after adopting the Claude Agent SDK.

With Claude, AirOps achieved:

  • 2x productivity across the team, with individual employees reporting 20 to 40 hours saved per week through Claude Enterprise and Claude Code
  • Org-wide adoption of Claude, including Claude Code for building internal tools and apps, shared design system skills, and Claude Enterprise as the daily operating environment across marketing, sales, and engineering
  • Prototype-to-production timelines compressed from months to weeks after adopting the Agent SDK
  • Measurable results for customers using the AirOps platform, including a 3x citation rate increase and 89% time reduction in content creation for Chime, and a 300% content velocity increase for Carta

The challenge

Balancing creativity, accuracy, and performance at scale

Great content needs to reflect a brand’s voice, deliver genuine information gain for readers, and perform well in search to reach its intended audience. Most models struggle to hold all three requirements at once, and often fall short on quality or perform inconsistently as prompts grow more complex.

AirOps scores every piece of content against dozens of checks before it publishes: paragraph structure, source citations, whether the core answer appears in the first 150 words. The platform needed a model that could handle both sides: generating content that met these standards and evaluating content against them before publication.

“There is always a healthy tension in great organic content,” Alex Halliday, AirOps CEO, explained. “It needs to be a balance between brand, performance, and information gain. Most models fail to strike that balance, either struggling with creativity or instruction adherence.”

Building agents with the Claude Agent SDK

The Claude Agent SDK is a collection of tools that helps developers build powerful agents on top of Claude Code.

Read more

The solution

Selecting Claude for voice consistency and coherence

AirOps benchmarks models against an internal quality framework that balances structure, accuracy, information gain, and discoverability. Claude consistently scored highest on the dimensions that matter most for marketing content.

“Opus consistently outperformed on what matters for marketing: natural writing, instruction following, and voice consistency across long-form content,” Halliday said. “The team also found that Claude reliably handled complex requirements without losing coherence. That’s a key factor for content workflows where a single generation step might involve brand voice guidelines, SEO constraints, competitive positioning, and factual grounding simultaneously.”

AirOps also uses Opus and Sonnet models to help design and configure content workflows for customers within their platform.

Building an agent runtime on Claude

Claude runs through AirOps as both the engine powering customer agents and as the tool the AirOps team uses to build and ship.

The workflow builder that powered AirOps’ early customer results required a human to identify which page was underperforming, decide what to do, trigger the workflow, and verify the output. That works when you’re updating dozens of pages, but most teams need to scale to thousands of pieces of content across multiple brands, channels, and competitive contexts that shift daily.

To help teams meet that scale, AirOps’ product shifted from workflow tool to agent runtime, built on Claude and the Claude Agent SDK. AirOps started with Claude’s API for content workflows, then adopted the Agent SDK to push further. AirOps agents use “playbooks”: execution instructions that give agents dynamic, adaptive behavior. Claude interprets the playbook, decides which AirOps tools to call, and executes across sections rather than following a rigid sequence. Sub-agents from the SDK handle specific subtasks like research, drafting, and evaluation with isolated context windows.

“Sub-agents are a must-have for managing the context window,” Halliday noted. “Context management has been the single biggest thing that improved our quality.”

Hooks let them add determinism and validation at specific points in a workflow while keeping autonomous behavior elsewhere.

On top of the SDK, AirOps built a governed environment that controls what the agent knows, how it plans, what it can act on via MCP, what brand and quality rules it follows, and how it coordinates with other agents and humans.

“Prompts are portable,” Halliday explained. “Any team can copy a good prompt. The harness that governs how agents operate, the brand context they draw from, and the decision history they accumulate? That provides compounding value to customers.”

AirOps went from initial SDK prototype to production in weeks. “Previous orchestration frameworks were brittle. Setup decisions sometimes required full refactors, and testing different configurations took enormous effort,” Halliday said. “Development with the SDK was straightforward and more powerful. Time to quality went from 60 hours to 5 hours.”

The SDK also changed how the engineering team spends its time. The team now spends that reclaimed time refining outputs and catching edge cases before customers hit them.

“Before, we spent a lot of time rerouting LLM calls, updating schemas, and dealing with orchestration configurations whenever we made changes,” Halliday said. “Now we focus on output quality and the human-to-agent experience.”

Introducing Agent Skills

Claude can now use Skills—folders with instructions, scripts, and resources—to become a specialist at specific tasks when you need it.

Read more
“Opus consistently outperformed on what matters for marketing: natural writing, instruction following, and voice consistency.”
Alex Halliday CEO, AirOps

The outcome

2x productivity and a new way of working

When AirOps polled their team on Claude’s impact, the responses were specific. One team member reported completing two weeks of work in one week. Another described spending 15 to 20 hours per week in Claude Enterprise alone, plus 40 hours weekly in Claude Code. The consensus across the team was a 2x increase in productivity, with individual savings ranging from 20 to 40 hours per week.

Internally, AirOps built an org-wide skill that encompasses their full visual and web design system. Any team member can now generate on-brand assets, slide decks, and one-pagers without filing a design ticket. The AirOps MCP connector gives every employee direct access to brand voice and visual guidelines, product knowledge, and knowledge base content during creation. Infrastructure that would have taken months to build manually was embedded in daily workflows within a single quarter.

For customers on the AirOps platform, Chime saw a 3x citation increase with a 89% time reduction in content creation. Carta 4x’d quarterly top-of-funnel output (5 to 20 articles) with a 75% citation rate on AirOps-built pages. LegalZoom cut Reddit response workflows from 48 hours to under 30 minutes.

Looking ahead

AirOps’ agent runtime is currently in alpha with customers including Ramp, Carta, Klaviyo, LegalZoom, Xero, Vanta, and AssemblyAI, with general availability planned for May 2026. AirOps is building toward a future where their agents move from surfacing gaps in AI search visibility to acting on them autonomously, with the right human checkpoints built in.

“We’re building toward a world where an agent identifies an underperforming page, drafts updated content grounded in brand voice, and publishes it, with a human only needing to confirm strategy and provide edits when needed,” Halliday added. “Claude is central to that vision.”

“Development with the SDK was straightforward and more powerful. Time to quality went from 60 hours to 5 hours.”
Alex Halliday CEO, AirOps