Q&A | Claude Cowork

How a $2 billion venture fund made Claude Cowork its shared firm infrastructure

Cowork
Cowork

Give Claude access to your local files and let it complete tasks autonomously. Agentic capabilities for non-technical knowledge work.

Read more

Airtree is a venture capital firm backing founders in Australia and New Zealand, with $2 billion in funds under management and a portfolio of 130+ companies including Canva, Airwallex, and Linktree. We spoke with Jackie Vullinghs, Partner at Airtree, about how the fund rolled out Claude Cowork across teams and built it into shared firm infrastructure. The following conversation has been edited for length and clarity.

Anthropic: Before Claude Cowork, what was creating the most friction in how your team worked day to day?

Jackie Vullinghs, Airtree: Our biggest operational pain point wasn’t access to information; it was that it was scattered across many tools. Google Workspace, Slack, Notion, Affinity, Sigma, Webflow, Typeform, Canva. We had everything we needed to produce board reports, portfolio updates, market research, and marketing materials. In practice, pulling data and synthesizing insights across platforms was slow, fragmented, and inefficient.

We’d made ad-hoc dashboards, created new Slack channels, consolidated reporting, and tried new ways of working to share context and avoid duplication. But inevitably we’re still missing a trick when it comes to seamlessly connecting with and utilizing all the information, data, insights, and existing materials at our disposal.

We pride ourselves on moving fast with conviction, coming well-prepared for meetings so we can focus on building relationships with founders. When you’re digging through fragmented data, trying to find the right file, and doing individual research for each of the eight back-to-back meetings you have that day, that’s all time that could have been spent on deeper diligence, tailored portfolio support, and getting to know founders.

Anthropic: How did the team first start using Claude, and what made you decide to roll Cowork out fund-wide?

Vullinghs: We’re a bunch of builders and tinkerers who love to play around with new tools, so when Cowork came out in January, lots of the team were quick to jump on it. Over the winter break, a few employees got hooked on Claude Code. They saw dramatic improvements in productivity when creating Skills to automate routine tasks and do the things on their to-do list that never got done. Onboarding the whole team to the terminal felt hard, though.

When Claude Cowork launched, the accessible UI made it easy for the team to onboard and reach their “a-ha moment.” Our Data Lead built a one-hour course tailored to our different functions. Each step compounded. We started with the basics, connected tools we already used, and built up to creating Skills. By the end, the team’s reaction was genuinely enthusiastic, unlike typical tool rollouts. Not “this seems useful” but “this is going to change how I work.”

We saw that using Cowork across teams multiplied its value. Skills built by one person could be used by everyone. Cowork became shared firm infrastructure rather than just an individual productivity tool.

Anthropic: Had you evaluated other AI tools before landing on Cowork?

Vullinghs: We’d spent a year exploring various AI and automation tools, but seats and subscriptions quickly add up, especially when only used for one step in the workflow rather than end to end.

The real turning point was watching people in our investment and operations teams, who aren’t technical but are curious enough to vibe code on the weekends, start using Claude Code seriously and seeing meaningful productivity gains from automating the repetitive tasks in their week. The capability was there, but bringing it to the rest of the organization through the terminal was a technical barrier we needed to remove.

Cowork provided that. We didn’t want to retrofit how we work around a new tool, and Cowork meets the team where they already are, in Google Docs, Granola, and Slack.

“Claude Cowork’s value scales with the number of systems you connect it to. I’ve built a personal CRM with Claude Code that is connected to Cowork.”
Jackie VullinghsPartner, Airtree

Anthropic: Walk us through a workflow that’s become part of the team’s regular routine.

Vullinghs: We created a board meeting preparation Skill that reads all the board materials in a portfolio company’s Google Drive folder, searches Slack for company references and updates, browses the web for recent competitor news and market developments, and looks at the public market comparables in its competitor set. From there, it cross-references this information against the previous board preparation to track what’s changed, what commitments were made, and what’s outstanding.

We have another Skill that pulls in company-specific insights, adding business model context, key financial metrics, the competitor set, and recurring watch items specific to that company.

We use our Board Summary Skill to cross-reference the notes captured during the board meeting with the prep documents to identify items that were covered and outstanding. Two key outputs after the board meeting are a Slack summary and a detailed meeting record. When the user says “Send,” a roughly 250-word summary is sent to a Slack channel. The meeting record acts like an analyst agent, updating the board prep with everything we learned and saving it to the relevant Google Drive folder.

Anthropic: Where has Cowork had the most impact on the investment workflow?

Vullinghs: The judgment, conviction, and founder relationships that define great venture investing will always be human, but that’s why automating the knowledge work that consumes most of an investor’s week matters so much. Every hour spent on research and preparation is an hour not spent with a founder.

Cowork has had the most impact on tasks with a narrow, explicit scope that we do routinely, like meeting preparation. The value of AI in a workflow like ours isn’t replacing judgment; it’s in protecting the time and space for it.

Anthropic: What concrete results has the team seen?

Vullinghs: For our investment team, market and competitor research that would have taken two days can now be done in minutes. Board meeting summaries that took 30 minutes to write are now done in two minutes. Pre-meeting research that takes an hour a day is now done in minutes.

Our marketing team saves two hours a month on reporting. We provide Cowork CSVs of results from our platforms that are used to populate our reporting dashboard and to share a summary of key insights, like month-over-month comparisons, for the team to discuss. We spend less time creating reports and more time analyzing insights and exploring how we can iterate on and improve our strategy.

Anthropic: What can Airtree do now with Cowork that genuinely wasn’t possible before?

Vullinghs: We’ve always punched above our weight, whether that be on the volume of pitches we review, the inbound we manage, or the LP relationships we maintain. Getting that done to the quality standard we hold ourselves to has always involved significant manual work. Using Cowork hasn’t changed what we do but it has changed what we can do with the time it gives us back in our day.

The clearest example is founder meetings. We meet thousands of companies every year, and our company research Skill means we can go deep from the very first conversation rather than spending it on introductions. Our founder surveys tell us they choose Airtree because of the depth of our relationships and understanding of their business, and Cowork is a tool we use to reinforce that.

Anthropic: What’s surprised you about how people across the firm have picked up Cowork?

Vullinghs: The team self-organizes around building new Skills and workflows, rather than waiting to be shown what’s possible.

Our Head of People created a detailed prompt to help people write their self-reviews. We track goals, metrics, and one-on-ones in Notion alongside our performance framework. Cowork triangulates that context to form a view of performance, wins, and areas for improvement calibrated to our frameworks and goals. The result: we spend more time on reflection and better feedback conversations, not on the writing itself.

Our Head of Marketing and Comms took a dense media briefing document and turned it into an interactive quiz app for spokesperson interview preparation that pulled out key messages, insights, and data points to prompt the spokesperson to think through their responses rather than just passively read a brief.

Anthropic: You’ve connected Cowork to a lot of tools the team already uses. What’s been the biggest win?

Vullinghs: We’ve connected Cowork to most of the tools the team relies on day to day: Notion, Slack, Google Drive, Affinity, Gmail, Granola, Harmonic, Canva, and Webflow. The biggest wins have come from making it easy to surface information that was previously siloed across those systems.

We’ve found that Claude Cowork’s value scales with the number of systems you connect it to. I’ve built a personal CRM with Claude Code that is connected to Cowork through a custom MCP, so others on the team can query it.

Anthropic: Airtree handles sensitive information across the investment lifecycle. How does Cowork fit within those requirements?

Vullinghs: We need to be deliberate and transparent about how AI is used in our workflows, especially when handling sensitive information. Key to this is ensuring the people whose information we hold know there’s always a human in the loop when it counts.

All content generated by Claude Cowork must be verified and reviewed by a human before it’s used for decision-making or published. Cowork underwent an initial assessment by our IT Security, Risk and Compliance managers before use, and we maintain a record of usage for accountability. All users complete training on responsible AI use, with our IT and Security Manager providing ongoing guidance to ensure we meet our obligations to protect sensitive data.

Anthropic: You published your internal Cowork onboarding course through Airtree’s Open Source VC library. What response have you seen?

Vullinghs: Open Source VC is built on a simple idea: anything that helps founders shortcut company-building firsts is worth sharing openly. We published our internal Claude Cowork onboarding course so any team could use it. At the time of writing, it’s been downloaded 700-plus times from individuals at startups, scaleups, other funds, legal firms, and huge enterprise companies. It’s a useful reminder that the desire to get up to speed on these tools cuts across company stage, sector, and roles.

Anthropic: Where do you see the most untapped potential for Cowork at Airtree?

Vullinghs: We are just scratching the surface. We planned an internal hackathon where the team pitches Cowork workflows to build. Some of the ideas so far include a portfolio snapshot portal that gives anyone in the firm an instant read on a company’s performance and key updates, a travel briefing tool that automatically compiles everything you need to know about the meetings and events in your itinerary, and automating our fund analysis reporting to capture movements across periods, explaining what drove changes and producing summary reports needed for quarterly and half-yearly reviews.

‍

How to create Skills
How to create Skills

Follow our step-by-step guide to write custom skills that extend Claude's capabilities with real examples and practical patterns.

Read more
“The value of AI in a workflow like ours isn’t replacing judgment; it’s in protecting the time and space for it.”
Jackie VullinghsPartner, Airtree