Case study | Claude Platform

Claude and Alexa+

Industry:
Software
Company size:
Large
Product:
Claude Platform
Location:
North America

U.S. rollout

starting in the next few weeks, with wider availability coming

Best-in-class

jailbreaking resistance and advanced safety capabilities

Today, we’re announcing that Claude models are helping power Alexa+. This collaboration is part of our ongoing partnership with Amazon to deliver advanced AI technology to businesses and consumers around the world.

Teams from Amazon and Anthropic worked closely throughout the past year. Our Chief Product Officer, Mike Krieger, led a team that helped Alexa+ to get the full benefits of Claude’s capabilities.

Consistent with Anthropic’s commitment to trust and safety, Alexa+ is able to take advantage of our best in class capabilities, such as our advanced jailbreaking resistance.

Alexa+ accesses Claude through Amazon Bedrock. It will start rolling out in the U.S. in the next few weeks, becoming more widely available in the coming months.