Case Study

Driving Growth in Private Markets with Claude and Amazon Bedrock

Industry:
Financial services
Company size:
Large
Product:
Claude Platform
Partner:
AWS
Location:
EMEA

95%

of Alter Domus employees actively use DomusAI, the company’s AI assistant platform

132,345 +

documents processed every month through automated document extraction, 74% with no human touch

Alter Domus administers private markets funds for asset managers and investors around the world, running the accounting, reporting and investor servicing that sit behind each fund. Its more than 7,000 people spend much of their day reviewing, creating and editing documents: capital calls, distribution notices, capital account statements, and the policies that govern how each one is handled. Its adoption of AI has a clear rationale: let Claude process more of the documentation so its experts can spend more of the day on clients. The company’s AI platform is built on Claude and runs on Amazon Bedrock.

With Claude, Alter Domus:

  • Brought 95% of employees onto DomusAI, its AI assistant platform, for research, drafting, review and policy questions
  • Processes more than 132,345 documents a month, 74% of them with no human touch
  • Lets operations teams build and tune their own document Blueprints, so a new document type is a configuration change rather than a coding project
  • Gave teams the tools to build 1,575 specialist assistants of their own inside DomusAI
  • Runs every AI call through one governed platform with one set of guardrails
  • Moved specialists’ time from finding and keying data to exceptions, discrepancies and client questions

The challenge

Growth that was held back by manual processing

Private markets run on inefficient document flow. Every capital call, distribution and quarterly valuation lands at Alter Domus as a document that someone reads, keys and checks before anything can move. And every new fund brings more of them.

Under the old model that meant more people entering data and checking routine paperwork, and experienced specialists spending their days on work that did not need their judgment. Finding answers was slow for the same reason. Policies, procedures and client guidance sat across different systems, funds and jurisdictions, so specialists spent longer finding the right answer than acting on it.

“Every new fund adds more than documents. It adds data to extract, figures to reconcile and information to check across investments, investors and jurisdictions. As that complexity compounds, manual work consumed more of our specialists’ time, leaving less capacity for the judgment and attention our clients need,” explained Demetry Zilberg, Chief Technology Officer, Alter Domus.

Clients pay for accurate data on time and for a person who can answer when something needs attention. Alter Domus wanted more of every day to go to that, without compromising accuracy. That set the bar for the technology: read financial documents accurately, and run inside the company’s own security perimeter.

The solution

One governed platform, built on Claude and AWS

The plan was for AI to take on more of the repetition so that people could apply their judgment where it makes the biggest difference: with clients. The technology organization, led by Chief Technology Officer Demetry Zilberg, made one decision early. Rather than let each team stand up its own AI tools, Alter Domus would build one platform that every product sat on top of: one set of guardrails, one place every AI call is governed, one library of what has been built.

Alter Domus already ran on AWS, so building the platform there kept every document and every query inside the environment its security and compliance controls already covered. Governance and data protection were designed in from the start rather than added later.

Two things mattered in choosing what to build on: how accurately the model read the dense, varied financial documents the business handles, and whether it could run on infrastructure the company already trusted. Claude, running on Amazon Bedrock, met both.

“We didn’t want ten teams building ten different ways to ask an AI a question. Claude gave us one platform we could govern properly and still get out of people’s way fast enough that they’d actually use it,” said Wilson Tsai, Head of Data & AI Engineering at Alter Domus

DomusAI for answers, a processing engine for documents

The team built two capabilities with Claude: DomusAI for the questions people ask, and a processing engine for the documents that arrive.

DomusAI is Alter Domus’s internal AI assistant. Every employee can use it to search the company’s trusted knowledge, draft and review documents, and get answers to policy, reconciliation and process questions, all against their own documents and inside the platform’s guardrails. Teams can also build specialist assistants for their own processes and share them. So far they have built 1,575. For example, one of Alter Domus’ accounting teams built a review agent to run a ‘Look-up’ process across 4,000 GAAP statements. This saved approximately 5,000 hours, or 625 working days.

The Claude-powered document processing engine reads incoming financial documents, from capital account statements and capital calls to distribution notices and valuations, classifies each one and extracts the fields the business needs. A Blueprint for each document type defines what to extract and how to validate it. Checks run during processing, and validated data flows straight into operational systems.

The operations teams own the Blueprints. They tune classification and extraction for the documents they know best, without writing code or waiting on engineering, and a Blueprint one team builds is shared with the rest. When a new document format arrives, it is a configuration change rather than a script to write and maintain.


“We didn’t want ten teams building ten different ways to ask an AI a question. Claude gave us one platform we could govern properly and still get out of people’s way fast enough that they’d actually use it,”
Wilson Tsai Head of Data & AI Engineering, Alter Domus

The outcome

Faster answers for clients

Clients feel the difference first: fewer delays, more consistent information and quicker answers when something needs attention. Two shifts in how work gets done make that possible, starting with the document flow.

The document engine processes more than 132,345 documents a month, and 74% of them are extracted without anyone touching them. Specialists review the rest: the exceptions, the discrepancies and the complex terms. Their time goes to the work that protects quality and resolves client questions rather than to locating fields and keying values.

Because volume no longer translates directly into manual review, Alter Domus can take on new mandates and put the capacity it gains into the parts of the service that need a person. Where document review sits on the path to onboarding, faster processing also helps new funds go live sooner.

DomusAI reached 95% of employees, 51% of them daily, which is the kind of adoption that only happens when a tool is faster than asking a colleague. Answers are more consistent across teams and jurisdictions because everyone draws on the same knowledge. That reclaimed time is the point of the investment. It goes to the client on the other end of the call.

Alter Domus is now taking the same service directly to clients, with an AI assistant to let clients ask questions of their own fund data and get answers from the source, and a tool that reads and routes incoming client email. In Q4 2026, Alter Domus will begin piloting agents that start process steps on schedule and escalate the exceptions. Each product sits on the same platform, and the aim is the same throughout: shorten the distance between receiving information and acting on it.


“Clients don’t care how a capital call notice got processed. They care that the information is accurate and in their hands in time. Our Claude-powered document engine helps us deliver that more consistently, even as the volume and complexity of the work grows.”
Isabel Gomez Vidal Chief Commercial Officer, Alter Domus