Case study | Claude Platform

Amazon Q in Connect transforms customer service for agents and customers with Claude

Industry:
Software
Company size:
Large
Product:
Claude Platform
Partner:
AWS
Location:
North America

61 languages

supported without additional training

10-15% time savings

on every customer contact

Amazon Connect uses Claude to power their AI-driven customer service assistant, Amazon Q in Connect, that serves two critical groups: customer service agents who need real-time support to resolve complex issues, and end-customers seeking immediate self-service across voice and digital channels.

With Claude, Amazon Q in Connect:

  • Empowers agents with real-time AI assistance to handle complex cases
  • Provides end-customers with instant, personalized self-service options
  • Supports customer service in 61 languages without additional training
  • Helps customers like Orbit achieve 10-15% time savings on every contact

Meeting the needs of agents and customers

Amazon Q in Connect addresses two fundamental challenges in customer service: how to help agents efficiently handle complex support requests while maintaining quality, and how to give end-customers immediate answers without long wait times. Support teams face mounting pressure, with agents spending significant time searching through documentation and disparate applications while customers wait for answers.

ā€œAmazon Connect has always had self-service solutions. Since day one, we’ve aimed to integrate AI to improve both the agent and customer experience with faster resolutions, avoiding unnecessary escalations, and resolving issues on the first contact,ā€ said Jack Hutton, Principal Product Manager for Amazon Q in Connect. While traditional AI works well for certain scenarios, more complex interactions involving language nuances and ambiguous questions can benefit from more sophisticated AI capabilities, allowing organizations to better support both their agents and customers when needed. The team needed a more sophisticated solution that could both assist agents and directly serve customers.

How Claude powers personalized support experiences

Amazon Q in Connect leverages Claude to enhance customer service:

For Agents:

  • Real-time AI assistance for handling complex customer inquiries
  • Automated documentation search and relevant information surfacing
  • Suggested responses based on customer context and history
  • Recommended actions for the agent to take

For End-Customers:

  • Instant, conversational self-service options across multiple channels
  • Natural language understanding to disambiguate complex customer issues
  • Personalized responses and recommendations based on their history and context
  • Seamless handoff to agents when needed

Shared Capabilities:

  • Real-time response analysis that automatically identifies customer intent
  • Multi-turn disambiguation that clarifies complex needs through dialogue
  • Customizable prompt templates for unique voice, policies and workflows

Transforming experiences for agents and customers

Integrating Claude has improved support operations on both sides. ā€œFor one customer pilot, their average handle time actually increased. But this is because agents who normally would just transfer away hard contacts could now solve them,ā€ said Jack Hutton, Product Manager at Amazon Q and Connect. The impact extends beyond just handle times—businesses like Orbit have reported 10-15% time savings on every customer contact through AI-assisted support.

For end-customers seeking support, this means faster and more consistent experiences. Instead of waiting 30 minutes for answers, they receive instant, personalized responses based on their full context and history. When they do need to speak with an agent, they connect with someone better equipped to help thanks to AI assistance, avoiding transfers and repeat explanations.

Building the future of AI-powered customer service

Amazon Q in Connect is transforming customer service by handling routine inquiries while enabling human agents to focus on complex problem-solving and relationship building. ā€œBusinesses will use generative AI, Q included, to tackle ambiguous and highly-fluid self-service use cases. This enables human agents to focus on complex issues that require expertise, enhancing customer satisfaction and employee development,ā€ said Hutton.

Through this dual focus on empowering agents and serving end-customers directly, Amazon Q in Connect with Claude is transforming how businesses deliver customer service, making it more efficient and effective for everyone involved.