Case study | Claude Platform

Amira helps millions of students master reading with the Science of Reading and Claude

Industry:
Education
Company size:
Small
Product:
Claude Platform
Location:
North America

10 billion words

read aloud and analyzed worldwide

70% faster

reading growth for students

Amira Learning uses Claude to power key new features of their AI reading technology, helping millions of students develop reading comprehension skills and background knowledge through individualized, conversational learning experiences.

With Claude’s assistance, Amira:

  • Listens to and understands students with any accent or dialect. Amira has listened to more than 10 billion words read aloud worldwide.
  • Decides, in the moment, how to coach a student, providing hundreds of science-based interventions that support reading growth.
  • Implements voice-based AI dialogues and comprehension conversations for elementary students

Advancing Comprehension: A Complex but Critical Step in Reading Development

As Ran Liu, Chief AI Scientist at Amira, explains, “Reading proficiency is a critical challenge in education, with millions of students struggling to develop the comprehension skills essential for academic and life success.”

Amira addressed this challenge by designing an AI-powered reading assessment and personal tutoring technology with advanced children’s speech recognition. While Amira excelled for years at teaching foundational word recognition skills, opportunities remained to enhance instruction and tutoring on comprehension—understanding meaning, making inferences, and connecting ideas—and knowledge building through reading.

"When LLMs emerged, we saw an opportunity to expand our AI capabilities to teach reading comprehension in a dynamic and natural way, just like an expert human tutor would,” said Liu. The challenge was to create AI that could engage students in sophisticated educational conversations about texts while maintaining strict safety standards for young learners. This required intersecting cutting-edge technology with deep pedagogical expertise.

Why Amira chose Claude

Amira selected Claude after rigorous testing revealed its superior performance for educational applications. "We conducted extensive benchmarking across a variety of commercial and open-source models and found that Claude performed exceptionally well," said Liu. The model consistently earned high scores from human content experts who evaluated the quality and educational value of its generated dialogues, making it the clear choice for Amira.

In Amira's selection process, safety was equally important. Liu noted, "We know Anthropic prioritizes safety and accuracy in their models. Amira operates on private, secure AI systems. The data students generate stays within our secure infrastructure and is not accessible by external AI providers. When a student uses Amira, their data is never shared with or used to train any public AI models or third-party foundation models,” emphasizing how critical this is when developing technology for young students.

Claude's leading language capabilities further distinguished it from competitors. Liu explained, "Claude has consistently performed well with language tasks, making it well-suited for the dialogues that power comprehension tutoring in Amira.”

How Claude powers Amira's reading comprehension

Amira uses Claude to enhance reading comprehension in several ways:

  • Generating comprehension dialogues: Claude powers experiences where Amira asks students thoughtful questions about passages they've read, focusing on skills aligned with educational and state standards.
  • Content analysis: Claude analyzes texts to match specific comprehension skills with appropriate passages. For example, it might select a story with a vivid and rich setting to exercise the skill of explaining the influence of the setting on the plot.
  • Creating instructional content: Claude generates questions, hints, and response pathways that maintain pedagogical rigor while ensuring an individualized learning experience.

“We use a closed-loop system where Amira selects from a curated set of dozens of possible responses after each student turn,” Liu explained. “These responses are pre-generated and carefully reviewed offline using Claude. This design enables dynamic and engaging interactions while maintaining strict control over educational quality and safety. Importantly, Amira never does public LLM inference during student sessions. We are fully FERPA-compliant and committed to protecting student data—we do not send identifiable information to any external machine learning services.”

Transforming reading education with AI-powered conversations

Claude has strengthened Amira’s ability to develop students’ comprehension skills through responsive, research-based instruction. Teachers have shared enthusiastic feedback about how effectively Amira engages with students and adapts to their needs in real time. Liu noted, "Teachers are amazed that Amira can understand and respond to their students appropriately. It makes students feel heard and provides excellent modeling of responses."

Multiple independent research studies demonstrate that Amira drives far greater reading growth than other leading reading technologies. Students reading with Amira experience 70% faster reading growth and a minimum of 7+ extra weeks of growth in one school year.

For students, these AI-powered dialogues provide scaffolding where they need improvement, helping them build understanding of specific passages while developing broader comprehension skills.

Building the future of AI in education

Liu envisions AI supporting educators rather than replacing human teaching, noting "We need to work closely with teachers, administrators, and literacy coaches – the people who are closest to the students. AI should assist teachers, and teachers’ needs should drive the use cases of AI."

Amira plans to continue enhancing their technology with Claude's capabilities, particularly by training the LLM to exercise more Science of Reading expertise. Liu shared, "Developing a Claude model with deep science of reading expertise would be transformative," noting this could significantly enhance multiple aspects of the product.

By combining the science of reading with the power of AI, Amira and Claude are equalizing access to effective literacy instruction and opening doors for millions of young students. In a world where literacy is fundamental to success, this collaboration embodies the promise of educational equity through the thoughtful application of AI.