Case study | Claude Platform

Anything builds coding agent for 1.5 million users with Claude Agent SDK

Industry:
Software
Company size:
Startup
Product:
Claude Platform
Location:
North America

800,000+ apps

created in five months

91-96% agent success rate

with complex product builds from databases to App Store deployment

A non-technical founder built and is already selling a full recruiting platform. A creator with no engineering background published a social app to the App Store. Across Anything’s platform, 1.5 million users are turning ideas into working software products without writing code. Anything’s AI agent, powered by Claude and the Agent SDK, handles the full build: databases, backend logic, mobile deployment, App Store submission, and payments.

With Claude, Anything achieved:

  • 800,000+ apps built in the last five months by users, many of whom have never written code
  • 91-96% agent success rate—measured by completion rates, agent self-reports, and user feedback—with complex product builds from databases to App Store deployment
  • Evolution from simple single-page tools to full-stack, multi-platform applications with backends, mobile apps, API and AI integrations, and product paywalls
  • Implementation in days rather than weeks
  • Internal adoption of Claude across support, inbound sales, product feedback analysis, and codebase improvement

The challenge

Closing the gap between idea and working product

The goal of helping non-technical people create software predates Anything’s current stack. Before Claude, the models they relied on were prone to outages. The team ended up building multi-stage code generation pipelines—calling separate agents to produce code and manually splicing it in—and relying on RAG pipelines to locate relevant code and package documentation, leaving little room to focus on the actual product. Single-page applications were achievable. But a production-quality product with databases, integrations, and mobile deployment was a different problem entirely.

Serving a non-technical audience raised the bar further. The agent couldn’t just produce code: it needed to handle complex workflows reliably, correct its own errors across long building sessions, and maintain quality throughout. “It was unclear how to go from simple tools to something much deeper,” says Marcus Lowe, co-founder of Anything. “Once AI models reached the level of reliable instruction following, parallel tool-calling, and consistent tool reliability, it became clear how it could fit into our stack and help us evolve from simple solutions to something that could support more complex product creation.”

Choosing the right Claude model
Choosing the right Claude model

Learn when to use Haiku, Sonnet, or Opus to get better results and stay inside your rate limit. A practical guide to picking the right Claude model.

The solution

Why Anything chose Claude

Anything ran structured evaluations across several criteria: compliance with user instructions, ability to build relatively complex applications, performance across many rounds of tool calling and error correction in long conversations, and precision and recall with minimal hallucinations. “Claude models came out on top in those evaluations, so they became the best fit for our agent architecture,” Lowe said.

The evaluation went beyond raw generation quality. Anything’s architecture gives the agent full visibility into the user’s stack, including runtime behavior, not just the codebase. That design requires a model with strong tool calling, reliable reasoning across many steps, and consistent coding quality. “Anthropic’s specific focus around coding abilities is what drove Claude to the top for us,” said software engineer Ahmad Jiha. “The warmth and personality of Claude models resonates with our users. That’s why we default to Claude in the product.”

Claude’s performance in those areas let the team shift their focus from keeping the AI functional to launching a better agent experience. “Reliability at scale was also important, and that allowed us to focus more on building the agent and solving the full user job rather than just making the AI function,” Lowe said. “The warmth and personality of Claude models resonates with our users. That’s why we default to Claude in the product.”

Built with the Agent SDK, the team had Claude integrated in a day. Opus 4.6’s performance was strong enough from the start that they didn’t need the weeks of testing and iteration they’d typically budget for a new model.

91-96%

agent success rate

The outcome

From prompt to a published app

Claude runs throughout Anything’s stack: the core product-building agent, subroutines within it, and internal processes that improve development workflows. What distinguishes Anything from simpler code-generation tools is scope. Rather than producing isolated snippets, the agent handles entire product-building workflows end to end.

“There is a baseline level of quality needed to move from simple or single-page applications to multi-page, full-stack apps that integrate many libraries and cover a wide range of use cases,” Lowe said. In practice, that meant unlocking full-stack, multi-platform applications with backends, mobile apps, API and AI integrations, and product paywalls. “Claude helped us reach that level of quality, which allowed us to support much more complex applications and deliver a better overall user experience.”

The results show up in what users ship: Shane, a non-technical founder, used Anything to build PipelinePro, a recruiting ATS and client-intelligence platform with Zoho Recruit sync, candidate scoring, AI interview bots, and a client portal. He’s already demoing and selling to customers. Laurent, a French film director, launched Telefan, a streaming app helping people discover thousands of hard-to-find French TV films, with voice-driven discovery. A user with no engineering background built The Collective, a social app for making friends and meeting people in the Philadelphia area. Another user is creating an AI radio station where listeners can generate music through the ElevenLabs API and earn royalties when their tracks are played, with a discovery marketplace in development.

In the last five months alone, users have built more than 800,000 apps, with the agent maintaining a 91-96% success rate as measured by generation completion rates, agent self-reports, and in-product user feedback. Beyond the customer-facing product, Anything uses Claude internally to power agentic workflows across support, inbound sales, product feedback analysis, and improving parts of the company’s own codebase with Claude Code.

Looking ahead: Long-running agents at scale

Anything is building toward more advanced agents capable of massive parallelization and long-running processes. The team expects user-built apps to increasingly become self-improving as the agents grow sophisticated enough to handle complexity that users previously managed themselves.

“We’re building toward agents that can work on multiple parts of a product simultaneously,” Lowe said. “We’re just seeing the beginning. The apps our users build will start improving themselves.”

Building agents with the Claude Agent SDK

The Claude Agent SDK is a collection of tools that helps developers build powerful agents on top of Claude Code.

Read more
“The warmth and personality of Claude models resonates with our users. That’s why we default to Claude in the product.”
Ahmad Jiha Software Engineer, Anything