Case study | Claude Platform

AppFolio streamlines property management communication with Claude in Amazon Bedrock

Industry:
Software
Company size:
Medium
Product:
Claude Platform
Partner:
AWS
Location:
North America

3x adoption

rates due to Claude 3 Haiku’s faster response times

11 hours weekly

saved by property managers on communications

AppFolio, a technology leader powering the future of the real estate industry, uses Claude in Amazon Bedrock for AI-assisted responses and task automation across Realm-X, the embedded generative AI solution within its platform. This helps its property management customers save time on routine communication while maintaining secure and professional service for the over eight million residents they serve.

With Claude, AppFolio was able to:

  • 3x adoption rates due to Claude 3 Haiku’s faster response times
  • Help property managers save an average of 11 hours weekly on communications
  • Process over half a million AI-suggested responses
  • Reduce message response time by an average of 26 seconds

Meeting the unique challenges of modern property management

Property management teams face a complex web of daily communications, from urgent maintenance requests to sensitive policy discussions. A single interaction might require checking lease terms, verifying maintenance history, and coordinating with multiple vendors—all while maintaining a professional tone. According to Teddy Ho, Principal Product Manager at AppFolio, property managers spend up to half their workday on communications with residents, owners, and vendors.

Managing these communications requires more than just quick responses. Property managers must maintain detailed records of every interaction, understand complex residential histories, and make quick decisions about maintenance dispatch. A simple maintenance request might require checking for duplicate tickets, reviewing maintenance history, and coordinating vendor schedules—ensuring clear, professional communication with the resident. With thousands of these interactions happening monthly, property managers needed a way to maintain quality while scaling their response capabilities.

AppFolio’s journey to AI-powered property management

AppFolio’s adoption of Claude builds on years of AI investment and innovation. “We’ve been investing in AI for over five years now, starting with traditional ML,” said Christfried Focke, Chief Scientist. “About three years ago, we started investing in a platform approach to democratize AI across all our product development teams.”

This platform-first strategy proved crucial when generative AI emerged. By centralizing critical functions like ML ops, security, and data governance, AppFolio created a foundation that any team could leverage safely. “It’s made it less onerous on our developers who may not be ML experts,” explained Focke. “They can now implement AI in a safe and sustainable way, which has really accelerated our impact to customers.”

To further enhance their AI capabilities, AppFolio chose to implement Claude through Amazon Bedrock. “The security part is very important, as well as being able to test models quickly,” said Focke. “Amazon Bedrock lets us test new models the day they’re released. It’s become an essential part of our development process.” This centralized infrastructure, combined with Amazon Bedrock’s broad set of capabilities, allows AppFolio to rapidly test and deploy new AI features while maintaining enterprise-grade security and compliance. enables AppFolio to quickly adopt new Claude models while maintaining strict data protection standards.

Why AppFolio chose Claude in Amazon Bedrock for intelligent, secure communication

Early in their gen AI journey, AppFolio saw adoption drop off due to slow response times with their initial solution. When testing showed response latency was impacting user engagement, they turned to Claude 3 Haiku. “When Haiku came out, that actually was a big time saving, paired with some changes on our infrastructure, we really made a big revamp in the experience particularly when it comes to latency. We almost tripled our adoption,” said Ho. The team also found Claude 3.5 Sonnet’s ability to process nuanced context proved essential for more complex property management needs. “We’re seeing a much higher acceptance rate with Sonnet because the model can be more informed and make more intelligent responses.”

This combination of speed, intelligence, and security through Amazon Bedrock’s robust infrastructure enables AppFolio to quickly adopt new Claude models while maintaining strict data protection standards.

How Claude powers intelligent property management

AppFolio’s Realm-X Messages platform leverages two Claude models for different communication needs:

  • Claude 3 Haiku handles high-volume, rapid-response scenarios where speed is critical for most general inquiries
  • Claude 3.5 Sonnet manages complex communications by:
    • Incorporating resident history and current situation
    • Checking for existing maintenance tickets where applicable
    • Incorporating property-specific policies and amenity information

Transforming property management efficiency and professionalism

The impact on property management teams has been transformative. Beta customers (property managers) report saving about 11 hours per week on communications alone, with the system saving an average of 26 seconds per message while ensuring appropriate tone and context.

Beyond time savings, Claude helps property managers handle complex resident interactions with confidence. Ho said, “Not everyone’s a great writer. Users say this actually helps them navigate challenging situations, especially when answering the same question for the twentieth time in a day and need to maintain composure.”

Property managers are using their reclaimed time to focus on higher-value activities. Ho said, “We’ve seen the full range of benefits. From teams getting more important tasks done to employees having better work-life balance.”

Building the future of AI-enhanced property management

AI’s impact on property management is transformative, but AppFolio sees this as just the beginning. Through their partnership with Anthropic and Amazon Web Services, they’re pushing beyond simple automation to fundamentally reimagine how property managers work. Their vision is a future where AI partnerships enable every property manager to focus on what matters most—building stronger communities while delivering exceptional service at scale.