Case study | Claude Platform

Armanino builds AI-powered accounting tools with Claude

Industry:
Professional services
Company size:
Small
Product:
Claude Platform
Location:
North America

65% reduction

in time spent on manual writing tasks

2 weeks

from idea to production for new AI-powered tools

Armanino, one of the largest accounting firms in the United States, uses Claude on Amazon Bedrock to transform its accounting and consulting services with AI. By integrating AI into its workflows, Armanino is significantly reducing manual tasks, improving client communication, and accelerating innovation across its audit, tax, and consulting practices. These improvements have allowed Armanino to deliver faster and spend more time on high valued items that benefit their clients. Some of these benefits include estimated time savings in audits such as:

  • 65% reduction in time spent on manual writing tasks
  • 60% decrease in follow-up clarifications needed
  • 2 weeks from idea to production for new AI-powered tools

Revolutionizing accounting with AI

Armanino helps organizations solve their most complex audit, tax, and consulting challenges. Traditionally in the industry, these services have been highly manual, often leaving clients with limited visibility into the process. AJ Yawn, Partner in Charge for Product and Innovation at Armanino, is spearheading an initiative to change this paradigm.

“We want to lead the industry on adopting AI for critical accounting workflows,” shares AJ. His team of software engineers is building a platform that will put AI capabilities at the fingertips of everyone at the firm, from auditors to consultants.

Rapid innovation with Claude and Amazon Bedrock

To support its ambitious AI goals, Armanino chose Claude on Amazon Bedrock. The firm had already built its modern server-less architecture on AWS, making Bedrock a natural fit for deploying AI applications.

“Claude immediately stood out when we were looking at all of the models available on Bedrock,” AJ explains. “The models in the Claude 3 model family felt like the first AI models that allow you to communicate like a human.”

Maliq Lawrence, Product Manager at Armanino, led a formal evaluation of the models available on Bedrock. “Many of the other LLMs we’ve evaluated produce responses that are too robotic for our use cases—and would not meet our expectations for using in customer-facing workflows,” Maliq notes. “Claude is different, it provides a really personalized feel.”

The product and engineering team found Claude easy to use, allowing them to quickly build, test, and deploy new capabilities. Their first AI-powered product, a tool for auditors to request documents from clients, took just two weeks to go from idea to live production.

“It’s insane how easy it is to power very complex use cases with Claude,” AJ adds.

Streamlining audits and improving client communication

Armanino’s new AI-powered request tool streamlines a process that historically consumed significant time and caused stress for both auditors and clients.

Previously, when clients sent incorrect documents, auditors had to manually write rejection emails, often requiring senior auditor review. This process took 10-15 minutes per rejected item, with 50-75 items typically rejected per audit. Multiplied across thousands of audits each year, this represented a substantial time sink and source of frustration.

The new tool leverages Claude to automatically generate formal notes explaining why a document is incorrect and providing detailed guidance for clients. “We needed this Claude-powered experience to act like a seasoned auditor,” AJ explains.

“We’re able to provide Claude a small prompt and it gives us a really nice personalized text, about three to four sentences, that delivers exactly what we need from the client in order to fulfill this request,” Maliq adds.

Armanino product screenshot

Significant time savings and improved confidence

Even with their first Claude-powered use case, the team was able to generate substantial value across the organization, the expected benefits are:

  • 65% reduction in time spent writing rejection notes
  • 60% decrease in the need for follow-up clarifications
  • Thousands of hours saved across the firm annually
  • 90% of users report feeling more confident when using the AI-assisted feature

“When we demoed our Claude-powered document request explainer, you could see the users’ eyes immediately light up,” AJ recalls. “We received glowing feedback. We were even told that the feature would change our users’ lives.”

Looking to the future

Armanino’s AI lab is already at work on new features to support testing and documentation workflows. “This is really just the start for us,” says AJ.

With its innovative use of Claude and focus on solving real-world problems for both staff and clients, Armanino is well-positioned to lead the accounting industry into the AI-powered future.

We evaluated every foundation model available on Amazon Bedrock. Claude is the consistent top-performer. It hallucinates a lot less, and the quality of the output is significantly better than any other model we’ve evaluated. It’s simply night and day.

— AJ Yawn, Partner in Charge, Product & Innovation, Armanino LLP