Case study | Claude Platform

How Artemis helps security teams cut incident resolution time by 96%

Industry:
Cybersecurity
Company size:
Startup
Product:
Claude Platform
Partner:
AWS
Location:
North America

90% increase in detection coverage

with environment-specific detections built and tuned from day one

300+ custom Claude skills powering internal development

creating a flywheel between engineering velocity and product capability

Artemis is a cybersecurity startup building an AI-native protection platform that delivers real-time detection and automated response for enterprise security teams. Artemis deeply integrated Claude into its platform, from the core reasoning that powers its security agents to the engineering workflows that build and maintain them.

With Claude, Artemis delivers:

  • 90% increase in detection coverage, with environment-specific detections auto built and tuned from day one
  • 96% reduction in mean time to resolution, eliminating multi-hour investigations and producing structured, evidence-cited attack reports and response options in under five minutes
  • 300+ custom Claude skills powering Artemis’ internal development, creating a flywheel between engineering velocity and product capability
  • Environment-specific intelligence within 24 hours of initial integration, highlighting security posture gaps and cloud spend optimization opportunities
  • Detection building and threat hunting in English, no specialized query skills required

The challenge

The gap between threats and defenses

AI-powered threats can now run from initial access to data exfiltration with minimal human intervention, outpacing an entire generation of defensive technology. Traditional security stacks, built on static rule sets and manual investigation workflows, weren’t built for this.

The problem runs deep. A skilled detection engineer in any security organization might write a few rules per week, each requiring intimate knowledge of the log source, the attack technique, and careful tuning to minimize false positives. When new SaaS tools get adopted or configurations change, those rules fall behind. And when a detection does fire, what follows is hours of manual work: copying IP addresses into threat intelligence tools, pulling cloud logs, cross-referencing across disconnected systems. Most alerts turn out to be benign.

“You can’t bolt intelligence onto a fundamentally static architecture,” says Dan Shiebler, co-founder and CTO, at Artemis. “You have to start over, with AI as the reasoning engine, not an add-on.”

How security teams use Claude
How security teams use Claude

Claude helps security teams investigate threats, validate findings, and resolve issues faster.

Read more

The solution

Why Artemis chose Claude

Artemis evaluated multiple model providers before building its platform on Claude, using Opus 4.7, Sonnet 4.6, and Haiku 4.5 within the platform. Security workflows demand something specific: following complex multi-step instructions with precision, reasoning across large volumes of evidence, and producing structured output where every conclusion cites specific supporting data.

“The depth of Claude’s reasoning capability, combined with Anthropic’s commitment to safety and the enterprise trust of Amazon Bedrock, has been a fundamental piece in how we designed Artemis’ platform,” says Shachar Hirshberg, co-founder and CEO at Artemis. Every customer runs in a SOC2-compliant dedicated single-tenant environment. Customer data is never shared across tenants and is never used to train models.

Claude on Amazon Bedrock
Claude on Amazon Bedrock

Build innovative AI applications with safer systems from Anthropic, supported by secure infrastructure from AWS.

“The depth of Claude’s reasoning capability, combined with Anthropic’s commitment to safety, has been a fundamental piece in how we designed Artemis’ platform.”
Shachar Hirshberg Co-founder and CEO, Artemis

The outcome

How Artemis uses Claude to protect customers

Rather than applying generic rules, Claude-powered agents build a living model of each customer’s environment: every entity, asset, behavioral baseline, and cross-source relationship. That context is what makes detections effective. When a new event arrives, Artemis evaluates it against the full context of the user, system, and organization, not just a static set of rules. Integration takes less than an hour, and customers begin receiving environment-specific intelligence within minutes of connecting their first data source.

When a detection fires, Claude-powered investigation agents take over: formulating hypotheses, querying across log sources, correlating signals, and producing reports with severity assessments and clear chains of reasoning. Deep domain expertise for each log type (Okta, AWS CloudTrail, Entra ID, Crowdstrike) is encoded into each investigation, regardless of which analyst is on shift. Before Artemis, one enterprise customer’s security team averaged two hours per investigation. The same cases now produce structured, evidence-cited reports and response actions in less than five minutes. A global financial services customer went from initial integration to over a hundred environment-specific detections within the first week, covering credential access, lateral movement, and persistence techniques their previous tool missed entirely.

“The investigation backlog for our customers didn’t shrink. It disappeared,” says Hirshberg. “We help them go from triaging a fraction of alerts, hoping the ones we skipped were benign, to having every single alert investigated with the same analytical rigor. We also use Artemis internally to protect the company.”

Analysts can also query their security data in English, asking to see suspicious commercial VPN usage across their organization, then follow up to review a detailed report, maintaining context across the interaction. They can build new detections through conversation and investigate specific alerts without having to know SPL, SQL, KQL, or any other domain specific language.

Looking to the future

What’s less visible but equally important: Artemis uses Claude not just in the product, but to build the product. 100% of the engineers work with Claude Code as a core part of their development workflow. Over 300 custom Claude skills encode the team’s operational playbook, from creating new detectors to managing infrastructure and reviewing code. Internal tools become product features. The engineering team ships faster the more it builds.

“We help them go from triaging a fraction of alerts to having every single alert investigated with the same analytical rigor.”
Shachar Hirshberg Co-founder and CEO, Artemis