Asana, a leading enterprise work management platform, powers their Asana AI offering with Claude for its 150,000+ global customers. Their innovation continues to prove that AI is no longer just a tool, it’s a teammate that can advise teams on where to focus, action work and workflows, and adapt to how an organization works.
With Asana AI, customers can:
- Get AI-driven insights across teams and tools to focus on the work that matters most
- Automate tasks and orchestrate complex workflows at scale with AI
- Use AI that adjusts to their company’s changing needs and goals
Improving work management with AI
In a world of disconnected teams and tools, Asana found the biggest challenge for teams was coordination of work, and answering questions like who is doing what by when, and why. With Asana, teams can connect the goals set at the top of their organization, to the strategic portfolios put in place to achieve them, all the way to the cross-functional projects and individual tasks that will support those strategies. This fuels their mission to help humanity thrive by enabling the world’s teams to work together effortlessly.
Building on this foundation, Asana saw an opportunity to further revolutionize work management through generative AI. In choosing an LLM, Asana needed a provider that shared their commitment to ethics, transparency, and trust while delivering cutting-edge technology.
Bringing Asana’s Work Graph and Claude together, Asana found an ideal partner in Anthropic, whose commitment to ethical AI development aligned perfectly with their vision. “Asana and Anthropic have pursued the same goals since the beginning,” says Paige Costello, Head of Product for AI at Asana.
Asana integrated Claude into their proprietary Work Graph® data model through collaboration in Anthropic’s Early Access Programs. The Asana Work Graph is a unique data model that captures work-related relationships, context, and information across an entire organization. This provides the necessary structure that allows AI to access the context needed to surface reliable, accurate insights.

Eric Pelz, Head of Technology for AI at Asana, emphasizes the importance of integrating AI into existing workflows, saying, “The most effective way to adopt AI across your team is in the context of your existing work and processes. Rather than redefining how you work from first principles, you can build on top of how you already collaborate, utilizing AI to remove bottlenecks, add helpful insights, or even preemptively escalate to get support.”
By combining Claude’s capabilities with the Work Graph’s understanding of organizational relationships and processes, Asana creates an intuitive platform that enhances team collaboration.
Integrating Claude’s capabilities into Asana’s core features
Asana AI leverages Claude for several key features, including:
- Smart workflows built with AI Studio: Build workflows with AI agents to pass off your team’s busy work
- Smart goals: Draft more effective goals and standardize them across your entire organization
- Smart chat: Surface insights and recommendations across work and tools to action work faster
- Smart status: Automatically draft status updates that identify risks, roadblocks, and open questions across projects, portfolios, and goals
- Smart summaries: Keep up with tasks, projects, or portfolios, and gain proactive insights to stay updated on your most important initiatives
AI features are integrated into Asana’s interface, making it easy for users to leverage Claude without disrupting their workflows.
Empowering 150,000+ companies with AI-driven productivity
Asana cultivates customer relationships as strategic partnerships, collaboratively shaping products that not only achieve Asana’s objectives but also lay the foundation for mutual long-term success.
This approach extends to their AI implementation, where they’re running beta programs to explore custom workflows, proactive insights, and process improvements.
Claude’s capabilities within Asana AI keep teams aligned and accountable through smart features like automated status updates, intelligent summaries, and personalized insights. This enables leaders to make data-driven decisions faster and adapt to changing circumstances more effectively.
The impact of these AI innovations is evident across Asana’s customer base. Thanks to their rapid pace of innovation, they’ve been able to deliver AI to many of their customers over the past year. One global media and entertainment company turned to Asana to streamline their workflows for roadmapping and planning projects. Thanks to Asana they’ve improved C-Suite escalations, smoothed work handoffs, and automated request routing to the right projects and processes.
Another customer, a leading outdoor advertising company, is exploring AI to transform their creative request process. With Asana AI they are able to triage requests, deliver tailored recommendations on ad designs, and streamline their ad creation process. This means more time for their teams to focus on what matters – being creative.
How AI impacts Asana’s business
Asana has achieved remarkable results for users by integrating Claude. AI features have increased goal clarity and productivity, and have helped reduce decision-making time for executives.
With Claude handling routine tasks and surfacing critical insights, users can focus on strategic work that drives their organizations forward. Asana is supporting a future of work where teams can maximize their creative and strategic potential by delegating tedious parts of their workflow to AI.
Future innovation with Anthropic
Asana’s partnership with Anthropic has accelerated their AI capabilities. Pelz shares, “What’s cool about AI now is doing things we thought would require years of engineering effort, in just a few weeks with a small team; it’s catalyzed how fast we can build features to help our customers.”
Asana is committed to pushing the boundaries of AI-powered work management. Costello says, “We’ve always had an ambitious destination, and knew the technology and tools would evolve along the way.”
By collaborating with Anthropic and leveraging Claude, Asana aims to redefine productivity and make teamwork effortless in the age of AI.
