Asana recently launched Asana AI Teammates, powered by Claude Opus 4.6 and Claude Managed Agents. We sat down with Arnab Bose, Chief Product Officer at Asana, to discuss his thoughts on collaborative agents and why Asana chose Claude as their model layer.
How does Asana think about the role of collaboration in AI agents?
Bose: The assumption in the market is that collaboration is a constraint on autonomy. We think that’s backwards. We’ve seen autonomous agents struggle with work-related tasks they’re given, not because the models aren’t smart enough, but because the agents lack the context to execute well.
The industry defaulted to individual-first because it’s the easiest problem to solve technically. What breaks at enterprise scale is coordination. AI actually increases the coordination tax. With an AI agent, a marketing manager can draft a brief in five minutes, but they still run into bottlenecks with rounds of reviews and syncing with a launch timeline that multiple teams depend on. When every person has their own AI assistant working independently, you create more fragmentation, not less. Collaboration is what makes real autonomy possible.

How do AI Teammates actually work within Asana? Walk us through the experience.
Bose: It’s designed to feel like adding a new team member, but one that’s fully onboarded on Day 1. An AI Teammate has its own Asana account, just like any other colleague. You assign it a task, @mention it in a comment, or trigger it through a workflow rule, and it goes to work.
Take our Campaign Brief Writer. A marketer creates a request with the objective and target audience. The AI Teammate picks it up, pulls relevant context and drafts a structured brief the team can review. What used to take days of back-and-forth becomes a fifteen-minute review cycle. The key difference is that AI Teammates don’t generate and disappear. They operate within the same project structure, permissions, and workflows your team already uses.
Building a custom AI Teammate doesn’t require engineering resources or technical expertise. You describe the role, give it instructions, and point it at the right projects. A compliance team can stand one up to review submissions against regulatory checklists. An HR team can build one to triage employee requests.
Why did Asana choose to build AI Teammates on Claude?
Bose: We evaluated available models carefully—AI Teammates uses a multi-agent architecture, and we use different models to accomplish different takes. The most important is the top-level agent responsible for coordinating a Teammate’s efforts, and here Claude stood out for the quality of its reasoning, particularly when it comes to understanding nuanced, context-rich work scenarios. Work management isn’t just about processing text. It requires interpreting goals, understanding dependencies between tasks, recognizing what’s blocking progress, and communicating clearly with the humans in the loop. By using different Claude models in the various subagents, we’re able to optimize for speed, reasoning power, or balance between the two—whatever it takes to move work forward.
We’ve been especially impressed by its ability to handle multi-step workflows, for instance, an AI Teammate that reviews an entire project’s task history, identifies patterns in what’s falling behind, and drafts a targeted status update with recommended next steps. That level of synthesis and judgment is what sets Claude apart. Claude Managed Agents removed a lot of the undifferentiated heavy lifting for AI Teammates. That let our product team stay focused on the things only we can build—enterprise-grade integration with how teams actually work in Asana.
Your team has been building on Claude for a while now. Were there capabilities in Claude that changed something you couldn’t have built a year ago?
Bose: We were early Claude adopters. In our experience, advancements in more recent models show that Claude excels at instruction following, with careful attention to detail that ensures our customer requests are followed to the letter and no further. This means that you can trust your AI Teammates won’t surprise you by going beyond what you ask. Claude is also the best trained model at using Agent Skills, and we’ve used Skills to dramatically cut development time for core features like document editing in Microsoft Sharepoint & OneDrive. By combining Claude with the data in Asana Work Graph, AI Teammates are able to go from very basic customer requests to surprisingly complete pieces of work.

Can you share a specific example of how an AI Teammate fits into a team’s regular workflow?
Bose: Cross-functional launches are inherently complex. Marketing, product, engineering, and enablement are all working toward the same date. The coordination overhead is massive.
The Launch Planner AI Teammate takes on that coordination layer by living inside the workflow. It monitors progress across workstreams, flags dependencies, reports on status, and proactively surfaces what needs attention. Now the human program manager goes from spending hours stitching together spreadsheets to reviewing a structured summary and making decisions.
“By using different Claude models, we’re able to optimize for speed, reasoning power, or balance between the two—whatever it takes to move work forward.”
Anthropic: CIOs are worried about agent sprawl: too many bots, no visibility, unpredictable costs. How should enterprises be thinking about governance?
Bose: That concern came up in nearly every early enterprise conversation. CIOs told us they had dozens of point-solution bots scattered across departments. There’s no single view of what the AI was doing, and nobody could answer “what happens if something goes wrong?”
Three principles shaped our approach. First, admins control whether users can access AI Teammates, and users control which ones are active, what they access, and what actions they take. Second, every action is recorded in task history, so it’s visible and auditable. And finally, customer data is never used to train models, so you don’t need new governance policies to use AI Teammates.
Anthropic: Where should an agent act on its own, and where should it always come back to a human?
Bose: Our principle is that AI Teammates should be autonomous on execution, but humans own the decisions. Drafting a brief, triaging requests, flagging compliance gaps — that’s execution work the AI Teammate handles on its own. When there’s a judgment call, it surfaces the decision to a human with the context they need. Teams can adjust how much autonomy an AI Teammate has based on the stakes involved.
Anthropic: What’s the vision for where AI Teammates go from here?
Bose: Over time, we see AI Teammates becoming more capable across complex multi-step and multi-app workflows, learning from team patterns, and proactively identifying opportunities to move work forward by integrating with additional applications that Enterprises use. And we’re going to make them even smarter by using Agent Skills to extend and systematize the work that Teammates are able to do. The vision is that people spend their time on the creative, strategic, high-judgment work that drives the business. Not AI that replaces people, but AI that works alongside them as a true teammate.

We’re upgrading our smartest model. The new Claude Opus 4.6 improves on its predecessor’s coding skills. It plans more carefully, sustains agentic tasks for longer, and features a 1M token context window.
“The vision is that people spend their time on the creative, strategic, high-judgment work that drives the business. Not AI that replaces people, but AI that works alongside them as a true teammate.”

