Case study | Claude Platform

ASAPP brings human-level AI to customer service with Claude

Industry:
Software
Company size:
Small
Product:
Claude Platform
Location:
North America

25-40% improvement

in core business metrics vs other AI models

61 languages

supported without additional training

ASAPP leverages Claude to power AI-driven customer service solutions—enabling businesses to deliver efficient, personalized help that enhances the customer support experience.

With Claude, ASAPP:

  • Saw a 25-40% improvement in core business metrics compared to other AI models
  • Eliminated the need for sensitive data redaction pipeline by using Claude in Amazon Bedrock
  • Enabled more natural interactions in automated customer service
  • Improved customer satisfaction through contextual conversations

Meeting growing customer service demands securely

ASAPP has worked to transform contact centers using AI for over a decade. ASAPP’s journey to Claude followed limitations with their initial foundational AI provider. Using this provider’s models required implementing complex processes to identify and remove sensitive information before sending requests over the public internet—then reinserting that information into responses.

“This redaction process introduced errors that impacted the quality of our AI interactions,” explained Michael Griffiths, Senior Director, Data Science at ASAPP. “The modified text made it harder for the AI to reason correctly and generate appropriate responses.” This challenge was particularly acute in customer service, where accurate handling of personal information is crucial.

Choosing Claude for security and reliability

The search for a more secure solution led ASAPP to Claude in Amazon Bedrock. Nirmal Mukhi, VP of AI Engineering at ASAPP, said, “A key advantage of accessing Claude in Amazon Bedrock is the enhanced security. Our requests never traverse the public internet and are encrypted end-to-end. We can handle sensitive customer data without compromise, which is essential for our enterprise clients.”

Claude’s alignment capabilities also emerged as a crucial differentiator. Gabe Maggiotti, Director of Machine Learning Engineering at ASAPP, said, “We have experienced that Anthropic has better alignment.” Where other AI models might ignore instructions or make problematic assumptions, Claude adheres to defined parameters.

Alignment matters because ASAPP allows companies to instruct GenerativeAgent on how to help solve customer problems. Claude makes that task easier by obediently following instructions from business users and engaging customers naturally with clarifying questions when GenerativeAgent needs more information.

Delivering measurable business impact

The switch to Claude in Amazon Bedrock has significantly improved ASAPP’s GenerativeAgent. Compared to other AI models, Claude delivers a 25-40% boost in key business outcomes in production, varying by use case.

For businesses using ASAPP’s platform, the impact extends beyond metrics. ASAPP can assure their enterprise customers that sensitive information remains protected by leveraging AWS PrivateLink for private API access and benefiting from Amazon Bedrock’s no-data-retention policy. “We can pass these guarantees on to our customers, making them more comfortable with us as a provider,” said Mukhi.

Transforming the customer experience

The experience represents a fundamental shift in automated service for end customers. Mukhi noted, “As humans, we’re used to speaking with automated systems in certain ways. We expect a very rigid, menu-driven system.” However, ASAPP’s GenerativeAgent solution, powered by Claude, changes this paradigm entirely.

Customers quickly transition from terse, command-like interactions to full, natural conversations within just a few exchanges. The platform maintains context throughout conversations, meaning customers don’t have to repeat information. The interaction quality is so convincing that customers often ask mid-conversation if they’re speaking with a real person, and saying “thank you” to GenerativeAgent at the end.

The future of AI-powered customer service

While technology advances rapidly, ASAPP recognizes that organizational adoption takes time, creating a business process transformation involving millions of people requires careful, thoughtful implementation. “Claude fundamentally changes what’s possible in automated customer care,” explains Griffiths. “The ability to have nuanced, context-aware conversations through secure enterprise channels opens up entirely new possibilities for how companies and customers interact.”

Through their partnership with Anthropic, ASAPP isn’t just automating interactions, but entirely reimagining them. Their vision is a future where customer service roles evolve to focus on higher-leverage, uniquely human skills while AI handles routine conversations with unprecedented efficiency and humanity. As each natural, trust-building interaction demonstrates, they’re not just transforming technology—they’re transforming how millions of people experience customer service.