Case study | Claude Platform

Assembled transforms support operations with Claude

Industry:
Software
Company size:
Small
Product:
Claude Platform
Location:
North America

20% increase

in customer satisfaction while decreasing support spend

50% reduction

in escalations

Assembled relies on Claude for Assist, their omnichannel AI agent and copilot. Their holistic support operations platform enables industry leaders like Brooks, Warner Brothers, Robinhood, and Stripe to deliver great support at scale, coordinating humans in partnership with AI agents.

With Claude, Assembled Assist:

  • Increased customer satisfaction by 20% while decreasing support spend
  • Achieved over 50% reduction in escalations
  • Improved cases solved per hour by more than 30%
  • Automated over 50% of cases while maintaining 90%+ customer satisfaction
  • Switched to Claude in 20 minutes during a critical outage

Meeting modern support challenges with AI

Modern support teams face a challenge: how to deliver personalized, high-quality service at massive scale. The founders of Assembled encountered this challenge firsthand while building support systems at Stripe. “In the early days of Stripe, Patrick & John [Collison] would have people over to their apartment to do support tickets on rotation,” said John Wang, co-founder at Assembled. “There’s this perception that support is a cost center—yet every great company starts with this type of customer obsession. We’ve found over the years that it’s a uniquely difficult problem to scale great support, as a business succeeds and gets more complex.”

Assembled recognized that truly effective support requires thoughtful coordination between AI and human agents, while many competitors focus solely on automation and deflection. Wang notes, “A lot of new players are oversimplifying the support problem. They throw AI agents in the mix and think that will solve everything. We deeply understand the inner workings of customer support. Instead of deflecting low value, low complexity work, we’ve focused on building systems to better resolve so-called Tier 2+ complexity issues—issues that require analysis, actions, and empathy. Some of these issues can be automated end-to-end, and others involve giving human agents AI superpowers. Whatever it takes to result in a great customer experience.” Assembled’s deep understanding of support operations led them to build a product that goes beyond simple automation. Instead of replacing human agents, Assembled Assist coordinates AI and human efforts to deliver better customer experiences while reducing costs and complexity.

Why Assembled chose Claude

Assembled selected Claude for its superior reasoning, reliability, and natural conversational tone. These qualities were tested during a critical competitor outage, when Assembled needed to quickly switch their platform to maintain service for their enterprise customers. “We moved all LLM workflows over to Claude in real time, which was huge for us because we could ride out a five to six hour outage without disrupting our customers,” said Wang. “Claude performed so well that we’re reevaluating our entire model infrastructure. The reasoning capabilities are significantly better, and the conversational tone feels much more natural even out of the box.”

Assembled discovered Claude’s value for internal operations beyond customer support applications. Wang said, “When we were using Claude internally, we used it extensively to help train our sales team on our product. Early on, our sales team was using the Claude Slack bot to answer product questions during sales calls. This was so effective that we now offer all employees a monthly LLM budget—they can choose any AI model, but many prefer Claude for its natural, empathetic interactions.”

The team leveraged a sophisticated evaluation system to measure AI model performance. Every support agent response goes through the evaluation system, creating a golden dataset for comparison. When agents modify AI-generated responses, the system analyzes these changes to continuously improve accuracy. This approach helped achieve dramatic improvements—for one major customer, accuracy jumped from 62% to 90% across hundreds of categories.

How Claude powers intelligent support operations

Assembled Assist uses Claude to enhance support through:

  • Dynamic ticket categorization using meta-prompting that adapts to each customer’s unique taxonomy
  • Intelligent routing between AI and human agents based on case complexity and customer sentiment
  • Multi-model architecture enabling seamless failover during outages
  • Real-time response generation and enhancement
  • Secure failover architecture for enterprise reliability

Transforming support for leading brands

Assembled’s impact goes beyond automation metrics—they’re fundamentally changing how support teams operate. Wang said, “Even the leading AI companies still use human agents for their own support. The key insight isn’t replacing humans, but transforming how they work. We’re focused on identifying which tasks AI should handle, how to escalate effectively, and where human expertise adds the most value.”

Their approach has gained traction with industry leaders. For these companies, maintaining high-quality support while scaling globally isn’t just about efficiency—it’s crucial for brand reputation and customer loyalty.

  • A leading consumer software company: In just the first two weeks of using Assembled Assist, they saw material improvement in both average handle time per case and CSAT. They plan on automating at least 25% of all support tickets as part of a company-wide growth push.
  • Thrasio: Automates over 50% of support tickets with Assembled Assist, which led to nearly $2m in cost savings and a 50% decrease in full resolution time.
  • Honeylove: Saw massive productivity and efficiency benefits after just 5 months using Assembled Assist – solves per hour increased by 54%, escalations decreased by 20%, and CSAT for AI-powered responses increased by 18%.

Building the future of AI-enhanced support

Assembled is developing features to help companies deploy the right resource at the right time, using Claude 3.5 Sonnet for complex reasoning tasks and Claude 3 Haiku for high-speed operations. Their platform analyzes the skills required for different types of issues and automatically routes cases to the optimal handler—whether that’s an AI agent or a human with specific expertise.

Wang concludes, “We’re not just playing a deflection game, because support is more complicated than that. It’s also time-consuming and expensive work, especially at a global scale. We’re building something that actually powers better, faster work for support teams and their customers; for example, we’re working on leveraging LLMs to take language barriers out of the global support delivery. Through their work with Anthropic, Assembled aims to make this vision a reality—transforming customer support from a cost center into a strategic advantage that builds stronger relationships between companies and their customers.