Case study | Claude Platform

How Atlassian builds AI agents teams can trust with Claude and Google Cloud

Industry:
Software
Company size:
Large
Partner:
Google
Location:
Australia

5 million+ agents executed

in customer business workflows each month

Millions of users on Rovo Chat

with Claude as a base agent model

Atlassian makes the software that teams use to plan, build, and ship their work together, including Jira, Confluence, and more than 20 other products used by over 350,000 customers worldwide. AI is now built into everything Atlassian ships, and customers are asking it to take on more of the real work itself. Claude handles the most complex and long-running of that work, on a platform built with Google Cloud.

At Atlassian, Claude helps power:

  • More than 5 million AI agents running in customer business workflows each month
  • Rovo Chat, its in-app assistant used by millions, with Claude as a base agent model
  • Rovo CLI, the primary experience for developer AI
  • Rovo Max, an early-access mode of Rovo Chat, which plans, reasons, and executes across Atlassian tools taking on complex work.
  • Rovo Studio, which uses a variety of models, including Claude (Opus 4.8 and Sonnet 4.6) for low code/no code agents and automations

The challenge

Agents customers trust with work that matters

Chatting with an AI assistant, asking it to summarize a thread or draft an update, still leaves the work to a person. Atlassian’s customers want to hand that work to a trusted and capable agent instead: reviewing incoming contracts as a first line of defense, triaging support tickets, and surfacing new sales leads.

Handing an agent that kind of consequential, repeatable work raises a higher bar than chat. The agent has to use Atlassian’s own capabilities from inside the product itself, the way a person does, in order for the business to trust the result. “We’re good at building UIs for humans,” said Sherif Mansour, Head of AI at Atlassian. “The next muscle is making sure those capabilities are usable by agents as well. How do I make sure agents are an equivalent customer of our software?”

Trust is hardest to earn where the work is most valuable: complex, long-running tasks where a wrong answer compounds the longer an agent works. It only gets harder as Atlassian opens more of its surface to agents, across hundreds of AI capabilities in more than 20 apps, and trust hinges on how they are deployed, what they can access, and what they return. Until agents earn it, customers won’t hand them the work worth automating. “Scale, complexity, and trust seem to be the three biggest themes that keep coming up over and over again,” Mansour said.

Claude on Google Cloud
Claude on Google Cloud

Build advanced AI agents with Claude on Google Cloud.

Read more

The solution

Putting Claude behind the hardest work

Atlassian put Claude behind the workloads where the cost of a wrong answer is highest. For its reasoning tiers, Claude stood out for consistent instruction-following, strong long-context handling, and dependable tool orchestration.

“We prioritize reliability in enterprise workflows,” Mansour said. “The Claude models are better at following complex instructions consistently and handling larger amounts of context without losing important details, especially where quality and trust matter a lot.”

That work shows up first in Rovo Chat, the in-app assistant that helps customers move work forward inside Jira, Confluence, and the rest of the suite. Rovo Chat serves millions of users with Claude as one of its models, choosing the right tools and skills from among the thousands Atlassian has exposed. Claude also powers Rovo CLI, Atlassian’s primary developer AI experience, and is also behind Rovo Max—a mode of Chat in early access—that takes a goal rather than a task and works until it reaches it. To do that, Rovo Max draws on Teamwork Graph, Atlassian’s connected map of the billions of objects that span a customer’s apps, and runs inside a managed environment where admins control its packages and network access. Many of Atlassian’s customers are also software and IT teams, and Claude handles their code review and code generation, work that often calls for reading across large repositories. Some go further and hand a Jira ticket straight to a Claude-powered agent that picks up the work and carries it out.

Inside Atlassian, the same kind of work runs on Claude Code. It’s used heavily across engineering, and a recent pilot extended it to non-technical teams, where product managers and designers used it to prototype, commit small code changes, and build custom internal apps.

An open platform, built on Google Cloud

Claude runs on the internal AI platform Atlassian built to serve models across its products. At its center sits an AI model gateway built on Gemini Enterprise Agent Platform (formerly Vertex AI) as the primary routing path, managing and interconnecting AI workloads across providers. Atlassian scales that framework on Google Kubernetes Engine alongside Google Cloud’s GPUs and TPUs. “In the world of AI, you cannot use one tool for everything,” Mansour said. “Working with Google Cloud and Anthropic gives us the ultimate enterprise toolbox to automatically route the right workload to the right model at the perfect time.” When a team builds a new capability, it writes its own evaluations, benchmarks models on quality and cost, and deploys whichever performs best.

Atlassian moved the platform behind its high-volume custom agents to Google’s Gemini Flash family. “We have significantly reduced operational costs for our customers running continuous AI workflows on our platform,” Mansour explained. “By using Gemini and Claude through Google Cloud, we hit a rare trifecta: costs dropped, quality improved, and latency remained optimized.” Gemini Flash is now the default for those general-purpose customer agents, while Claude carries the complex, long-running work. When vendors retire models, the team swaps in newer ones without re-architecting. “A long-term roadmap in the world of AI is probably no more than three months these days,” Mansour said. “What’s most important for all organizations is how do you have your teams empowered with a set of tools to respond to change quickly.”

Choosing the right Claude model
Choosing the right Claude model

Learn when to use Haiku, Sonnet, or Opus to get better results and stay inside your rate limit. A practical guide to picking the right Claude model.

“By using Gemini and Claude through Google Cloud, we hit a rare trifecta: costs dropped, quality improved, and latency remained optimized.”
Sherif Mansour Head of AI, Atlassian

The outcome

Millions of agents, and one that made its own video

More than 5 million agents ran in customer business workflows in a single month, a figure that keeps climbing as customers drop agents into more loops across their workflows. Claude drives the most complex of those experiences.

What that looks like in practice came through in an internal Rovo Max demo. Someone handed the agent a Jira board and asked it to “create me an Instagram reel” for everything the team had shipped. It had no access to Instagram and no built-in way to make a video. The agent read the board, used Teamwork Graph to follow the linked context, and pulled in connected Figma designs and Google Docs. It found libraries to generate video, wrote its own script, and produced a reel with the right announcements, stopping only where it needed an Instagram account, which a human provided. “All of that is powered by Claude,” Mansour said.

Where Atlassian takes this next rests on two problems it wants to keep solving for customers: their workflows and their context. The workflows already exist. “Our customers run billions, with a B, of workflows in Jira and Confluence,” Mansour said, and the opportunity is finding the steps inside them where an agent can deflect a ticket, surface a lead, or cut the time a task takes. Context is the more durable problem, and the one Teamwork Graph is built to solve. “If you assume that every customer, including ourselves, has access to more and more intelligence every year, and the cost also drops at the same time, then what is the most sustainable differentiation any company can have?” Mansour asked. “It’s just the context. It sounds like an abstract term, but the context is really just the knowledge they have everywhere.”

“The Claude models are better at following complex instructions consistently, especially where quality and trust matter a lot.”
Sherif Mansour Head of AI, Atlassian