Case study | Claude Platform

Attention automates sales operations and accelerates revenue with Claude

Industry:
Software
Company size:
Small
Product:
Claude Platform
Location:
North America

1.6 million hours of admin work automated

freeing sales reps to focus on closing deals

Up to 40% improvement in win rates

reported by Attention customers whose sales teams trust Claude-generated outputs for coaching scores, CRM data, and follow-up emails

Introducing Claude Opus 4.6
Introducing Claude Opus 4.6

We’re upgrading our smartest model. The new Claude Opus 4.6 improves on its predecessor’s coding skills. It plans more carefully, sustains agentic tasks for longer, and features a 1M token context window.

Cowork
Cowork

Give Claude access to your local files and let it complete tasks autonomously. Agentic capabilities for non-technical knowledge work.

Read more

Sales reps spend a surprising portion of their day not selling. After every call, there are CRM fields to update, follow-up emails to write, notes to log. For organizations running thousands of calls, that accumulated burden becomes a serious drag on revenue. Attention set out to change that by building a platform of AI agents that automates the full administrative layer of sales. Not just transcription, but action.

With Claude, Attention achieved:

  • 10+ hours per week saved per rep on manual tasks
  • 90% of post-call administrative work automated with near-human accuracy
  • Up to 40% improvement in win rates, driven by AI outputs teams trust enough to act on in live deals
  • 5x coaching efficiency improvement at AI healthcare leader Abridge
  • Core scoring pipeline integration in under two weeks
  • Engineering time shifting from output cleanup to new feature development

The challenge: Moving beyond transcription for sales calls

The technical bar for an AI-powered sales platform is higher than it first appears. Transcription is easy. Reliable, nuanced sales intelligence is not.

Attention’s platform evaluates calls against strict qualification frameworks like MEDDIC (Metrics, Economic Buyer, Decision Criteria, Decision Process, Identify Pain, Champion) without hallucinating details or producing advice too generic to act on. It analyzes patterns across thousands of conversations to surface why deals were lost to a specific competitor last quarter. “We realized early on that just transcription was not enough,” said Stewart White, VP of Growth at Attention. “Sales teams did not need more text; they needed action.”

And because Attention automates customer-facing communications like follow-up emails, every output has to match the quality and tone of a skilled sales rep. If it doesn’t, reps won’t use it, and none of the downstream revenue gains materialize.

The model also had to handle scale: “We needed a model with a massive context window that didn’t degrade in performance as data volume increased,” said White. “We wanted to build a system that could not only hear a conversation but understand the nuance of sales methodologies, identify churn risks before they happened, and autonomously update a CRM like a top-tier sales rep would.”

Why Attention selected Claude

Attention tested several leading models before choosing Claude as the reasoning engine of the product. The deciding factor was tone. Sales communication lives or dies on trust, and AI-generated outputs that sound robotic simply don’t get used. “In sales, tone is everything,” said White. “Claude was the only model that consistently produced warm, empathetic, and human-sounding outputs right out of the box. Whether it is drafting an email or giving feedback to a rep, Claude avoids the robotic syntax that plagues other LLMs. This human quality was non-negotiable for winning the trust of our users.”

Sales interactions are full of subtext: a prospect who says “we’re evaluating options” means something different than one who says “we’re not in a position to move forward this quarter.” Claude consistently outperformed alternatives in understanding intent, evaluating calls with the sophistication of a seasoned manager rather than a pattern-matching algorithm. And because Claude follows complex system prompts precisely, Attention’s engineering team could support a wide variety of sales tasks without building separate pipelines for each one.

Implementation confirmed the fit. The team integrated all three Claude models (Haiku, Sonnet, and Opus), selecting the right one for each task based on complexity and latency requirements. Attention integrated Claude into their core scoring pipeline in under two weeks, and the model’s steerability meant engineers spent less time cleaning up outputs and more time shipping features.

How Attention’s platform uses Claude as its reasoning engine

Attention built the agent architecture, orchestration logic, CRM integrations, and the routing system that connects across 200+ integrations. Claude serves as the reasoning engine within that architecture. “Attention built a powerful AI sales platform,” said White, “and Claude’s reasoning capabilities are what make the intelligence layer exceptional.”

The platform’s AI agents can handle virtually any request a sales team might have. Sales leaders use Attention to ask complex questions like “Generate a report on why we lost deals to Competitor X last quarter” or configure automated triggers that surface churn risk before it becomes a lost customer. Individual contributors use it to remove the repetitive work from their day: Claude analyzes call transcripts to fill CRM fields in Salesforce or HubSpot, then drafts follow-up emails that reference specific pain points from the conversation.

The platform also routes intelligence across teams based on what Claude finds in conversations. When Claude detects a sentiment or keyword that signals churn risk, it triggers an alert to the Customer Success team. When a customer mentions a feature gap, the system extracts that snippet and routes it to the product team’s tracking system. Rather than relying on fixed keyword rules, Claude interprets the conversation and Attention’s platform routes the result.

“Attention isn’t just a tool; it’s a fundamental operating layer,” one VP of Sales told the team. “The intelligence generated is so good I don’t even have to listen to the calls to precisely understand the state of our pipeline.”

From time saved to deals closed

Attention estimates that it’s now automated more than 1.6 million hours of admin work, or about 20 minutes of admin for each client interaction. Ninety percent of post-call administrative work is now handled automatically, with accuracy customers describe as near-human.

The more meaningful measure is what that accuracy enables downstream. When a coaching score is reliable, managers use it, reps improve, and win rates go up. When a follow-up email is well-calibrated, reps send it, and deals progress. Attention customers report up to 40% improvements in win rates—outcomes that run directly through the quality of Claude’s outputs. AI Healthcare leader Abridge saw 5x improvements in their coaching efficiency. Engine’s go-to-market team is collectively saving over 250 hours per week. These results depend on the reasoning layer being good enough that sales teams trust it in live deals.

Claude’s steerability also had a direct impact on Attention’s own development velocity. Because the model handles complex instructions well, engineers say they spend significantly less time writing code to clean up AI outputs and more time building new capabilities.

Building autonomous sales ops workflows

Attention is expanding into a new generation of autonomous agents, ones that go beyond analysis to actively participate in workflows. That means proactively scheduling meetings, researching prospects before calls, and helping reps practice objection handling through AI-powered role-play.

“As Anthropic makes advancements in inference speed and context window size, Attention will be there to translate those technical gains into wins for our customers,” said White. “We view Anthropic as a core infrastructure partner in our mission to automate the sales stack.”

‍

“Claude’s reasoning capabilities are what make the intelligence layer exceptional.”
Stewart White VP of Growth, Attention