Case study | Claude Enterprise

Audience Strategies expands the electronic music industry's policy influence with Claude

Try Claude
Contact sales
Industry:
Entertainment
Company size:
Small
Product:
Claude Enterprise
Location:
Europe
3 months to 4 weeks
report creation timeline compression
30% more topics
covered vs previous reports

Read more
Next

Video caption
Next

Read more
Next

Video caption
Next

Prev
Next

Audience Strategies partners with the Night Time Industries Association (NTIA) to produce the annual "State of Electronic Music" report, which documents the cultural and economic impact of the UK's £2.4 billion electronic music sector.

With Claude, Audience Strategies:

  • Compressed their report creation timeline from 3 months to 4 weeks
  • Reduced interview preparation and analysis from 2 hours to 25 minutes per interview
  • Covered 30% more topics compared to previous reports
  • Shortened their writing phase from 4 weeks to just a few days

Breaking through the barriers of manual research

Creating the annual "State of Electronic Music" report—which documents the UK's £2.4 billion electronic music sector for policymakers—required Audience Strategies to process dozens of interviews and hundreds of thousands of words manually. This exhausting approach left the research team too drained to advocate for their findings effectively.

"Our past approach required hundreds of hours of work, making it hard to justify commercially despite the report's importance," said David Boyle, founder of Audience Strategies. "By the end of the report creation process, we lacked the energy for the crucial advocacy phase after publication, limiting its impact."

Selecting Claude for research excellence

After evaluating multiple AI models, Audience Strategies chose Claude for its superior ability to handle complex research tasks. Boyle said, "Claude feels smarter in ways that matter to our work—researching, thinking, making decisions, and understanding the world. "With Claude, I rarely need to explain anything. It just works.”

The decision came down to three factors:

  • Extensive context window: Claude allowed the team to process entire interview transcripts without artificial constraints. "We can input vastly more information—more interview transcripts, strategy documents, and research pieces," Boyle noted.
  • Claude Projects: Shareable projects with live-linked knowledge files to the latest version of Google Docs enabled seamless collaboration across their distributed team.
  • Natural writing style: The output quality felt genuinely human rather than artificially structured.

How Claude powers comprehensive industry analysis

Audience Strategies integrated Claude into their research and writing workflow, transforming how they create the annual electronic music report.

For interview processing, the team uploads transcripts from otter.ai to dedicated Claude projects, then through a series of prompts Claude:

  • Generates high-level summaries of key takeaways
  • Categorizes insights according to report sections (economic impact, cultural significance, policy challenges)
  • Extracts powerful quotes that capture unique perspectives
  • Identifies emergent themes across multiple interviews

"Claude helped us uncover a previously unexplored therapeutic dimension of electronic music," Boyle shared. By connecting comments about neurodiverse communities gravitating toward electronic music with discussions about sound system experiences, Claude uncovered insights that led to new research initiatives exploring how specific BPM ranges may create uniquely supportive environments for neurodiverse individuals.

The team maintains their "CEO method"—Check, Edit, and Own every piece of AI-generated content. Boyle emphasized, "We stand by everything in the report. If there's a mistake, that's on us, not on AI."

For collaboration, Claude Projects improved how the five-person team works across the UK and Australia. Claude allows team members to access shared knowledge bases, with all source materials live-linked from Google Docs. This eliminates version control issues and ensures everyone works from the same dataset.

Amplifying impact across the electronic music ecosystem

The Claude-enhanced report has achieved unprecedented policy influence. The current edition has been directly cited in three local authority nightlife strategy documents and referenced in parliamentary discussions on cultural spaces—a level of governmental engagement the team had never seen before.

This impact stems from the report's expanded scope and diversity. "We interviewed about 25 people, and extracting the right insights from all those transcripts simply wasn't possible without Claude," explained Rufy Ghazi, Music Research Lead at Audience Strategies and a DJ with a decade of industry experience. Claude's ability to process and synthesize hundreds of thousands of words enabled the team to include more diverse voices than ever, particularly from underrepresented communities and emerging scenes.

Michael Kill, CEO of the NTIA, notes that this broader representation gives the report additional credibility with policymakers. "The report now truly represents the full spectrum of the electronic music ecosystem," he said, making it a more powerful tool for advocacy.

Beyond creating a better report, Claude has transformed the team's capacity for sustained impact. "The 2025 project wouldn't have been completed without Claude, given our late start and compressed timeline," Boyle confirmed. But more importantly, the team now finishes with energy to spare. "We're now much more effective advocates for the report and its findings," Boyle explained. "We have the capacity to engage with policymakers, speak at industry events, and work directly with stakeholders to implement recommendations."

Building the future of cultural documentation

Audience Strategies envisions a future where AI democratizes high-quality research and storytelling across underrepresented sectors and communities. Boyle explained, "Industries and communities that historically lacked resources for professional research can now tell their stories with unprecedented depth and authority."

As Claude's capabilities evolve, the team anticipates even more sophisticated applications. They look forward to incorporating historical material from previous report editions for longitudinal analysis of how the industry evolves over time. They also expect Claude to help identify gaps in their research proactively, suggesting missing perspectives based on its understanding of the electronic music ecosystem.

"This approach represents the future of industry research and cultural documentation—not replacing human expertise but amplifying it to create more inclusive, insightful, and impactful storytelling," Boyle concluded. For the UK electronic music industry—and countless other cultural sectors waiting to tell their stories—this AI-enhanced approach to research and documentation offers a powerful new voice in shaping public understanding and policy.

Next

Video caption
Next

Prev
Next