Case study | Claude Platform

Augment unlocks complex codebases with Claude on Google Cloud

Industry:
Software
Company size:
Small
Product:
Claude Platform
Partner:
Google
Location:
North America

4-8 months to 2 weeks

project timeline acceleration

Weeks to 1-2 days

developer onboarding acceleration

Augment Code uses Claude on Google Cloud to transform how developers understand and work with sophisticated codebases. It gives enterprises an AI expert that understands their software systems and helps teams navigate code confidently.

With Claude on Google Cloud, Augment has:

  • Reduced project timelines from 4-8 months to 2 weeks for one enterprise customer
  • Accelerated developer onboarding from weeks to 1-2 days
  • Processed millions of lines of code across hundreds of customer codebases
  • Implemented secure protocols with SOC 2 Level 2 certification

Bringing expert-level AI to complex software

Augment builds AI-powered software development tools that help teams work with enterprise systems like networking platforms, databases, and storage infrastructure. Current AI coding tools have limitations that might explain their modest adoption among expert developers. Augment takes a different approach. “Building an AI that’s a novice with your software isn’t valuable,” said Scott Dietzen, co-founder at Augment. “We wanted to create an AI that becomes an expert in your codebase.”

Breaking down barriers to understanding complex software

Enterprise software teams must navigate codebases with millions of interdependent lines of code, where every change can have far-reaching impacts. Igor Ostrovsky, CTO and co-founder at Augment, said, “You can’t write a line of code without understanding that context. We built an AI system that combines large language models with deep knowledge of an organization’s code, enabling developers to write, document, debug, and maintain software more efficiently.”

Why Augment chose Claude on Google Cloud

After testing multiple AI models, Augment selected Claude on Google Cloud for three main reasons:

Augment found Claude’s code understanding capabilities particularly valuable. Dietzen said, “Sonnet has abilities beyond other code models.” “We switched our production site to Claude in a weekend based on the quality.” The team regularly tests available models using contractors who work on real-world code tasks, with Claude consistently performing well.

Another important factor was security. Augment implemented a system requiring users to verify access before viewing any codebase. Combined with SOC 2 Level 2 certification and Google Cloud’s infrastructure, this helps Augment protect customer data. “Everything stays inside Google Cloud,” explained Guy Gur-Ari, Chief Scientist at Augment. “This makes our security story very clean and simple to explain to users.”

Infrastructure reliability also influenced their decision. Ostrovsky said, “Google’s core cloud services are stable—no networking or DNS issues. With Google Cloud, we can adapt quickly to changes.” Their implementation uses several Google Cloud services for model experimentation.

How Claude transforms software development

Augment combines Claude with five to six other AI models to enhance development through:

  • Contextual Code Understanding: Developers can chat with their codebase to quickly comprehend new areas
  • Impact Analysis: The system evaluates potential changes across the entire codebase, identifying risks and dependencies
  • Intelligent Code Reuse: Instead of generating new code, the system suggests existing libraries
  • Documentation Generation: AI assistance for creating and maintaining technical documentation
  • Change Propagation: When developers modify code, the system identifies all related areas needing updates, from databases to APIs and documentation

Delivering measurable impact

Claude on Google Cloud has significantly improved development team workflows at Augment. Gur-Ari shares, “Tasks that would take weeks for a developer to learn can now be completed in a day or two.” This efficiency is demonstrated by real results—one enterprise customer finished a project in two weeks that their CTO had initially estimated would take 4-8 months.

The technology is also valuable during critical incidents. Dietzen explained, “During a 2:00 AM outage, you can ask our chat about the issue and immediately get oriented toward the solution. You can trust the answer because the AI understands how all the components interconnect.”

Building the future of AI-augmented development

Augment envisions a future where AI transforms software development by elevating—not replacing—human developers. Dietzen said, “Our vision from the outset was to augment, not replace human software engineers. Humans have a deep understanding of how software should evolve to meet business needs. We want to accelerate development by removing the technical barriers that slow teams down.”

Augment is a leader for this transformation in software development through their partnership with Anthropic and Google Cloud. “We’re pushing the state of the art on AI capabilities,” said Ostrovsky. “We’re building agents that can accomplish larger tasks independently while gaining deeper understanding of organizational knowledge and data.” By making their platform available to all developers while maintaining enterprise-grade security, Augment aims to give every software team the power to work at the speed and scale previously possible only at the world’s largest tech companies.