Case study | Claude Platform

Aura Intelligence enhances decision intelligence with Claude in Amazon Bedrock

Industry:
Software
Company size:
Small
Product:
Claude Platform
Partner:
AWS
Location:
North America

94% accuracy

in overall classification tasks

2-3 months to 30 min

title classification time reduction

Aura Intelligence is an AI-driven platform for Organizational Decision Intelligence (ODI). Aura uses Claude in Amazon Bedrock to transform billions of workforce data points into a trusted foundation for smarter decision-making for management consulting, private equity firms, and hedge funds delivering precise insights for critical business decisions.

With Claude in Amazon Bedrock, Aura:

  • Achieved 94% overall classification accuracy, with 100% accuracy in tech, finance, and medical sectors
  • Reduced title classification time from 2-3 months to a 30-minute automated process
  • Lowered unclassified data rates to under 8% across industries
  • Processes and analyzes over 200 million titles and industry pairings across multiple languages

Meeting the workforce analytics challenge

Aura Intelligence helps analyze insights on hiring trends, skills evolution, workforce dynamics, and competitor benchmarks. Their initial system struggled with a fundamental challenge: making sense of job titles and roles across different industries and languages. Without AI capabilities, they relied on basic manual lookups and fuzzy matching to categorize roles. This manual approach couldn’t capture crucial industry context. For example, a Vice President at a bank typically holds a mid-level position, while the same title in tech indicates senior leadership. With 200 million titles and industry pairings to analyze, plus data in multiple languages, Aura needed a more sophisticated solution.

Choosing Claude for superior accuracy and seamless integration

After evaluating multiple AI models, Aura selected Claude in Amazon Bedrock for its superior accuracy and contextual understanding. “We ran four different models across competitors, and with Claude we had close to 94% accuracy,” said Setareh Lotfi, technical leader at Aura. As a startup with limited engineering resources, they valued Claude’s ability to deliver high performance without extensive fine-tuning. “We don’t have as much engineering power these days. Something out of the box that solves the problem and doesn’t need too many contexts and fine-tuning—that was the biggest evaluation gap,” said Lotfi.

The accuracy was impressive in key industries, with Claude achieving 100% accuracy in tech, finance, and medical sectors. This enabled Aura to lower their unclassified data rates to under 8% across industries, a crucial metric for customers making significant financial decisions based on their insights.

Maximizing AI capabilities with Amazon Bedrock

The Amazon Bedrock integration provided significant technical advantages through its seamless connection with Aura’s existing AWS infrastructure. Lotfi said, “We were already using AWS services, particularly SageMaker for our data science stack. Having Bedrock align with our existing tools reduced development complexity and enabled better collaboration between our data science and engineering teams.”

Amazon Bedrock’s model customization and prompt management capabilities were essential for their role mapping project. The platform allowed them to fine-tune foundation models on their proprietary datasets without managing additional ML infrastructure. “We do classifications across locations—from different metropolitans to different zip codes. Tying it down to smaller data subsets for user interaction has been crucial,” said Lotfi.

The integration also optimized their technical operations through prompt caching and vector search capabilities. With automated scaling and pay-per-use pricing, Aura could efficiently expand their multilingual content classification while maintaining accuracy across languages. Since everything stayed within the AWS infrastructure, they maintained robust security while scaling their AI capabilities.

How Claude powers intelligent workforce analysis

Aura has transformed their ML pipeline from a traditional structure requiring multiple specialists to an efficient system where a single engineer can manage the entire process. Their solution now handles:

  • Title classification across industries with context preservation
  • Automated report generation
  • Anomaly detection in workforce trends
  • Sentiment analysis of company reviews
  • Multilingual data processing and translation
  • Real-time analysis of hiring and exit patterns

Transforming decision making with AI-powered insights

Aura’s platform provides tailored solutions for different client needs. Lotfi said, “Private equity funds have a very different use case than a hedge fund. Whether you’re a private equity fund closely monitoring a small set of companies, or a hedge fund looking for macro industry trends, our new Reports feature will keep you updated.” With Aura’s Reports, clients can create a personalized data set and receive it on a personalized schedule, helping clients analyze portfolio companies and industry trends with unprecedented speed and accuracy.

For Aura’s engineering team, Claude eliminated the need for Ωfour to five engineering sprints previously required for fine-tuning. The solution has also enabled automated QA processes, with AI-powered pipelines ensuring consistent accuracy at scale. This efficiency allows them to serve more clients while maintaining their lean startup structure.

Building an AI-powered future for workforce intelligence

Aura aims to revolutionize how organizations access Organizational Decision Intelligence. Lotfi said, “We want to automate these reports and ensure people can access insights as quickly as opening their email, rather than building reports from scratch.”

They’re already expanding their impact, launching APIs with major high-frequency trading hedge funds and developing new sentiment analysis capabilities. By combining their deep understanding of workforce dynamics with Claude’s capabilities in Amazon Bedrock, Aura continues to transform how organizations understand and act on Organizational Decision Intelligence.

Enterprise

Security, compliance and admin controls for your whole team.

US$20 + tax

Per seat / month, billed annually.
Usage is charged at API rates, based on what your team uses. Annual commitment required. Minimum 20 seats.

Need help with your rollout? Contact sales

Usage limits (opens in new tab) apply. Prices shown don’t include applicable tax. Price and plans are subject to change at Anthropic's discretion.