Case study | Claude Platform

Banner Health battles physician burnout with Claude-powered AI platform

Industry:
Healthcare
Company size:
Large
Product:
Claude Platform
Partner:
AWS
Location:
North America

85% of users

report time savings with improved work accuracy

20% of documentation time

Oncology physicians were spending a fifth of their documentation time between 6 PM and 6 AM—BannerWise with Claude is changing that

Advancing Claude in healthcare and the life sciences
Advancing Claude in healthcare and the life sciences

Transform healthcare from insight to action

Read more
Claude for Healthcare
Claude for Healthcare

Claude helps healthcare organizations move faster without sacrificing accuracy, safety, or compliance. Less administrative work, more time with the people you serve.

Read more

Banner Health, one of the largest nonprofit health systems in the United States, operates 33 acute-care hospitals, 400 clinics, and a health plan with 1.2 million members. With more than 55,000 employees, the organization serves more than 3.5 million people across Arizona, California, Colorado, Nebraska, Nevada, and Wyoming.

With Claude, Banner Health:

  • Built BannerWise, an enterprise AI platform now available to 55,000+ employees
  • Transformed oncology chart preparation from an after-hours labor to an efficient in-clinic process
  • Achieved 85% of users reporting significant time savings alongside improved accuracy
  • Deployed a privacy-preserving AI system within their existing AWS environment in under 30 days
  • Created a foundation for reducing provider administrative burden by 50% over four years

The problem

Like many health systems nationwide, a heavy and growing administrative burden was causing Banner’s care providers to burn out. After a full day of patient care, physicians were spending two to three hours more each night on chart preparation and intake processes.

For oncologists, the challenge was particularly acute. Complex referrals required reviewing hundreds of pages of patient notes—lab results, imaging reports, treatment histories, consultation notes—to create a history of present illness. Twenty percent of hematology oncology physician documentation time was occurring between 6 PM and 6 AM.

“Oncology patients can come with a whole trove of medical records,” said Dr. Gary Walker, the Chief of the Division of Radiation Oncology at Banner MD Anderson Cancer Center. “On extreme examples, you get a referral from perhaps another clinic where they could have 100, 200, 300 pages of documents that we have to go through.”

Against the backdrop of a national provider shortage, Banner set an ambitious goal: by the end of 2029, achieve a 50% reduction of administrative tasks for clinicians while improving patient and provider experience. The challenge was to increase care access and capacity while letting medical professionals focus on caring for patients instead of doing data entry.

The solution was BannerWise—an enterprise AI platform powered by Claude Sonnet 4.5, now available to 55,000+ employees across Banner’s hospitals and medical offices in six states. The platform handles everything from communications and content creation to knowledge retrieval and complex document analysis, with users gravitating toward three primary applications: document analysis and summarization (32% of usage), content creation (20%), and development support with code optimization (16%).

For oncology chart preparation specifically, BannerWise helps physicians and medical scribes synthesize patient records into comprehensive documentation. The system reviews incoming medical records—whether PDF documents from referring clinics or notes from within Banner’s own system—and creates summaries that capture a patient’s oncology journey, treatment history, and current status.

Building BannerWise for healthcare transformation

Banner’s technology teams brought the BannerWise vision to life, going from project approval to a functioning proof of concept in less than 30 days while fully focused on agent safety and reliability.

“We began building BannerWise when hallucinations and incorrect outputs were more common across model providers, and we were drawn to Anthropic’s focus on AI safety and Claude’s Constitutional AI approach to creating more helpful, harmless, and honest AI systems,” said Mike Reagin, Banner’s Chief Technology Officer. “We are encouraged by the pace of improvement and quality of output from the Claude family of models.”

Integrating Claude into the organization’s AWS environment was straightforward. Banner deployed Claude within its own AWS infrastructure to ensure patient data never left its secure environment—a critical requirement for healthcare. They’ve continued to iterate on BannerWise with monthly releases, adding features like Bedrock Knowledge Bases, document upload capabilities, a prompt library, and a prompt improver, all designed to empower users to apply the tool to new applications in hours rather than weeks.

“Getting Claude activated in our AWS environment was straightforward,” Reagin shared. “We’ve built our stack with Amazon Bedrock, so the Anthropic models are readily accessible. The real magic started as we honed prompt structures optimized for Claude.”

The impact on medical scribes has been particularly notable. Where training a new scribe previously required months of physician coaching and on-the-job learning, BannerWise enables scribes with minimal medical background to produce high-quality documentation within days.

“We can literally take a new scribe with very little training, and within a couple days they’re producing a product that is better than our previous scribes would produce even after months or years of being a scribe,” said Dr. Walker.

Rather than replacing staff, the system functions as what Dr. Walker called a “workforce amplifier.” Built-in quality checks catch inconsistencies that humans would likely miss, such as records from a different patient inadvertently included in a file or mismatched dates of birth. In one case, the system flagged a date of birth discrepancy buried in documentation, “something that no human would ever catch,” Dr. Walker said.

“It allows me to focus more on the patient in front of me,” said Dr. Walker. “I can instead shift my focus to making sure I’m communicating well with the patient, and that they understand the treatment plan.”

The outcome

User surveys show a Net Promoter Score of +64, productivity impact ratings of 8.9 out of 10, and recommendation likelihood scores of 8.7 out of 10. Eighty-five percent of respondents report significant time savings alongside improvements in work accuracy and workflow efficiency. The oncology pilot has processed over 1,400 clinical notes since June 2025.

Banner is now expanding chart preparation capabilities across multiple specialties including neurology, cardiology, and infectious disease, with plans to aggressively expand to all other specialties in the coming years. The team is also developing an automation agent using Anthropic technology to streamline the workflow, which will be critical for broader adoption.

The organization put BannerWise in the hands of every Banner employee by the end of 2025 and is exploring Claude Code to transform software development practices. Future applications will extend across customer experience centers, revenue cycle operations, and supply chain management—demonstrating how a single AI platform can transform every kind of work found across a complex healthcare system.

“It certainly can amplify the ability of the physician, but even more so the medical scribes, MAs, nurses that are doing some of this chart prep,” said Dr. Walker. “It allows them to function at a much higher level than they could with their level of training.”

‍

“We’ve built our stack with Amazon Bedrock, so the Anthropic models are readily accessible. The real magic started as we honed prompt structures optimized for Claude.”
Mike ReaginChief Technology Officer, Banner Health