Case study | Claude Platform

Benchling accelerates scientific discovery with Claude in Amazon Bedrock

Industry:
Life sciencesBeneficial Deployments
Company size:
Small
Product:
Claude Platform
Partner:
AWS
Location:
North America

2 weeks

saved transforming complex data with Data Entry Assistant

Hours to seconds

for answering scientific questions with SQL Assistant

Benchling, a leading R&D platform for biotech, uses Claude in Amazon Bedrock to embed AI agents directly into scientific workflows, automating tedious tasks and accelerating innovation for researchers working with complex biological data.

With Claude, Benchling:

  • Saves scientists up to 2 weeks spent transforming complex data with Data Entry Assistant
  • Improves data quality and experiment reproducibility with Notebook Check
  • Speeds up answering scientific questions from hours to seconds with SQL Assistant

Building AI into everyday scientific work

Building effective AI in life sciences is uniquely challenging. Biological data is fragmented, highly specialized, and riddled with complexity. Scientific workflows are nuanced and often opaque to machines. Intellectual property concerns loom large. Yet the potential is enormous—AI models that can analyze scientific data, draft regulatory filings, or generate novel hypotheses to suggest new research directions.

This is precisely the environment that Benchling was built for. As the R&D platform for biotech, Benchling is embedded in scientists’ daily work—managing data, documenting experiments, running analysis, and powering collaboration. Now, with Claude in Amazon Bedrock, Benchling is embedding AI agents directly into these workflows to automate tedious tasks, speed up innovation, and set a new standard for AI in science.

“Up to 25% of scientists’ time is spent on capturing and aggregating data,” says Ashu Singhal, Benchling’s co-founder. “Time that could be spent on actual science.” Whether at universities or advanced biopharma companies, researchers still transcribe results by hand, aggregate data in spreadsheets, and meticulously check analyses line by line—all tasks that could be automated with the right AI solution.

Why Benchling chose Claude in Amazon Bedrock

Benchling selected Claude in Amazon Bedrock after rigorous evaluation using domain-specific benchmarks with real scientific data and workflows. Claude 3.7 Sonnet consistently outperformed other models in accuracy, flexibility, and comprehension of scientific content.

“When we tested various models on complex scientific documents, Claude 3.7 Sonnet could understand and extract data from complicated file formats. It handled complex transformations that other models simply couldn’t,” said Singhal.

Security was equally important for Benchling’s customers. Life science companies trust Benchling with their most valuable intellectual property—molecules and their associated data. Since Benchling is built on Amazon Web Services (AWS) infrastructure, using Claude in Amazon Bedrock provided essential security advantages by keeping AI within the AWS secure environment.

Singhal explained, “The ability to use models that stay within the AWS cloud, that are secured the same way as the rest of our product, dramatically increases our customers’ trust in adopting AI.” This seamless security approach addresses the data protection concerns that have historically made life sciences companies hesitant to use new AI services for their sensitive data.

How Claude transforms scientific workflows

Benchling has launched three AI assistants powered by Claude, each targeting a critical pain point in scientific research:

  • Data Entry Assistant: Transforms unstructured data from study reports or instrument files into structured, searchable records. This saves hours per study, reduces transcription errors, and converts disconnected documents into usable data. “Almost always in these external study data transcription processes there’s some data error that happens,” explained Singhal. By automating this process with Claude, Benchling significantly reduces these errors.
  • Notebook Check: Automates the initial review process for scientific documentation, identifying errors and missing data before human reviewers see them. Over 100 organizations use this feature to accelerate reviews while catching mistakes that might otherwise go unnoticed.
  • SQL Assistant: Enables scientists to generate database queries and dashboards using plain English. This helps teams, especially those with limited technical expertise, unlock insights buried in their data.

Elevating research quality and accelerating discovery

Benchling’s Claude-powered assistants are transforming how scientific research happens. Beyond simply saving time, these tools fundamentally improve research quality by reducing errors and standardizing data. For example, by automating manual data transcription—a process notorious for introducing errors—Data Entry Assistant helps prevent mistakes that would otherwise cascade through the research process.

“So much of science is about answering questions off of data,” said Singhal. When information is automatically organized in standardized formats, researchers can investigate relationships that were previously hidden in disconnected documents, such as the exact correlation between drug formulation and effectiveness across multiple studies.

The impact extends beyond individual scientists to entire organizations. With standardized data formats, better documentation, and automated quality checks, teams can collaborate more effectively and build on each other’s work with greater confidence. This creates a compound effect: not only do individual experiments move faster, but the collective knowledge of the organization grows more rapidly and reliably.

By removing the friction of manual workflows and scattered data, Benchling and Claude are helping research teams focus on what they do best: advancing scientific discovery.

Building a future where AI accelerates scientific breakthroughs

Benchling envisions a future where AI fundamentally changes how science gets done. Their vision extends beyond automating routine tasks to creating AI systems that can design experiments, guide data collection, and optimize protocols in real time.

“Scientific use cases will push AI models in unique ways,” says Singhal. “These are some of the hardest reasoning problems out there—and solving them will define the next generation of AI.”

By working with Anthropic and AWS, Benchling aims to build AI systems that truly understand the scientific process and can contribute meaningfully to research. The goal isn’t to replace scientists but to amplify their capabilities—helping them make connections across vast datasets, generate novel hypotheses, and ultimately accelerate the pace of discovery.

Benchling’s mission reflects the urgency of scientific advancement. By transforming how researchers interact with their data and enhancing scientific decision-making, Benchling and Claude aim to help more life-changing treatments reach the patients who need them most.