Case study | Claude Platform

Binti modernizes child welfare systems with Claude

Industry:
Beneficial Deployments
Company size:
Small
Product:
Claude Platform
Location:
North America

50% faster

Home visit report writing time, from 3-4 hours to under 2 hours

20% reduced timeline

Family licensing timelines cut from 110 days to under 90 days

Binti is a technology company helping child welfare agencies modernize how they support children and families—so that every child can have a family. The company supports over 550 agencies across 36 states, serving 47% of children in care. Binti partners with state, county, and private child welfare agencies to streamline complex child welfare processes. By integrating Claude into their platform, Binti helps social workers make more informed decisions and spend less time on administrative work, so they can focus on connecting with families and driving better outcomes for children.

Anthropic’s work with Binti is an important partnership in social services as part of the broader “AI for Good” initiative.

Measurable impact for child welfare agencies

Binti has driven significant impact for the more than 550 child welfare agencies and more than 12,000 social workers it supports. Binti has helped child welfare agencies:

  • Reduce the time spent on administrative work by 20-40%
  • Increase the number of foster & adoptive families approved annually by ~30%
  • Reduce the number of days to approve foster and adoptive families by ~18%
  • Approve over 100,000 foster and adoptive families total

Now, with Claude, Binti is able to drive even greater impact for agencies. Social workers using Binti’s AI tools have reported a 50% reduction in home visit writing time—from 3-4 hours to under 2 hours—with some seeing time savings as high as 75%.

Critical work slowed by overwhelming administrative burden

Child welfare represents some of society’s most important work—ensuring children have safe, permanent homes. Yet the systems designed to help these children often lead to social workers spending half or more of their time on administrative tasks instead of directly with children and families. There is a nationwide shortage of social workers. Social worker turnover is exacerbated by staff frustration with outdated tools such as 70-column Excel spreadsheets, paper forms, sticky notes, and 20 year old legacy government systems—leading to vital information slipping through the cracks, social workers getting burnt out, and suboptimal outcomes for children.

This administrative burden created real challenges. Felicia Curcuru, co-founder and CEO of Binti, said, “Social workers spend hours interviewing a family in person. Then they have to go back to the office and spend 6-8 hours writing their notes and assessment of the interview. Social workers got into this work to work with children and families, but they spend 50% or more of their time doing administrative work.”

AI-powered features that transform daily workflows

Binti integrated Claude to power three core features that reduce administrative burden, help social workers make more informed decisions, and ensure they’re able to support all families:

  • Binti Form and Case Note Completion: Social workers can record family meetings or upload handwritten notes, and they’ll receive AI-drafted documentation ready for review. Workers can upload recordings immediately after home visits—even from their cars—and return to the office with drafts already prepared, reducing report writing time from 3-4 hours to under 2 hours.
  • Chat with Binti AI: Workers can instantly query case information using natural language instead of searching through hundreds of pages of documents. The AI cites its sources for every answer and includes feedback mechanisms for continuous improvement.
  • Binti Translate Families can complete forms in their preferred language, with responses automatically translated for caseworkers. This reduces interpretation costs while ensuring non-English-speaking families can fully participate in the process.

Curcuru noted, “The technical integration with Claude was straightforward and user friendly for our engineering team. It allowed us to quickly launch AI-powered features, get them into the hands of social workers, and gather early, meaningful feedback.”

Selecting Claude for security and human-centered AI in child welfare

Binti needed an AI partner that could handle sensitive family data securely while respecting the human element of social work. Curcuru emphasized, “Agencies need absolute confidence that children’s and families’ personal information is completely protected.” This meant HIPAA compliance, SOC 2 certification, and guarantees against training on client data.

After evaluating multiple AI models with mock family interviews, Binti chose Claude because it excelled at both security and appropriate boundaries. Curcuru said, “Anthropic prioritizes security and trust above everything else. They don’t train on our data and made HIPAA compliance straightforward.”

Beyond security, Claude maintained the right balance between advanced capabilities and responsible boundaries. Curcuru explained, “The AI accurately captures what families say and places it in the right form fields, but it never makes judgments about whether a family is suitable. Its purpose is to support social workers with more accessible information and less administrative burden—not to make decisions on their behalf.”

Rapid adoption across the child welfare system

This is just the beginning of the impact of Binti and Claude’s partnership. “I’ve rarely seen social workers this enthusiastic about a new tool,” Curcuru observed.

After seeing the positive feedback and impact, agency directors have embraced the technology. Curcuru shared, “Leadership teams are focused on reducing burnout and retaining skilled social workers. When they see how much time this saves and hear how much their staff appreciates it, adoption happens quickly.” Quality has improved alongside efficiency, with supervisors noting that “AI-assisted reports are consistently more thorough and accurate than what we typically see.”

Families benefit from more engaged, present social workers. Curcuru explained, “When we share that AI will help with paperwork so the social workers can focus on their conversation and move the process forward more quickly, families are often very open to it. They want social workers’ full attention, not to watch them taking notes. And given how long the process can be, they’re excited about technology that helps reduce delays.”

Building a future where technology amplifies human compassion

Binti plans to expand Claude’s role across the entire child welfare continuum while maintaining their commitment to human-led AI. “The positive response from social workers motivates us to develop more AI features that save time and reduce administrative work,” said Curcuru. Future applications from identifying kin who can support a child to helping families access critical resources and more—always with human judgment at the center.

Working with Anthropic, Binti proves that the most powerful AI applications don’t replicate human judgment—but clear away administrative obstacles so humans can focus on what matters most. Every child deserves a loving family, and by giving social workers the tools to spend their time where it counts, Binti is helping social workers around the country focus on social work, instead of paperwork, to help more children have loving families.

‍

“Anthropic prioritizes security and trust above everything else. They don’t train on our data and made HIPAA compliance straightforward.”
Felicia Curcuru Co-founder and CEO of Binti