Case study | Claude Platform

Biomni accelerates biomedical discoveries by 100x with Claude

Industry:
Life sciencesBeneficial Deployments
Company size:
Small
Product:
Claude Platform
Location:
North America

800x faster

35 minutes vs 3 weeks for analysis

Human-level

performance on biomedical benchmarks

Biomni enables researchers to automate complex biomedical workflows—from literature reviews to bioinformatics analysis to wet-lab experimental protocol design—expanding research capabilities while maintaining expert-level accuracy.

Key results with Claude

  • Completes wearable bioinformatics analysis in 35 minutes versus 3 weeks for human experts (800x faster)
  • Achieves human-level performance on LAB-bench DbQA and SeqQA benchmarks
  • Designs cloning experiments validated as equivalent to a 5+ year expert work in blind testing
  • Automates joint analysis of large-scale scRNA-seq and scATAC-seq data to generate novel hypotheses
  • Reaches state-of-the-art performance on Humanity's Last Exam and 8 biomedical tasks

Biomedical research hits the complexity ceiling

Modern biomedical research generates overwhelming amounts of data. A single genomics experiment can produce thousands of files. Literature searches span millions of papers across dozens of subspecialties. Researchers need expertise in computational tools, statistical methods, and domain knowledge—all while racing to make discoveries that could save lives.

Stanford researchers behind Biomni saw their colleagues spending 80% of their time on repetitive tasks: searching literature, preprocessing data, and adapting protocols. Critical insights remained buried in unexplored datasets simply because humans couldn't process the volume. They realized the field needed more than incremental improvements—it needed an AI agent that could handle the full spectrum of research tasks autonomously.

Selecting Claude for scientific precision

After extensive evaluation of AI models, the Biomni team chose Claude for its unique combination of scientific capabilities. "Claude demonstrated the best performance across our benchmarks, particularly in scientific and biological knowledge, coding ability, and agentic workflows," said Huang.

The decision came down to three critical factors. First, Claude's deep understanding of biology set it apart from competitors. "When we tested identical tasks across different models, Claude showed superior understanding of biological concepts," Huang explained. "It clearly has extensive biological knowledge embedded in its training."

Second, Claude's 200,000 token context window proved essential for handling the massive scale of biomedical data. While other models truncated information and lost critical details, Claude processed entire genomic analyses, multi-gigabyte datasets, and thousand-page studies without missing crucial connections.

Finally, Claude demonstrated true scientific reasoning capabilities—synthesizing findings across disciplines, generating testable hypotheses, and identifying patterns that human researchers might miss. This combination of knowledge, capacity, and reasoning made Claude the clear choice for powering Biomni's ambitious vision.

How Claude powers autonomous research

Biomni leverages Claude through their generalist agent architecture:

  • Unified environment access: Connects to 150 tools, 59 databases, and 106 software packages curated from 2,500+ papers
  • Dynamic workflow composition: Creates input-specific, biologically meaningful step-by-step plans on the fly without predefined templates
  • Multi-modal data processing: Analyzes genomics, proteomics, imaging, and clinical data simultaneously
  • Protocol generation: Designs detailed experimental procedures matching expert standards
  • Cross-domain synthesis: Identifies connections between disparate research areas to generate novel hypotheses

Transforming how science gets done

Biomni's impact extends beyond time savings. By handling routine analysis, the system frees researchers to focus on creative problem-solving and experimental design. A single scientist can now pursue multiple research threads that previously required entire teams.

The 100x speedup in bioinformatics analysis changes what's economically feasible. Researchers can now test hypotheses that would have taken months of setup in just hours. One team discovered novel transcription factors regulating skeletal lineages—a finding that emerged from Biomni's comprehensive analysis of massive single-cell datasets. For resource-limited labs, Biomni democratizes access to cutting-edge analytical capabilities. Researchers compete on ideas rather than computational resources or team size.

Building the future of AI-augmented science

The Biomni team envisions AI agents as true research partners. As biomedical data grows exponentially, human researchers need AI that can navigate vast knowledge landscapes, surface unexpected connections, and accelerate the path from hypothesis to discovery. Biomni is designed with flexible autonomy—scientists can choose how much control they retain, from co-pilot mode to fully automated execution, depending on the task and their preferences.

Their collaboration with Anthropic continues to push boundaries. With each improvement in Claude's capabilities, Biomni expands what's possible in automated research. Thanks to the collaboration with Anthropic, Biomni is now freely accessible to scientists around the world at biomni.stanford.edu. Biologists everywhere can start delegating their research tasks to Biomni today. Together, they're working toward a future where AI amplifies human scientific creativity, enabling discoveries that improve health outcomes worldwide.