Q&A | Claude Cowork

How Blank Metal, a lean professional services firm, runs on Claude Cowork

Industry:
Professional services
Company size:
Small
Location:
North America

+700 people trained

in Claude Code and Cowork

90% of engineering work

runs through Claude Code

Cowork
Cowork

Give Claude access to your local files and let it complete tasks autonomously. Agentic capabilities for non-technical knowledge work.

Read more

Blank Metal is an AI-native engineering firm that helps enterprises take AI from pilot to production. Founded in 2025, the team of 30 runs its own operations on Claude before deploying anything for a client. We spoke with Elli Rader, Chief Revenue Officer, about how the team uses Claude Cowork and Claude Code to handle business development, scheduling, and the day-to-day work of getting a company off the ground.

Anthropic: How central is Claude to the way Blank Metal operates day to day, and which products is your team actually using?

Elli Rader, Blank Metal: All of us at Blank Metal are superpowered by Claude. The primary tool is Claude Cowork, which is where the team handles everything from client-facing deliverables to internal workflows to daily tasks. On the engineering side, Claude Code is where our developers live. Every engineer is fully committed to it, and it powers around 90% of the work we do across internal projects and client builds. The API is what gets deployed for client implementations.

For a small company, Claude is a structural advantage. Work that used to take days, whether that’s data analysis, forecasting, or research, now gets done in minutes, and repetitive tasks that used to require someone’s full attention can run in the background, which frees people up for higher-leverage work. We’ve built a set of internal skills to eliminate the friction points that would otherwise slow the team down, and anything that can be packaged into a reusable skill gets shared across the org, so the whole team gets faster every time someone solves a problem once. Even our brand voice and visual guidelines are embedded through skills, so everything that comes out of Cowork, such as decks, docs, and deliverables, aligns automatically rather than being applied individually. The team also builds artifacts, dashboards, and HTML-based visualizations for client presentations. At the end of the day Claude isn’t just a tool we use, it’s how we scale, build, and grow in a leaner way. Every person on the team is more capable because of it, and that’s the whole point.

For a while you were essentially a one-person business development operation. What was at stake as the leads started coming in?

Rader: We just simply wouldn’t have been able to handle the volume of leads. Clients would have been very frustrated at not getting a fast response, and they would have gone elsewhere. As a new company, it’s vital that we build strong relationships with the people coming to us to grow our business and theirs, so we can’t afford to slip in BD operations. Claude has been an absolute lifesaver.

“Repetitive tasks that used to require someone’s full attention can run in the background, which frees people up for higher-leverage work.”
Elli Rader Chief Revenue Officer, Blank Metal

Was there a specific moment when you realized Cowork was going to change how you work?

Rader: For me it was the day I built a lead processor plugin. That was the moment I realized how much Claude could actually do without me needing to loop in engineering every time I had an idea. That unlocked my creativity, once I saw what was possible, I just kept going. Now I have a whole list of scheduled activities and live artifacts I’ve built to keep myself productive. It stopped feeling like a tool and started feeling like having an extra person on the team who’s always ready to help.

Walk me through that lead processor. What did handling a lead look like before, and what does it do now?

Rader: With anywhere from 3 to 10 leads coming in daily, the manual version meant days of research, scoring, and data entry. The lead processor doesn’t operate in isolation. It pulls from all of our plugins and custom-built skills at once, and the result is a complete picture of how well a potential client aligns with what we actually offer, without anyone piecing it together manually. When a new lead comes in, it scores a fit rating, creates the deal in HubSpot, pulls contact info, and posts a summary to Slack. A full day’s volume now gets handled in a couple of hours.

The first pass took about 20 minutes to build. We’re on our third version now, so roughly an hour of total development time from the beginning. We have also invested in using the plugin and considering the ways it could be improved. It saves us at least a couple of hours a day processing leads across four people.

What else has the team built into Cowork beyond lead processing?

Rader: Scheduling was a big one. Before the calendar automation, the team was spending at least an hour a day manually cross-referencing a locked-down Microsoft calendar against Google Calendar just to find availability. Now it’s a single prompt. We type in who we need and the name of the client, and it automatically puts holds on everyone’s calendars and gives us a bulleted list to paste into an email sharing availability. When the client chooses one, we tell Claude, and it goes back to finalize the right time, invite the client, add a Zoom line, and delete all the other holds. I built it as a project in Cowork. I started it as a task, and when it began giving me errors after a couple of weeks, Claude suggested I turn it into a project, so I did.

Proposal and SOW generation is another one. What used to be a multi-hour drafting process is now a structured first draft in minutes. Competitive research on prospects gets pulled together before calls so the team walks in prepared, and afterward the conversation is analyzed by a meeting processor skill.

You build all of this inside Cowork rather than writing custom software around it. What makes Cowork work as an operating layer, rather than just a place to chat with Claude?

Rader: It starts with the work, what does this actually need to do? The question we keep coming back to is can this model operate inside the workflows people already live in, or does it create another context switch? Watching Cowork roll out, on our own team and across client teams, was the structural moment: it isn’t just a chat window, it’s a workspace. Connectors to Salesforce, Slack, and M365 meant Claude could operate inside actual business workflows. Skills meant solutions could be packaged and shared org-wide. The Excel and PowerPoint add-ins met people inside the tools they were already living in.

You’ve trained more than 700 people in Claude Code and Cowork. How have you been able to scale it?

Rader: We’re up to about 710 as of June 1. A big part of how we’ve scaled that is Lectern, a real-time live training companion we built internally to run Claude Code and Cowork sessions. The presenter controls a shared session, and participants can either follow along in real time or navigate the material at their own pace. Most people run it side by side with their terminal so they can implement immediately rather than just watching a demo. You’re not just learning about Claude, you’re building with it at the same time. So it’s Claude all the way through: Claude is training people on Claude so they can build with Claude.

A good amount of our team has a lot of background in edtech. We’ve built tools and products that have taught millions of people, and our lead AI engineers used to be teachers.

Claude Code

Anthropic's agentic coding tool. Claude Code understands your codebase, edits files, runs commands, and helps you ship faster.

Read more
“I realized how much Claude could actually do without me needing to loop in engineering every time I had an idea. That unlocked my creativity.”
Elli Rader Chief Revenue Officer, Blank Metal

How do you keep up with Claude updates as a small team?

Rader: With Claude updates coming almost weekly, we’re constantly learning what’s new, rolling it into our training and builds, and working hard testing almost all of it on our internal platform, called Shippy. Powered by Claude, Shippy lets us take on work that would normally be well beyond a team our size.

We pay particular attention to what comes off the shelf from Claude, and dig deep into what needs deep customization. Our goal is to help our clients effectively use what they can without having to build and maintain a lot themselves, and also help them build tools and products that are hyper-specific to their unique needs when “off the shelf” isn’t enough.

What’s the one thing you’d tell another team getting started with Cowork?

Rader: Start with the Cowork training. Give teams the opportunity and support to build their own things and it will unlock a ton of their creativity that ultimately will drive better use cases.