Case study | Claude Platform
Block improves employee productivity and data access with Claude in Databricks
Block—the company behind Square, Cash App, Afterpay, and other financial services—uses Claude on the Databricks Data Intelligence Platform as the default model to power the internal deployment of its open source AI agent, codename goose. This solution enables employees across all roles to interconnect internal tools and systems, analyze complex data, create SQL queries without technical knowledge, and automate workflows—transforming how their organization operates.
With Claude in Databricks, Block has seen:
- 75% of engineers saving 8 to 10+ hours every week using codename goose — accelerating velocity and cutting down on busywork
- codename goose adoption doubling in just one month with user engagement increasing 40-50% weekly as employees discover new use cases
- Claude 3.5 Sonnet becoming the only model to consistently achieve 100% success on their benchmark tests
Giving more employees access to data insights
Block has vast data resources and needed a way to make them accessible to employees regardless of their technical background. The company had long used Databricks for data engineering but recognized an opportunity to combine these capabilities with large language models and their internally built technology to democratize data access throughout the organization.
Bradley Axen, Principal Data and Machine Learning Engineer, explained, “We’ve worked with Databricks for years as our primary data engineering platform, using their Spark capabilities for our data processing needs.”
The company initially created an AI coding assistant, codename goose, but quickly realized its potential extended far beyond software development. Axen said, “goose started as a simple tool to help my team write better code. It began as a basic feedback loop. Since then, it has evolved dramatically. This might sound exaggerated, but it’s true—90% of my lines of code are now written by goose. Part of that is because I want to use the tools I’m building, but it’s also because the tool has become that effective.”
From design to product development, thousands of Block employees across all job categories are now using Claude via Databricks, sometimes without even realizing it, and it’s freeing them up for bigger, more creative thinking.
Superior performance and security with Claude in Databricks
After rigorous benchmarking, Block found Claude has consistently outperformed other models in codename goose, to date. “For the tasks we care about measuring specifically, the Claude family has performed the best,” noted Axen.
Security was another critical factor in their decision. “We care deeply about secure data integrations. When we connect to Databricks, we can use OAuth with short-lived credentials. So every employee now has access to these LLMs without us having to distribute and manage API keys,” Axen emphasized. This security infrastructure allows Block to “flip a switch and make new models available to everybody,” providing immense flexibility for their platform team.
Block particularly values Claude’s tool use and code generation capabilities. They strategically employ different Claude models based on the specific task at hand—choosing Claude 3.5 Sonnet for complex data analysis requiring sophisticated reasoning, and Claude 3.7 Sonnet for requests that require more steps and planning.
Transforming data access through agentic workflows
Block integrated Claude in Databricks with goose to create an ecosystem connecting multiple data sources and tools. “With our agent-based approach, we’ve created a complete workflow loop,” said Axen. “We run the LLM through a Databricks endpoint, connect it to our agent system goose, and then goose can call back to Databricks to access our databases and datasets.”
This approach allows employees across departments to interact with data more efficiently:
- SQL generation without technical knowledge: The model writes SQL, sends it to the data endpoint, and brings back insights. Someone without SQL knowledge can solve their own data problems, enabling product teams and non-technical employees to answer data questions without waiting for data scientists.
- Complex data feature engineering: Engineers created a system that teaches Claude to write code for Block’s internal Beacon service. An MCP server teaches the LLMs on Databricks how to submit code to Beacon, allowing machine learning engineers to create sophisticated data features without deep knowledge of Block’s backend systems.
- Multi-tool data workflows: codename goose uses MCP to connect diverse systems. Block can build an MCP server for any internal tool and connect it to workflows. This allows the operations team to use AI to close case tickets and helps departments access the data they need.
This agentic approach aligns with Block’s broader vision. “The big opportunity is having an LLM translate someone’s intent into actions on our systems. That’s going to change how we offer products to customers and how we work internally,” Axen noted.
Creating a data-driven culture with measurable results
Block’s Claude in Databricks implementation has gained significant traction internally. Around 4,000 of Block’s 10,000 employees actively use goose, with adoption across 15 different job profiles from sales, design, product, to customer success, operations, and beyond.
The impact on productivity is substantial, particularly in how quickly teams can access insights. It’s been a huge deal for Block because someone who doesn’t know SQL can now solve their own data problems.
One team that also benefits is design. Axen explained, “The barrier to entry for a designer to turn their idea into a working prototype was too high, so they often wouldn’t. Now that barrier is almost entirely gone. You can say, ‘Here’s a web page in Figma. Let’s make a functioning version,’ and it does it.” This has fundamentally changed the design workflow, enabling designers to build and test functional prototypes before sharing them.
Building a future powered by accessible data and agentic AI
Block envisions a future where data access is fully democratized through agentic AI systems. “The ceiling isn’t saving 100% of your time. It’s actually higher because you can have a whole team of agents working on your behalf, doing more than you could alone,” said Axen.
While Block aims to save 30% of employee time through AI in 2025, their vision goes beyond efficiency. “It’s about enabling our people to act on all our good ideas. Over the coming years, jobs will change. People will still solve challenging problems, but they’ll spend less time writing code,” Axen explains. Block’s goal is to shift from being constrained by delivery speed to being limited only by how fast they can innovate.
While focused on internal productivity today, Block is strategically developing customer-facing AI products. “We’re learning what works and how to make it easier for people to pick it up,” explains Axen. Though some agentic products already exist in their ecosystem, Block is prioritizing quality before wider deployment. Their internal implementation of codename goose serves as both a productivity tool and a vital testing ground, developing the infrastructure and design principles that will power their next generation of customer offerings.
Block is creating a future where every employee can unlock the full potential of their company’s data by combining Claude’s advanced reasoning capabilities with the Databricks Data Intelligence Platform through codename goose. This partnership enables Block’s workforce to embrace AI-assisted workflows, turning their vision of economic empowerment into reality through technology that makes sophisticated data analysis accessible to all.