Case study | Claude Agent SDK

Bolt builds autonomous design system agent on the Claude Agent SDK

Industry:
Software
Company size:
Startup
Product:
Claude Agent SDK
Location:
North America

~53-minute average autonomous agent workflow

powered by Claude Opus 4.7, resolving conflicts and mapping tokens across thousands of components

~90% cache efficiency on the Agent SDK

reducing inference costs across high-traffic workflows

Bolt is a vibe coding tool that lets users build full applications in natural language, with built-in integrations for databases, payments, and deployment. Built by StackBlitz and powered by the Claude Agent SDK, Bolt’s newest capability is a design system agent that lets PMs and designers generate production-ready, on-brand prototypes without writing code.

With Claude, StackBlitz achieved:

  • 10,000+ users uploading their own design systems to Bolt
  • ~53-minute design system generation, then unlimited on-brand prototypes in ~5 minutes each, with minimal engineer rework needed to ship
  • Autonomous design system generation that consolidates Storybook, GitHub repos, npm packages, Figma tokens, and documentation into a unified system
  • ~90% cache efficiency on the Agent SDK, reducing inference costs across high-traffic workflows

The challenge

The problem with fragmented design systems

Most companies don’t have their design system in one place. Typography lives in a Google Doc. Components are scattered across Figma files, Storybook instances, and GitHub repositories. Spacing and layout guidelines might be in a wiki, or just in an engineer’s head.

That gap has become a major barrier to enterprise adoption of AI development tools. PMs and designers can prototype ideas in tools like Bolt, but without access to the company’s actual design language, the result looks generic. “Oftentimes if you just use Bolt, it doesn’t have any idea about your company’s design system,” said Dominic Elm, Founding Engineer at StackBlitz. “And a design system is a somewhat complex system. It has guidelines, typography, spacing, layout, all these things.”

The tools can generate code quickly, but the output doesn’t match a company’s internal standards. Prototypes end up as throwaways: a PM builds something to communicate an idea, but an engineer rewrites it entirely before it can ship. That distance between prototype and production code keeps non-engineers on the sidelines of the development lifecycle.

Building agents with the Claude Agent SDK

The Claude Agent SDK is a collection of tools that helps developers build powerful agents on top of Claude Code.

Read more

The solution

Why StackBlitz built on the Claude Agent SDK

StackBlitz had built its own internal agent to power Bolt, but as the team planned a major overhaul, the Claude Agent SDK arrived at the right moment. “We were looking at making a ton of improvements to our agent, looking at a v2,” Elm explained. “But then the Agent SDK came and it just made a lot of sense to go with something that is already used by so many people.”

The decision shifted the team’s focus from building and maintaining agent infrastructure to product innovation. StackBlitz’s AI team is small. “We have a couple people, but it’s probably still nowhere near the people that are working on Claude Code,” Elm added. Claude Code’s established user base was part of the appeal: the Agent SDK meant StackBlitz didn’t need to match that investment to get the same underlying capabilities. The Agent SDK is built on the same harness that powers Claude Code, so StackBlitz could inherit those capabilities without having to match that investment.

Building a design system agent with Claude

StackBlitz was one of the earliest teams to go all in on the Agent SDK, and the extended experience building on it has shown Elm how flexible the platform is. “The way it’s currently shaped just allows you to build almost any workflow,” he said.

The design system agent is a case in point. It starts by taking in everything a company has: Storybook sites, GitHub repositories, npm packages, Figma tokens, documentation files. Users point the agent at all their sources and it does a thorough pass across each one, resolving conflicts, mapping design tokens, and understanding component variants. What comes out is a consolidated intermediate representation of the full design system. The agent uses Claude Opus 4.7, which Elm said “showed the best results overall” for the sustained reasoning this research phase demands.

This research phase can run for 40 minutes to an hour and a half depending on how many sources are connected, averaging around 53 minutes. That’s a different kind of task than a typical five-minute prototype build. The SDK’s hooks made that feasible. With the stop hook, the team can keep an agent running across a long workflow, pass feedback back in, and change the agent’s trajectory mid-run. Custom sub-agents handle parallel tasks while keeping the main agent’s context clean. “It helps with overall speed because you can parallelize things,” Elm noted. “Also, what the sub-agent does isn’t polluting the main context window.”

The result lives inside Bolt as a browsable library of all the company’s components, sections, and pages in one place. StackBlitz was deliberate about not making Bolt the source of truth for a company’s design system. Instead, when a team updates their design system on their end, they can come back to Bolt and reindex, and the agent does an incremental update. Once the design system is in place, a user selects it, prompts Bolt to build something, say a car configurator or a comparison page, and the output follows the company’s actual components, typography, and spacing. The agent then checks its own work in a review loop. “You build something and then you check again: does this match what it’s supposed to look like?” Elm said, comparing the process to how a developer would verify output against a Figma file.

Claude Code

Anthropic's agentic coding tool. Claude Code understands your codebase, edits files, runs commands, and helps you ship faster.

Read more
“Agent SDK just allows you to build almost any workflow.”
Dominic Elm, Founding Engineer Stackblitz

The outcome

From throwaway prototypes to production code

The design system agent changes what PMs and designers can deliver. The design system is generated once in an autonomous run averaging 53 minutes. From that point on, any team member can prompt Bolt to produce on-brand prototypes in roughly five minutes, generating code that can go to production with minimal rework. “The idea is that Bolt can generate a prototype that is not just a throwaway,” Elm said. “You can take it and hand it to an engineer and they can ship that code almost as-is to production and just connect the business logic to the components.”

StackBlitz sees roughly 90% cache efficiency on the Agent SDK, keeping inference costs manageable across these long-running workflows. More than 10,000 users have already uploaded their own design systems to Bolt.

Looking ahead

StackBlitz is focused on broader adoption among companies shipping production code through Bolt. “The goal is to get PMs and designers actually integrated into the development lifecycle and able to contribute to production code,” Elm said. “That’s the holy grail for almost everyone.”