Case study | Claude Platform

Box builds document creation into its AI agent with Claude

Industry:
Software
Company size:
Large
Location:
North America

Concept to customer-facing capability in weeks using the Claude Skills API

instead of building document generation in-house

2-minute contract redline

when Box’s team tested jurisdiction changes on a contract

Box securely connects enterprise content to AI, enabling organizations to manage files and automate business processes. Its agent, the Box Agent, recently gained the ability to support document creation through Anthropic’s Skills API.

With Claude, Box:

  • Saved months of development time by using the Skills API instead of building document generation in-house
  • Went from concept to customer-facing document creation in weeks by using the Skills API instead of building in-house
  • Redlined a contract in 2 minutes instead of an afternoon of manual review
  • Generates multiple document formats from a single conversation: the same source material returned as a slide, a spreadsheet, or a written brief
  • Creates PowerPoint, Excel, Word, and PDF files inside the Box agent without a separate code-execution environment
  • Analyzes spreadsheets using their full structure rather than extracted text
  • Maintains enterprise security through Box’s existing LLM gateway, with only 2 new data paths added

The challenge

Bringing document creation inside Box

Box customers could already create, collaborate on, and sign documents inside the platform. Early customers of the new Box Agent consistently requested the ability to generate presentations, documents, and other file formats. Building that capability in-house didn’t make sense from a timing, effort, or focus standpoint. It would have meant standing up a distributed code-execution environment across Box’s data centers and meeting the 5-nines reliability bar Box’s customers expect. Box’s team estimated the work for the in-house path would take months of engineering time.

“Box’s strength is in how enterprise content is managed, governed, and put to work,” said Darryl Sladden, Staff Product Manager for AI at Box. “The intelligence to make a good slide is a different problem, and it’s one Anthropic has already solved.”

2 minutes

Redlined a contract vs. an afternoon of manual review

The solution

Pre-built skills connected to the path Box already trusted

Box turned to Anthropic’s Skills API for the generation itself. Anthropic’s pre-built skills for PowerPoint, Excel, Word, and PDF deliver packaged expertise: they encode what makes a slide visually appealing, how to structure analytical spreadsheets, and how to handle complex Word edits cleanly.

“Using the API, we’re able to show the customers very early how they can save work and time, and start to change their processes very quickly,” Darryl says.

The integration principle was to change as little as possible. Box already routes all LLM requests through a production gateway that handles logging, request counting, and access control. Rather than create a separate path for document generation, the team added exactly two things: file upload on the way in, file download on the way out.

“We ran this through our main production path and added the file upload, file download capabilities,” Darryl says. “Everything else: the same file versioning, the same ownership. The only difference we have to talk about is those two paths.”

Inside the agent, Box routes work across Claude models by difficulty. Sonnet typically interprets the user’s request, searches Box for relevant source files, and assembles context, while file generation often goes to the more capable Opus model. That flips the common pattern of using the larger model as planner and a smaller one as executor, but it matches where the difficulty sits: orchestrating over Box content is well-bounded, while producing a document that looks right demands more from the model.

The pre-built skills are also what made the speed possible. Spreadsheet analysis benefits from the full structure of a spreadsheet rather than just text extracted by RAG, and PowerPoint generation depends on judgment that’s hard to specify, let alone replicate. “PowerPoint files have a lot of taste,” Darryl said. “It’s really the designer’s mind that I always find is most valuable, that it’s actually been trained in.”

The capability runs under Box’s existing Anthropic agreement, which contractually ensures customer data isn’t used for training. Containers that execute skill code are short-lived, lasting only minutes. For Box’s security team, the review was about two new data paths, not a new trust boundary.

Choosing the right Claude model
Choosing the right Claude model

Learn when to use Haiku, Sonnet, or Opus to get better results and stay inside your rate limit. A practical guide to picking the right Claude model.

The outcome

Redlining a contract in 2 minutes

Using the Skills API, Box went from concept to customer-facing capability in weeks. A member of Box’s internal team tested the agent on a real contract, asking it to show redlines for changing the governing jurisdiction from New York to California. “We just waited two minutes, and it output the entire document,” Darryl said. “It was smart enough to change not only the state, but the city and all the additional clauses that talked about court.”

The financial summary flow works the same way: a user asks for a slide summarizing a company’s financial position; the agent searches their Box folders, finds the previous quarterly report and recent monthly updates, pulls the relevant figures, and returns a formatted draft slide with the initial work done, ready for the team to add insights. A follow-up request for the same output as a spreadsheet reuses what the agent already found.

Box went from concept to customer-facing document creation capability in about a month, a timeline that wouldn’t have been possible building from scratch. The time that didn’t go into infrastructure went into making the agent actively useful inside the enterprise.

The principle that emerged: use pre-built skills where the expertise is general and already trained in; build your own where the knowledge is yours. “The trajectory of AI is really what we’re betting on for this,” Darryl said. “Our advice is to look at each capability not only how it is now, but how it will be in six months.”

How enterprises are building AI agents in 2026

New research from 500+ technical leaders reveals how enterprises are deploying AI agents—and why 80% already report measurable ROI.

Read more
“Using the API, we’re able to show the customers very early how they can save work and time, and start to change their processes very quickly.”
Darryl Sladden Staff Product Manager for AI, Box