Case study | Claude Cowork

How Brainlabs gave 1k+ marketers at its media agency an AI coworker with Claude Cowork and skills

Industry:
Professional services
Company size:
Large
Location:
North America

~400 Skills

authored by employees in four weeks

91% adoption rate

in North America

Brainlabs is a media agency with offices across the US, UK, LATAM, and APAC, running media and advertising campaigns for mid-sized and enterprise clients across industries. Over four weeks, the company rolled out Claude Cowork to its full workforce, with employees authoring hundreds of their own skills and automations.

With Claude, Brainlabs built:

  • A library of roughly 400 skills authored by employees in four weeks
  • A Cowork deployment reaching about 1,000 employees across the agency
  • A Notion-based repository of Cowork skills that non-developers can use directly
  • A Claude-powered “skills auditor” that reviews skills to find more efficiencies and consolidate the growing library
  • A Managed Agents setup inside Notion that triggers Claude when work changes state
  • A “suggest a skill” process so any employee can propose a new automation

The challenge

Scaling repeatable work across a large agency

An agency at Brainlabs’s size produces a steady cadence of campaign work with dozens of recurring workflows. The company’s roughly 1,000 strategists, media planners, data scientists, and creative leads spend significant chunks of their day on repeatable work: drafting creative briefs, QA-ing media plans, pulling client reporting, summarizing campaign data. Across that many people, every team rebuilding the same things by hand starts to add up fast.

For Brainlabs’s CTO Ben Vincent, the principle was simple. “If you’re doing something more than three times, you should try to automate it,” Vincent said. The company’s CEO Dan Gilbert wanted that principle applied across the whole business, not just the engineering org. The original target was to have Claude live across the entire workforce in a week.

How to create Skills

Follow our step-by-step guide to write custom skills that extend Claude's capabilities with real examples and practical patterns.

Read more

The solution

An authoring layer for skills

Brainlabs treated Cowork as the foundation, and skills as the layer on top. Over four weeks, Cowork went live across the workforce, with workshops to walk strategists, planners, and creative leads through how Claude could plug into the tools they were already using.

For skills, Brainlabs needed an authoring layer the same audience could actually use. The company made Notion the home for its org-wide skills library: employees store skills directly inside Notion, where the company’s knowledge base, meeting notes, and team workflows already sit. Notion packages each Skill and pushes it to GitHub for revision, while the Notion page stays as the source of truth.

“We’ve made all of them open,” Vincent said. “Anyone in the company can go in and read the details of any skill.” A “suggest a skill” process gave any employee a way to propose a new automation without going through engineering, and an org-wide skills guideline set the bar for quality. The rollout to get Claude live across the whole company took four weeks, during which time roughly 400 skills landed in the library.

The library spans the agency’s full range of work. Two examples Brainlabs has invested in heavily: an SEO audit skill, refined across thousands of iterations from the SEO team and built on a context layer drawn from over a decade of agency work; and a brand skill that produces presentation decks, social graphics, and one-pagers that stay on-brand without a designer in the loop. The audit skills alone number in the dozens, each with its own context layer.

Keeping the quality bar high as the library grew into the hundreds required a second piece, and Brainlabs built it as a skill itself: an auditor that reviews every other skill for duplication, overlapping instructions, and token inefficiency, then proposes consolidations and rewrites. “The skills auditor checks: have you done this in a clean way, is it concise?” Vincent explained. “We built it after versions 2, 3, and 4 of the library got unwieldy from over-enthusiastic agent creation across the company.” The team is also using the analytics API to see which skills are actually getting used inside chains of thought, so the library can grow on the basis of evidence rather than enthusiasm.

Security and governance were handled the same way, cautiously, and in stages. Data stays isolated by design: a Skill only pulls what the person running it is already authorized to access. Every skill also has a designated owner who reviews and approves changes before it goes live, so quality and access controls keep pace as the library grows.

The newest addition sits on top of all of this. Brainlabs is one of the early customers running Managed Agents inside Notion. “We use actions. We get them to look at the Notion boards, and when something is happening it fires off to Claude,” Vincent said. One example is a task agent called Get Stuff Done that works tickets on a Kanban-style board: a Notion agent tags a task with “Claude” when it judges the work complex enough, and the managed agent picks it up from there, drawing on the company’s skills library and connectors to Slack, Google Calendar, and other platforms to produce outputs like PowerPoints and research documents.

The team has put the agent to work on its own projects, including managing the Cowork rollout itself. The team is also evaluating the Claude Agent SDK for more complex server-side agents that would sit alongside the Notion-hosted ones.

Skills explained

Where do Skills fit in the Claude stack alongside prompts, Projects, MCP, and subagents? Learn what tool to use when—and how they work together.

Read more
“If you’re doing something more than three times, you should try to automate it.”
Ben Vincent CTO, Brainlabs

The outcome

~400 skills in four weeks, with agents on top

Four weeks after the rollout began, Brainlabs employees had authored roughly 400 skills covering everything from presentation-building to client reporting, with the library still growing as more people determined which parts of their own work fit the “more than three times” rule. Cowork sits underneath all of it, with about 1,000 employees handing off recurring tasks inside the tools they already use and picking up finished work on the other side. “We’re automating all the mundane tasks so employees can do the more strategic things,” Vincent added.

For Dan Gilbert, Brainlabs’s Global CEO, the biggest gains have been in the depth and consistency of the work itself. SEO audits used to vary in quality depending on which strategist ran them. The SEO audit skill changed that. “It’s one skill, refined across thousands of iterations from our SEO team, that captures the full universe of what to look for and what good looks like,” Gilbert said. “It doesn’t rely on what any one strategist happens to remember on the day.” Client reporting saw the same shift. “The strategists in the loop spend their hours on judgement, prioritization, and client strategy instead of mechanical assembly,” Gilbert added. For clients, this lands as a different service, not a faster one, with real-time coverage and expanded capability that wasn’t possible before.

Writing tasks see the same lift agency-wide, which matters because writing is a daily part of almost everyone’s job at Brainlabs. Cowork is preloaded with the company’s style guide and each person’s individual writing style, so drafts come out around 80% of the way there in Brainlabs’s voice rather than starting from a blank page. “That’s a real quality lift, especially for people whose core job isn’t writing,” Gilbert said.

Vincent uses Cowork as his own ideation tool. “I have a bunch of random ideas that I never have the time to explore,” Vincent explained. “Now I can write the idea down in Cowork, and Claude will go investigate, build me a document, and I have all the information I need.” With Managed Agents now firing inside Notion when work changes state, Brainlabs is seeing what proactive, not just reactive, automation looks like inside a working agency.

For Vincent, this is the foundation, not the finish line. “I think it’s going to go so far beyond where we are now,” Vincent said. “We’re going to have a bunch of agents hosted in a variety of places, which will expand our team’s capabilities for the deep strategic work that grows our clients’ businesses.”

“Now I can write the idea down in Cowork, and Claude will go investigate, build me a document, and I have all the information I need.”
Ben Vincent CTO, Brainlabs