Case study | Claude Platform

Braintrust revolutionizes talent acquisition and career growth with Claude

Industry:
Recruiting
Company size:
Small
Product:
Claude Platform
Location:
North America

25% more applicants

for Claude-powered job descriptions

$150K saved

with AI-powered talent screening

Braintrust, an AI-powered recruiting platform, uses Claude to speed up the hiring process for clients while empowering job seekers to advance their careers. With Claude, Braintrust has achieved:

  • 25% increase in job applicants for clients using Claude-powered job descriptions
  • 50% of clients using their AI-generated job description generator
  • Close to 90% of hires coming from matches rated as good or great
  • AI-assisted screening and interviews save recruiters significant time
  • 100% AI-powered talent screens, giving results in minutes rather than weeks, uncapping throughput and saving over $150K to date

Matching talent with opportunity at scale

Braintrust aims to revolutionize recruiting in today’s competitive talent landscape by addressing key pain points for employers and job seekers. The company faced the challenge of efficiently matching quality candidates with opportunities, given the overwhelming volume of applications for popular roles. Elena Luneva, Braintrust’s Chief Product Officer, highlighted the scope of this issue, saying “over 800 applicants might apply to a role, and only 10% are real.”

Building trust with ethical, high-performing AI

After evaluating several large language models, Braintrust selected Claude for its performance, ethical AI capabilities, and seamless integration with their tech stack. The team found that Claude excelled at producing ethical, unbiased content, which is crucial for professional tasks like conducting interviews and writing job descriptions. Emma Teng, Head of AI and Data at Braintrust, noted, “Claude’s ethical AI and safety-first design made it more attractive than other models.”

Claude’s 200,000-token context window was also invaluable for lengthy interactions. Teng explained, “This is very helpful for a 30 or 60 minute interview. We need to pass a lot of information to the model to produce the next response. This longer context window helped our implementation.”

Additionally, Braintrust’s existing Amazon Web Services (AWS) infrastructure made Claude an ideal choice. Teng elaborated, “Our overall tech stack is in the AWS environment. So being able to access Claude models in Amazon Bedrock was a great advantage.” The team found it easy to deploy Claude, leveraging AWS tools like CloudWatch for monitoring and troubleshooting.

Powering innovative AI features across the hiring lifecycle

Braintrust integrated Claude into key features to enhance their platform:

  1. AIR - AI Recruiter: Powered by Claude 3.5 Sonnet, this tool conducts initial screening interviews, saving recruiters time, giving more candidates a chance, and providing talent an experience where they are understood and listened to.
  2. Job Description Generator: This Claude-powered assistant helps clients quickly create compelling job postings, increasing the number of qualified applicants.
  3. Semantic Search: A feature in development that allows recruiters to search for candidates using natural language queries instead of rigid filters.
Braintrust product screen

Better outcomes for employers and job seekers

Integrating Claude has benefited both Braintrust’s clients and job seekers. Luneva reported strong adoption of the AI-powered features, noting, “50% of clients are already using the job description generator. Those jobs now get 25% more applicants because the descriptions are richer.”

AI tools are also boosting recruiter efficiency. Teng noted, “Recruiters would love to speak to more candidates, but it’s time-consuming. With AI conducting the interviews, you can spread your net a little wider. This is a win-win for recruiters and talent.”

Braintrust’s Claude-powered platform offers job seekers valuable career growth opportunities. The system provides personalized job recommendations and insights into candidates’ standing. This transparency allows talent to identify skill gaps and connect with mentors to enhance their qualifications.

Looking forward

Braintrust sees AI as key to making recruiting more human-centric and equitable. Luneva envisions a future where AI eliminates tedious tasks, allowing recruiters to focus on building meaningful candidate relationships and telling their company’s story. She explains, “AI is actually making things more human. You get rid of the fluff, the box-checking, the vanilla questions and recruiters can focus on finding the right person for the job.”

The company is excited about Claude’s potential to reduce hiring bias. Luneva emphasized, “With LLMs or AIs, there’s no bias from past experiences, so you get built-in diversity by seeing previously unseen candidates.”

As Braintrust continues to innovate with Claude, they aim to create a recruiting ecosystem that unlocks human potential, fosters diversity, and efficiently connects talent with opportunities. By harnessing AI, Braintrust is working towards a future where companies and candidates can thrive in a streamlined, transparent, and equitable hiring landscape.