Case study | Claude Platform

Brex reimagines spend management with Claude in Amazon Bedrock

Industry:
Financial services
Company size:
Medium
Product:
Claude Platform
Partner:
AWS
Location:
North America

$56.5 million

in annual salary savings across customers

94% compliance

rate vs 70% industry standard

Brex, the modern financial platform combining global corporate cards, spend management, banking and travel, is transforming expense management by integrating AI capabilities directly into their core product offerings with Claude in Amazon Bedrock.

Claude helps Brex to:

  • Automate 75% of expense transactions, achieving a 94% compliance rate versus the industry standard of 70%
  • Save customers 169,000 hours per month on expenses and accounting through automation
  • Save $56.5 million in annual salary costs across all customers
  • Review 100% of transactions with AI-driven anomaly detection at the line-item level

Rethinking expense management for AI-first experiences

With a goal of helping businesses spend smarter and move faster, Brex recognized that traditional spend management approaches were reaching their limits. Finance professionals spent countless hours reviewing expenses, while employees wasted time on tedious data entry instead of focusing on their primary work. The status quo required managers and auditors to click through numerous expense reports, often without clear context for why their action was required.

"Every company needs spend management from the moment they have a corporate card or bank account," said David Horn, who leads AI at Brex. "It's just the level of maturity and complexity that changes as they grow. With AI, we can abstract away most of that complexity, allowing both finance teams and employees to focus on what truly matters."

Selecting Claude for enterprise-grade reliability

After exploring various AI models beginning in 2023, Brex chose Claude for its technical capabilities and Anthropic's approach to model development and security.

"What we've valued about Anthropic is not just their powerful models, but how they've positioned them for enterprise needs," said Horn. "When I talk with customers about AI, data privacy is always their first concern—it's the critical foundation we have to address before we can even begin discussing capabilities."

Using Claude in Amazon Bedrock proved advantageous for Brex's enterprise implementation. Jin Shao, a software engineer at Brex, said, "Deploying Claude in Amazon Bedrock gives us seamless integration with our existing Amazon Web Services (AWS) infrastructure and services. Building effective AI applications requires more than just an LLM model—you need knowledge bases, prompt management systems, and robust security controls. Amazon Bedrock provides all these capabilities in one place, reducing our integration overhead."

The AWS environment aligns with Brex's enterprise security requirements, a key consideration with Brex growing its enterprise revenue 80% in the past year and now serving over 200 public companies Shao added, "Since we already host our services and databases on AWS, implementing Claude in Amazon Bedrock was a natural extension that maintained our security posture. This integration allows us to leverage AWS Identify and Access Management (IAM) for access control and keep all data processing within our existing security boundaries, essential for handling sensitive financial information."

Brex also benefits from the operational efficiency of the AWS environment. Shao noted, "The streamlined deployment and monitoring capabilities in Amazon Bedrock have accelerated our development process. We can rapidly test new Claude models as they're released and scale our implementation without managing separate infrastructure, allowing our team to focus on building innovative experiences for our customers rather than managing complex systems."

How Claude powers intelligent expense management

Brex decided to rebuild their platform with AI at its core. Tim Foster, Engineering Manager at Brex, says, "We've spent the past several months fundamentally reimagining the entire spend management stack. Instead of making incremental improvements, we looked at every touchpoint—from the employee submitting expenses, to the manager approving them, to the finance team auditing them, to the overall process optimization. Our central question has been: How can we exponentially improve our customers’ core financial workflows with AI? How can we rebuild each of these experiences from the ground up with AI at the core, rather than simply adding AI features to our existing workflows?"

Claude powers several key capabilities in Brex's reimagined platform:

  • Conversational expense submission: Their new spender experience makes expense management nearly invisible to employees. The system analyzes contextual information like calendar events, location data, and spending patterns to automatically categorize expenses and apply compliance rules without requiring manual input. This transforms expense management from a burdensome task into a seamless background process that increases compliance while eliminating administrative work.
  • AI-powered policy interpretation: Finance teams can upload policy documents directly into the system instead of complex rule configurations. The AI interprets these documents intelligently, eliminating the need to translate policies into technical rules or decision trees.
  • Intelligent expense auditing: An AI-first workbench transforms how finance professionals review expenses by proactively grouping related expenses, flagging policy concerns, and providing explanations with recommended actions. This makes each review more meaningful and efficient.
  • Contextual policy guidance: The system provides employees with relevant policy information before they spend rather than flagging violations after the fact. This creates a proactive approach to compliance that reduces policy violations while improving the employee experience.

Transforming finance operations through intelligent automation

Brex’s AI updates have significantly impacted finance teams and employees. Now, Brex automates 60% of expenses, saving customers about 73,600 hours monthly with auto-generated receipts and expense documentation.

These benefits translate to significant financial impact, with customers collectively saving $56.5 million in salary dollars annually. For individual finance teams, auto-generated receipts and documentation save an average of $21,500 in salary costs and 204 hours per year.

Beyond time and cost savings, Brex's AI-driven approach creates a more effective compliance environment. While the industry standard for expense compliance hovers around 70%, Brex customers achieve a 94% compliance rate. This is possible through AI-driven anomaly detection that reviews 100% of transactions and identifies out-of-policy spend at the line-item level.

"Our goal is to empower employees to spend with confidence knowing that they are making appropriate business purchases without needing to be a finance expert," said Horn. "Let's be honest—almost no one reads their company's spend policy from cover to cover. AI can transform this experience by providing contextual guidance at the right moment, before the spending occurs. Instead of flagging violations after the fact, we can proactively guide employees with relevant policy information exactly when they need it."

This approach enables finance teams to focus on exceptions rather than reviewing everything, creating a trust-based system that scales. Foster said, "We would rather have people review by exception rather than review as the default."

Building an AI-first future for finance operations

Brex is innovating at the intersection of AI and finance, working closely with Anthropic and AWS to expand their Claude-powered capabilities in spend management. Their vision extends beyond simple automation to create a new paradigm where AI guides finance operations.

"Like many companies, we're enhancing our existing workflows by adding AI capabilities," said Horn. "But the future we're building toward is more transformative—where customers won't need to navigate our traditional interface at all. Instead, they'll simply have conversations with an AI that understands their needs and handles the financial operations automatically. For example, having a deep understanding of the company’s policies and SOPs so that all review and audit actions for clear-cut spend cases can be fully automated, escalating only the grey areas to humans for judgment calls."

This collaboration with Anthropic and AWS aligns with Brex's belief that as AI advances, the differentiating value in spend management will shift from software features to compliance expertise, partnerships, and intelligent automation—areas where Brex excels.

"As AI makes software development more accessible, technical features alone won't differentiate solutions," said Horn. "What will really matter is our expertise in compliance and our strategic collaborations—things AI can't replicate. Those are exactly the areas where Brex excels, and why we'll continue to lead in spend management."