Case study | Claude Platform

Brian Impact Foundation powers their search for the next generation of social innovators with Claude

Industry:
Professional servicesBeneficial Deployments
Company size:
Small
Product:
Claude Platform
Location:
Asia Pacific

100x more candidates

reviewed with Claude - 20,000 vs 200

3x more reviews

per candidate for thorough evaluation

Brian Impact Foundation, a nonprofit focused on using technology to solve social problems, used Claude to help the team review 100x more candidates than the year prior, allowing the team to consider a much larger pool of innovators and create a more equitable process for identifying fellowship candidates.

Large impact, small team

In 2021, Kakao founder Brian Beom-su Kim pledged to give more than half his $8.9 billion net worth to social causes. He launched Brian Impact Foundation to support individuals and organizations using technology — especially AI — to solve social problems. Today, Brian Impact Foundation awards grants to nonprofit organizations and supports individual innovators through fellowships.

But like most nonprofits, the foundation operates with a lean team. Just 13 people manage millions of dollars in grants. “Even though you try your best to go through every candidate in a very equitable way, you run out of time and resources,” says Soomin Syd Kim, project director at Brian Impact Foundation.

Generative AI as a lever for scale

Soomin’s team turned to generative AI to help the organization expand its fellowship applicant pool and assess each candidate more thoroughly. They built a platform they call Benevolence Enhancing Expert System, or BEES, which uses Claude to turn massive amounts of data into an easy-to-read summary about potential fellows.

“Most of the data we use in the philanthropy sector is unstructured, so it is perfect for GenAI and large language models,” Soomin says, noting that it’s a similar problem faced by investors performing due diligence.

When selecting an LLM, she was drawn to Anthropic’s focus on safety, as well as Claude’s capabilities. “Claude’s long context window was significant for us because we process a lot of news articles,” she says.

Accelerating application review with Claude

The team uses BEES for two use cases: identifying prospective fellowship candidates and reviewing fellowship applications.

BEES first gathers diverse types of data related to social problems and innovation from the open web. It sends the raw data to Claude to extract potential candidate information, summarize the contents, and analyze the quality, structure, and type of the data. Then, using information that meets a certain quality threshold, Claude organizes the information based on the criteria the foundation uses to assess applicants.

Information is surfaced to reviewers in a custom web app designed to make it easy for them to review everything about the prospective candidate or applicant: various kinds of information that might help Brian Impact Foundation understand their work as an innovator.

Previously, reviewers had to conduct laborious manual searches to gather information about each prospective fellow. “This is really huge in terms of improving efficiency in resource allocation,” Soomin says.

How Claude drove a 100x increase in candidates

Prior to selecting Anthropic for foundation models, Brian Impact Foundation relied on members of its expert network to recommend candidates for fellowships. The team knew they were potentially missing out on supporting innovators who could benefit from the foundation’s support, but they simply didn’t have the time or resources to broaden their search.

Last year, with Claude, they reviewed over 20,000 candidates—one hundred times more candidates than the previous year.

Claude also accelerates the process of reviewing fellowship applications, enabling the team to study every applicant deeply and select fellows based on the most thorough review possible. “We tripled the number of reviews for each candidate,” Soomin says.

With Claude, Brian Impact Foundation can be confident that it’s supporting the most deserving social innovators without diverting resources away from its core mission: creating positive change.

Partnering with Anthropic has helped our team of 13 discover a larger number of fellowship applications and review every application more thoroughly. This enables us to increase equity in our fellowship application process, strengthening our mission to support innovators using technology to make the world a better place.

- Soomin Syd Kim, Project Director at Brian Impact Foundation