Case Study

Speeding up new medicine discovery

Results

  • 30,000+: Employees with Claude access (all)
  • Dozens: Internal data sources connected, with thousands more under consideration, via MCP integrations
  • ~2 mo → ~5 min: Time to answer a real-world evidence question

Background

Bristol Myers Squibb is one of the world’s largest pharmaceutical companies. Over decades, it has amassed one of the deepest scientific archives in the industry, spanning research, clinical, manufacturing, and commercial data. BMS wanted to connect its people, systems, and institutional knowledge to unlock data and expertise long trapped in the disconnected systems that define biopharma today—across its entire value chain, from early drug discovery through manufacturing quality and commercial operations. The company began using Claude in 2023, selecting Anthropic’s models for their large context windows and high-quality reasoning.

Impact

In May 2026, BMS selected Claude Enterprise as its company-wide AI platform, chosen for its agentic capabilities, security posture for regulated environments, and rapid pace of innovation. BMS first rolled out Claude Code to its global developers and data scientists, now more than 3,000 strong, freeing them from having to build and maintain their own orchestration and agent infrastructure so they could focus on building new products instead. Along the way, BMS codified its design patterns and technical stack into Claude Code through Skills and MCP integrations, improving output consistency and accelerating developer onboarding. The company is now exploring how to extend this model to help scientists, manufacturing teams, and sales representatives ramp up faster and focus on higher-value work. As Claude Code was adopted, BMS expanded its rollout and now plans to bring Claude Cowork to all 30,000+ employees.

BMS is embedding Claude into the work of bringing medicines from research to patients. Across the company, the goal is to make decades of siloed data instantly accessible and actionable, no matter where it lives or which function owns it. Using Claude, researchers can query, work with, and analyze company data directly instead of relying on dashboards built by internal teams. Claude now works across the 30 to 40 external medical records and claims databases BMS subscribes to, cutting the time to generate an answer to a real-world data question from up to two months to five minutes or less. Scientists connect lab notebooks and past studies to find drug discovery opportunities and pursue investigations faster, across a broader span of data. BMS’s teams are already exploring how Anthropic’s newly announced Claude Science can help the company move faster across early-stage discovery. That same spirit of exploration extends beyond the lab: operations teams are beginning to query HR software and IT service management systems in plain language, without relying on engineering teams.

Each model generation widens the scope of work that BMS entrusts to Claude. With Claude Opus, the company’s experts are treating Claude as a PhD-level advisor and thought partner. There are also several new use cases currently under evaluation. Looking ahead, BMS is considering how it might apply Claude’s most powerful available models to explore autonomous task work with a human in the loop. For example, an employee could hand Claude a task—resolving an HR or IT request that spans several systems, or connecting lab notebooks and past studies to find new avenues for drug discovery—with Claude reasoning through which internal systems to use and how to structure the work, drawing on the company’s library of MCP integrations.

ā€œMost enterprise AI stops at the chatbot. The real prize is the untapped value still trapped behind decades of data silos… Anthropic’s Claude gives us the agentic capabilities, pace of innovation, and security necessary to connect our systems.ā€
Greg MeyersEVP and Chief Digital and Technology Officer, Bristol Myers Squibb