Case study | Claude Platform

How Bubble powers an AI agent that turns prompts into production apps with Claude

Industry:
Software
Company size:
Startup
Location:
North America

~30% increase in user satisfaction

With the Claude-powered AI editing agent, compared to the previous model provider

2x first-week user activation rate

After launching the Claude-powered AI app generator

Bubble is a no-code AI app development platform with more than six million users who’ve built more than seven million web and native mobile apps. Its Claude-powered AI agent builds in Bubble’s visual development language, so users can move between AI chat and visual editing to launch and scale applications.

With Claude, Bubble:

  • Doubled first-week activation rate and first-month retention after launching the Claude-powered AI app generator
  • Increased user satisfaction with the AI editing agent by ~30% compared to the previous model provider, with positive feedback rates rising from ~70% to ~90%
  • Adopted Claude Code across the majority of the engineering team, with all new hires now onboarded to it on day one
  • Reduced inference costs while maintaining app generation quality
  • Shipped backlog items previously not worth the effort, including a frontend migration from jQuery to SolidJS

The challenge

Closing the gap between first prompt and first app

Bubble has always believed that the best way for non-coders to build apps is to speak to a computer in their language, not in code. But before AI, visual development languages required a significant time investment to learn, and new users often churned before reaching the moment where things clicked.

“The #1 business challenge we solved was showing value to users faster,” said Zachary Tessler, AI Engineering Lead at Bubble. The team started with a page generator, then built a Claude-powered AI app generator that created full working apps from prompts. The results were immediate: first-week activation doubled, and twice as many users were still active at the end of their first month. But generating a complete app in one pass wasn’t enough: users needed to iterate on what the generator produced, to move past prototypes into real products. That’s why the team built the Bubble AI Agent, a Claude-powered assistant that helps users refine and extend their apps from within the editor.

Claude Code

Anthropic's agentic coding tool. Claude Code understands your codebase, edits files, runs commands, and helps you ship faster.

Read more

The solution

Selecting Claude for reasoning quality

Bubble’s team evaluated multiple model providers before choosing Claude, prioritizing reasoning quality, low latency, and user control. “Reasoning quality is a top consideration,” Tessler explained. “It helps a user decompose complex and potentially ambiguous requests into discrete actions that address their query.” Latency mattered because the agent needed to keep pace with users building apps in real time. And the team wanted users to stay in the driver’s seat, with the agent surfacing its plan and letting users approve changes before anything was applied.

The experience also needed to feel native. “Not a separate AI tool bolted on, but a natural extension of the way people already build on Bubble,” Tessler noted.

After switching from their previous provider to Claude, Bubble built an internal evaluation suite to benchmark each model upgrade. When they moved to Sonnet 4.6, it matched the output quality of larger models at lower cost and faster response times. “The resulting apps still have all the sophistication and visual quality we were previously seeing, but with much faster responses,” Tessler said.

From chat window to working app

The Bubble AI Agent is a chat window inside the editor. Users type what they want, whether that’s a question about how Bubble works or a request to add a feature to their app. On the backend, Bubble enriches each message with context about the user’s app: its elements, data schemas, and logic. Claude also receives extensive instructions about Bubble’s visual development language and a set of Bubble-specific tools for modifying apps.

The agent proposes changes, the user approves them, and the edits are applied. Users move fluidly between chatting with the agent and editing their app with Bubble’s point-and-click tools. The agent can access broad editor functionality, from the built-in issue checker (similar in spirit to a type-checker on source code) to the full range of Bubble components and workflows, so it can generate complete user interfaces, data schemas, and executable logic, all visually editable afterward.

“Our agent is built in langchain and langgraph, so migrating from other models over to the Claude API itself was a minimal amount of work,” Tessler added. The bigger investment was the evaluation suite: testing each model swap against quality, latency, and cost to make sure nothing regressed.

Choosing the right Claude model
Choosing the right Claude model

Learn when to use Haiku, Sonnet, or Opus to get better results and stay inside your rate limit. A practical guide to picking the right Claude model.

“It’s less about things we couldn’t do and more about things that weren’t worth attempting before. The effort-to-reward ratio has shifted significantly.”
Zoe Lapomme Engineering Manager, Bubble

The outcome

Cleared backlogs and a growing builder ecosystem

After switching to Claude, user satisfaction with AI-driven edit requests increased by approximately 30%, with positive feedback rates climbing from roughly 70% to 90%. Latency improvements and better component and UI generation quality both contributed.

Internally, Claude Code has changed how Bubble’s engineering team thinks about what’s worth building. The majority of engineers use it, and all new hires are now onboarded to it on day one. “It’s less about things we couldn’t do and more about things that weren’t worth attempting before,” said Zoe Lapomme, Engineering Manager. “The effort-to-reward ratio has shifted significantly.”

The Notes panel and style variables subtab in the Bubble editor, for instance, had been sitting on the backlog because the migration work wasn’t justified. Using Claude Code to move the frontend from jQuery to SolidJS and implement new designs lowered the bar enough that the team actually shipped it. Onboarding has shifted too: bringing new engineers and contractors up to speed on an unfamiliar codebase is meaningfully faster. “Everyone’s had Claude Code from the start, but it’s hard to imagine doing it the old way now,” Tessler said.

Beyond Bubble’s own product, builders in the ecosystem are shipping Claude-powered apps through the platform: chatbots, content generation tools, document analysis workflows. Agency partners are building Claude-powered templates and plugins that other Bubble users can deploy, so the adoption compounds. Claude API integrations have trended upward over the past year, with Q1 2026 the strongest quarter to date.

Looking ahead, Bubble is integrating its app debugging tools with Claude so users can fix logic bugs directly, and adding multi-modal features like sharing app screenshots to iterate on generated UIs. “A Bubble user can connect to the Anthropic API, design a full conversational UI, and ship a Claude-powered product in hours rather than weeks,” said Theo Goldberg, Partnerships Lead. “The compound effect across six million builders is what excites us most.”

“A Bubble user can connect to the Anthropic API, design a full conversational UI, and ship a Claude-powered product in hours rather than weeks.”
Theo Goldberg Partnerships Lead, Bubble