bunq is Europe’s second-largest neobank, built to serve people and businesses with an international lifestyle. Founded in 2012 by Ali Niknam, bunq empowers 20 million users across Europe to spend, save, budget, and invest through a single user-friendly app.
bunq selected Claude after extensive A/B testing showed it consistently excelled at the complex planning capabilities their support scenarios require. Failed payment investigations, for instance, require checking cards, accounts, balances, and transactions in precise sequences. Claude demonstrated superior ability to reason through these multi-step problems while maintaining the precision needed for their agentic workflows. “When we benchmarked the best models, Claude came out on top,” explains bunq’s Machine Learning Engineering Lead.
With Claude, bunq:
- Investigates complex banking issues autonomously, planning and executing multi-step investigations for failed payments, transaction disputes, and account issues
- Processes documents instantly using image recognition to handle receipts and verify documents automatically
- Enables real-time multilingual support as the first bank to launch speech-to-speech AI translation, allowing users to speak with support agents in their native language
- Powers rapid onboarding by automating verification processes that enable 5-minute account opening
- Generates precise structured outputs like error-free JSON essential for backend automations
The problem: Complex banking queries at massive scale
Banking support isn’t simple. A single failed payment query might require checking the card status, verifying account details, confirming balance availability, and analyzing the transaction itself—all while maintaining security and accuracy. For a neobank serving 20 million users across Europe with different languages and banking needs, traditional support models couldn’t scale.
bunq needed more than a chatbot. They needed an intelligent system that could reason through complex, multi-step investigations while producing the precise structured outputs their automations required. A single JSON formatting error could break entire workflows. The challenge was finding an AI model that combined sophisticated reasoning with absolute precision.
Building an intelligent banking assistant
“From the very beginning, our goal with AI has been simple: make life easy for our users,” says bunq’s Machine Learning Engineering Lead. “To do that at scale, we built agentic workflows where AI works hand-in-hand with code to solve problems.”
The transformation began with Finn’s launch in 2023 as a conversational assistant to help users search their finances and navigate the app. But bunq’s vision went far beyond basic assistance. They built a multi-agent system that could securely act on behalf of users if they asked it to —investigating issues, processing documents, and executing complex banking operations.
In 2024, bunq became the first bank to launch real-time speech-to-speech AI translation, a breakthrough that exemplified their approach to making banking accessible. Users could now speak to support agents in their native language, with Finn translating in real-time. Combined with app translation into 38 languages, this broke down barriers that had long excluded millions from modern banking services.
The implementation was remarkably swift. Thanks to bunq’s in-house LLM router—which manages different models, providers, and configurations—adding Claude took just days. “Our internal benchmarks and LLM router made it easy to test and integrate quickly,” the team notes. “The Anthropic team was always on hand to support us, from optimizing prompts to scaling up capacity.”
The outcome: approximately 80% automation with instant account access
The results demonstrate significant improvements across all metrics. With Claude’s advanced reasoning, bunq’s automated resolution rate improved by 8%, bringing their total automation to over 80% of all support tickets. Users get faster, more reliable answers without waiting in queues or navigating complex phone trees.
The impact extends beyond user support. Engineering productivity improved instantly with Claude Code—new developers now contribute meaningful code in 16 hours instead of 40, a 60% reduction that accelerates product delivery across the organization. “This combination made implementation seamless and much faster than we’d experienced with other models,” the team reports.
Most importantly, bunq has redefined what banking can be. Account opening that once took days with paperwork and branch visits now takes 5 minutes. “We hear from new users all the time that they’re amazed at how quick and seamless the experience is,” says the ML Engineering Lead. “For them, it’s not just about speed, it’s about freedom. Instead of waiting days or visiting a branch, they’re up and running in minutes.”
Looking ahead, bunq sees enormous potential to expand Finn’s capabilities. The team envisions users simply asking Finn to “set aside 20% of my income for taxes” or “move €50 from my main account to my vacation savings” and having it done instantly.
“We’re just scratching the surface of what AI can do for banking,” the team explains. “Anthropic’s focus on trust, safety, and reasoning aligns perfectly with bunq’s mission to make life easy without ever compromising security.”