Voice of the CEO

Canto rebuilds its operating model around agents with Claude

Thousands of organizations use Canto’s digital asset management software to organize, find, and share their brand content. Founded in 1990, the JMI Equity-backed company has about 260 employees. Since joining in August 2022, CEO Wain Kellum has moved the company toward an agentic operating model, with Canto’s own agents on Claude performing GTM functions, handling half of the support tickets, committing code, and closing out manual work in finance. He talked with us about why a CEO has to build before leading, why adoption runs through managers, and the data cleanup that comes before any agent can be trusted.

With Claude, Canto:

  • Started at the top, with the CEO building and shipping his own app before asking the company to work differently
  • Raised output across its global engineering team, with early adopters reaching 3X, and rebuilt its product development lifecycle around AI
  • Made Claude part of every manager’s weekly 1:1s and AI goals part of performance reviews, so adoption spread through managers and shared wins
  • Reconciled conflicting data across Salesforce, finance, and support systems so agents could operate reliably
  • Now runs agents on GTM motions, support tickets, code review, QA, and manual finance work, adding 5 points of cash EBITDA in 2026

Anthropic: Where did all of this start for you?

Wain Kellum, Canto: Engineering was our early adopter, so I started looking at this through that lens last year. It became clear that the nature of the work itself had changed. When I looked across our global engineering team, I saw a real disparity in how engineers were using the tools, and in their output, as they learned to work in a new way. In some cases we saw 3X the output from early adopters, and we wanted that same outcome for every engineer.

Our engineering leaders developed and rolled out an impact score metric so we could measure productivity. Our managers were able to start using this metric to train and coach each engineering team on the best way to use skills and agents to get work done as quickly as possible. Enabling our engineering teams on the tools translated directly into greater impact.

As that 3X productivity started to spread, engineering sped up significantly, and what had been a very good product development lifecycle began to get in the way. We either had to slow down engineering or speed up every other part of product development, and many of the steps in our process had become bureaucracy. So we developed a new AI-driven product development lifecycle that streamlined everything else involved in developing and launching products. We found that you don’t have to trade speed for quality, but you do have to redesign the workflows and let AI tools do much more of the work. That means bringing people along on the journey and completely rethinking job responsibilities and how Product and Engineering partner.

How hands-on do you and your executive team really need to be?

Kellum: I strongly believe that to lead in today’s world, you have to become a builder yourself. I started with a simple app, then decided I wanted a version on the Apple App Store with Apple Health integration, which became its own project.

As a non-engineer, I got where I wanted in a surprisingly short time, but it forced me to use a range of tools: Claude Design, Claude Code, and a browser sidebar for the web server, the database server, and all the Apple developer tasks. That gave me firsthand experience of the new interface for how work gets done, and it let me see the gap on our own team clearly. Transformation only happens if the CEO leads from the front, and that’s hard for a lot of us, because our job descriptions have changed too.

How do you get people to change how they’ve worked for years?

Kellum: We made Claude available to the entire company and had a thoughtful rollout. We found that until a person has enough experience with the tool to understand what’s possible, access alone has little impact on productivity. We could have slow-rolled the process, but we were eager to get the company down the learning curve as quickly as possible so we could collectively start building a different, faster, and more efficient operating model.

Our People team launched an AI FYI program, which pushed out weekly enablement, created space for live share-outs, and built a lively Slack community where team members share AI learnings, successes, and failures as they experiment. We asked every manager to include a touchpoint on Claude in their weekly 1:1s, and we integrated AI goal setting into our twice-yearly performance cycle.

As CEO, I made it one of my key themes that everyone’s job description has changed, and that if we didn’t each evolve, we wouldn’t be competitive in the workforce of the future. When people showed high usage, I scheduled time with them so they could tell me what they were doing, and together we’d try to articulate the specific benefit of what they had built. We made sure the wins with a great ROI or a better outcome were showcased and celebrated company-wide. Once we were comfortable that adoption was widespread, our functional leaders could reimagine their departments.

“As CEO, I made it one of my key themes that everyone’s job description has changed, and that if we didn’t each evolve, we wouldn’t be competitive in the workforce of the future.”
Wain Kellum CEO, Canto

Once people were on board, how did you organize the company around it?

Kellum: Once engineering had evolved, we pushed every function to reimagine its work the same way. This is primarily a people transformation, so we tasked our Chief People Officer with the role of Chief Transformation Officer. She is accountable for working with the functional leaders to move to an agentic operating model, aligning people, process and technology.

With so much you could hand to agents, how did you decide where to start?

Kellum: We ran an exercise: assume we’d bought only the customers and the ARR they generate, nothing else. If we’d designed the business for an agentic operating platform from day one, what would we build? That produced a long list of things to build. It also showed us we could run a very different operating model, and that we had skill gaps to close to get there. Team members at every level became builders. Some agents have been built by individuals, some at the functional level, and our AI Ops team has gone deep on the biggest bets. That approach let us move quickly.

Our Canto Risk Bot is one example. It uses Claude to pull together signals like product usage, support tickets, customer calls, and external intent data into an AI-scored churn risk assessment on the Salesforce renewal opportunity. When an account manager confirms the risk, a tailored mitigation plan with owners and escalations kicks off, and their feedback trains the bot until it’s accurate enough to automate that confirmation.

In RevOps, the team runs 15 Claude-powered agents in Slack that pick up Salesforce requests, debate the right solution, and build it, with human approval at each stage. The agents write what they learn back to shared documentation, so each ticket makes the next one faster.

What caught you off guard along the way?

Kellum: For a legacy company that wasn’t designed agentically from the start, there’s a meaningful data problem. Once you have a list of what’s possible, data is the obstacle you have to address.

At Canto, what counted as a ‘product’ in Salesforce was different from what it meant in our finance system, and different again in our support systems, largely because each vendor uses its own taxonomy. Agents can’t operate reliably on data that disagrees with itself. Most AI roadmaps underestimate this work, so plan for it explicitly.

What are you still figuring out?

Kellum: Governance, guardrails, and security. As agents make real decisions, we need to know what guardrails apply and who owns them, and agents with access to our systems and data are a new attack surface. We’re also looking for better ways to host and operate mission-critical agents than running them on our own cloud infrastructure and managing them ourselves.

And the customer experience matters more than efficiency. If we over-optimize for efficiency at the customer’s expense, we’ve failed.

How is this changing what you offer your own customers?

Kellum: All of this is the backdrop for a broader shift in our product. Today, thousands of organizations use our software to get things done. We’re moving toward software that customers simply tell what they want, with many tasks completed without anyone ever asking. We’re rebuilding how we operate and rewriting what we sell at the same time.

So how do you know it’s actually working?

Kellum: It shows up in the work first, then in the numbers. Agents handle half of our support tickets, and they pick up some tickets on their own, generating and committing the code. Agents are also working on code reviews, UX, and QA tasks, which increases our velocity. We are midstream in our effort and have already added 5 points of cash EBITDA, and we expect to add meaningfully more next year while we continue to grow the top line.

Every company I’ve been part of has needed to become more profitable as it scales, and most of us have managed that over the decades. What’s possible now, especially as agents get smarter and more autonomous, is reaching a level of profitability at scale that didn’t seem realistic before, while still investing heavily in product innovation. That’s the north star: an agentic operating model that gives customers an extraordinary experience and generates more than enough to fund what we build next.

If another CEO asked you where to begin, what would you tell them?

Kellum: Start by becoming a builder yourself, because you can’t lead a change you haven’t felt. Then the work is cultural: changing how people work, changing each leader’s view of their own job, and putting measurements in place so you can track progress. The work is never done. We want our AI-assisted areas to keep getting better and more autonomous, and we want to keep teaching everyone at Canto to be a better builder so they can future-proof themselves and thrive in what comes next. I believe we owe it to our people to prepare them to thrive in this new era of how work gets done.

“Start by becoming a builder yourself, because you can’t lead a change you haven’t felt.”
Wain Kellum CEO, Canto