Canva empowers employees across teams with Claude

Try Claude
Contact sales
Industry:
Software
Company size:
Medium
Product:
Enterprise plan
Partner:
Location:
Asia Pacific
5,000 employees
empowered with Claude for Work across all teams
65% adoption
reporting daily AI use for productivity

Read more
Next

Video caption
Next

Read more
Next

Video caption
Next

Prev
Next

Canva, a leading design and collaboration platform with over 5,000 employees, empowered their teams with Claude for Work, resulting in rapid demand and widespread adoption across the organization. Claude quickly became a highly popular ‘go-to’ tool, with employees showing remarkable enthusiasm for its capabilities. From engineers to product managers, teams across Canva use Claude to bring their ideas to life.

With Claude, Canva:

  • Democratizes prototyping, allowing employees to create designs without specialized tools
  • Boosts engineering productivity with powerful code generation
  • Allows team members to quickly write copy in the correct tone and nuance, ideal for polishing content and allowing brand voice consistency
  • Empowers business teams to create custom solutions independently

Building an experimental AI ecosystem

When Canva began formalizing and expanding their AI assistant tooling in mid-2024, they approached it differently than traditional technology rollouts. They embraced a top-down philosophy driven by their founders, which aimed to help empower Canva’s workforce through familiarity with the technology. Samantha Garrett, who heads Canva's internal AI Solutions team within the IT Department explains, "We knew it was up to us to give our team the space and time to test, learn and discover what good prompting looks like.”

Instead of locking in a single AI vendor, Canva deliberately created an ecosystem of AI tools to offer their employees. Garrett explains, "We knew there would be rapid developments in different tools that would benefit different groups. We wanted to provide room for experimentation."

Why Claude stood out in Canva's AI toolbox

In this multi-vendor environment, Claude stood out as a great ‘go-to tool’ for many employees. Garrett notes, "Claude has been an extremely popular choice over the last six months."

Demand for Claude licenses quickly outpaced supply, creating enthusiasm within the company. As Garrett recalls, "We had people begging for Claude accounts—literally."

Beyond its technical capabilities, Claude's approachable interface and communication style were key differentiators. "People can't pinpoint it, but Claude has this vibe in the way it responds. The way it communicates leaves you feeling warm afterwards."

Another crucial factor was the enterprise-ready nature of Claude for Work. "We felt Claude was built enterprise-first, with all the features we truly care about. Even though it was very early days for Claude for Work, we were impressed by their roadmap and saw it as a product that would continue to evolve in ways that would align with what we needed,” said Garrett.

How Claude enhances work across Canva

Claude's integration into Canva employees' workflows supports several key use cases:

  • Design prototyping: Designers use Claude to simulate and iterate user testing of Canva templates, with Claude populating templates with content from screenshots.
  • Component building: Teams build interactive components that can be tested with real users without developer resources.
  • Product visualization: Product managers use Claude to develop prototypes of new features and visually explain concepts to engineers or designers.
  • Collaboration: Product managers and designers use Claude's Projects feature to maintain context about product design styles, principles, and philosophies, creating reusable workspaces for consistent outputs.
  • Code generation: Engineers provide "overwhelming feedback about Claude's excellent capabilities" in writing and optimizing code.

Garrett explains: "One product manager commented, 'Claude has allowed me to create prototypes I wouldn't have attempted otherwise, giving me a visual way to communicate my ideas to the team.'" The Projects feature has been valuable, allowing teams to build design knowledge repositories for Claude. "It's enabling people from non-design backgrounds to express concepts in a completely new way."

From AI everywhere to AI impact

Encouragement in testing, learning and experimenting with AI tools has quickly cultivated a culture of collaboration among Canva’s team, with employees regularly sharing their AI successes with one another. Garrett says, "We have internal Slack channels for sharing AI success stories. People regularly post videos showing 'here's this cool thing I did with Claude.'" Canva’s internal education team, Canva University, has also put together ‘AI school’ content for employees to learn and implement AI. This has contributed to 65% of team members recounting that they use AI to increase productivity and effectiveness either “everyday” or “often”.

Looking ahead, the company is shifting from "AI everywhere" to "AI impact," to better quantify the productivity gains and business benefits of their AI investments.

Navigating the AI future with Claude

Canva's AI journey represents a shift in technology adoption within organizations. Garrett reflects, "Never before have we seen new technologies adopted so quickly and integrated so meaningfully as part of the day-to-day.”

In this evolving landscape, Canva employees value Claude's enterprise capabilities, user-friendly interface, and high-quality outputs. Garrett concludes, "It's key to encourage teams to experiment and learn as they go in a space that’s changing so quickly. Rather than waiting for all the answers, giving people the space to test ideas and adapt helps us grow with the technology—and shape where it goes next, together."

Next

Video caption
Next

Prev
Next