Case Study

How Capitec uses Claude to safely serve 26 million bank clients

Industry:
Financial services
Company size:
Large
Product:
Claude Code
Partner:
AWS
Location:
EMEA

About 30% less call-center time

with Capitec Pulse working out why a client is calling before anyone answers

One engineer, four months

to rebuild internet banking with Claude Code

Capitec is one of South Africa’s largest banks by client volume, serving over 26 million clients. Just over half of those clients do nearly all of their banking through the Capitec app rather than in a branch. Keeping that app running falls to around 150 engineers, part of a technology team of about 1,000, who rebuilt it on Amazon Web Services (AWS) after years of strain. Capitec has since adopted Claude across the whole business, from Claude Enterprise on the desks of HR and marketing to Claude Code in the hands of engineers, and in the agents, running on Amazon Bedrock, that pick up when a client calls, so that every part of the bank can serve their clients better.

With Claude, Capitec:

  • Cut call-center handling time by about 30% and raised client satisfaction by roughly 35% with Capitec Pulse, which runs on Claude through Amazon Bedrock and works out why a client is calling before the call connects
  • Rebuilt internet banking to staff pilot in four months with a single engineer and Claude Code
  • Runs Claude against 600 production Amazon Aurora PostgreSQL databases through read replicas and a cost-checking proxy, with no AI-caused incident to date
  • Screens every code commit with Claude before a senior engineer sees it, sending back at least half that miss the quality bar
  • Leads with working prototypes that HR and marketing teams build themselves in an afternoon

The challenge

A day a week for building products

A few years ago, Capitec’s systems started reaching their limits. Capitec had built them to serve perhaps five or ten million clients comfortably, and they were now carrying 26 million. “We were at the edge of what the systems would yield,” said Andrew Baker, Group CIO at Capitec. Rebuilding on AWS ended the run of month-end outages, but support still consumed most of the engineering team’s time. “Seventy percent of our time was audits, support, uptime, what happened to this,” Baker said. “And then we would try and do a day a week worth of product development.”

Capitec entered 2026 convinced that AI could change that balance, and chose six experiments to find out how. Before it could run any of them, it had to answer a harder question. How could a bank let a model near its production systems without risking a database-driven outage?

The solution

Asset protection first

Capitec made its backbone safe for AI before it built anything with AI. “The biggest thing we didn’t do is focus on asset creation,” Baker said. “We focused on asset protection.”

The AWS rebuild had already separated the systems that write data from the systems that read it. Capitec’s own engineers built the bank’s guardrails on that split. At present, no model can reach a system that writes data, so Claude queries read replicas instead, and every query passes through a proxy that Capitec built and open-sourced to estimate its cost and reject anything too expensive. The set-up now protects 600 Amazon Aurora PostgreSQL databases. “It can’t drop tables, it can’t delete, it can do nothing, and it cannot shock our ecosystem,” Baker said. “We’ve never had an incident caused by AI to date.”

With the guardrails in place, Capitec let people choose their own tools. Engineers chose Claude Code, and many were asking for Claude Code before the bank rolled it out. “From a software development perspective, Anthropic was way ahead,” Baker said. “The decision to use Claude wasn’t even a decision.” HR, marketing and the rest of head office moved to Claude Enterprise the same way. “We don’t tell people what tool they should use,” Baker said. “They just use it.” Developers work in Claude Code through Claude Enterprise, while Capitec’s own servers reach Claude through Amazon Bedrock.

One engineer rebuilds internet banking with Claude Code

For an app-first bank, internet banking is a second digital channel, and every year Capitec resolved to fix it and never found the people. Recently, Capitec decided it was time to prioritize rebuilding and made internet banking one of the six experiments. The experiment came with one condition. A single engineer would rebuild it with Claude Code, so that the bank could learn what one person and a coding agent could do together.

The engineer had never seen the codebase, and he spent his first week questioning whether the mission was possible. Then he attached the repository to Claude Code and started working through it. Within four months he had chosen a framework, planned how to take the system apart, and decided to retire the old internet banking APIs in favor of the app’s more modern backend. “What he showed me after a month, I was truly shocked,” Baker said.

The build reached the staff pilot, and six engineers hardened it for release in November 2026. The bank learned as much about people as about code. “The engineering challenge was easier than the human challenge,” Baker said. “We weren’t braced for the fact it was going to be successful.”

Delivering better client service on calls

Before Capitec Pulse was introduced, clients who called were asked questions to work out the reason for the call.

Capitec Pulse turns that call around. Clients call from inside the app, already logged in, over a voice service built on Amazon Connect. In the seven seconds it takes a caller to move through the menu, agents built mainly on Claude Haiku and Claude Sonnet, running on Amazon Bedrock, assemble a picture of what has probably gone wrong, and the person who answers opens with it. “We would say, hey Eduardo, I see you are trying to increase your limits. Would you like me to help you?” Baker said. Where the system cannot anticipate the problem, it stays quiet. “Let’s either be accurate or say nothing,” Baker said. Capitec Pulse holds that picture in memory and destroys it the moment the call ends.

Leading with prototypes

Across head office, the change is in how an idea travels from the person who has it to the engineer who builds it. “Half the problem of an organization is context transfer,” Baker said. A head of marketing used to describe an idea in a meeting, and engineers built something that was never quite right. Now marketing arrives with a prototype, built in five hours with Claude, and Baker can see exactly what they mean. HR brought him its idea for performance insights the same way, as a working heat map rather than a requirements document. “We now lead with AI-driven prototypes instead of complex business requirements documents,” he said.

“It can’t drop tables, it can’t delete, it can do nothing, and it cannot shock our ecosystem. We’ve never had an incident caused by AI to date.”
Andrew Baker Group CIO, Capitec

The outcome

Faster for clients, safer for the bank

The clearest results are the ones clients feel. Capitec Pulse cut call-center handling time by about 30% and client satisfaction rose by roughly 35%. Internet banking reached a staff pilot in four months with a single engineer. Behind both results sits an AI estate that has never caused an incident across 600 production databases.

Engineering has changed pace as well. Commit and pull request volume has grown roughly tenfold, so Claude screens every code commit before a human reviews it and sends at least half back for falling short of the bank’s standards. “We engineered all of Capitec’s backbone to be AI tolerant,” Baker said. Faults the team would once have left alone now get investigated. When one message out of a billion in a day was delayed by three seconds, Claude Code mapped the environment and found the cause, and auditors now query Capitec’s log systems through Claude themselves rather than waiting for an engineer to find the file.

Internet banking went to production in November, and the bank is investing heavily in agentic testing, where Claude has already found faults no human tester would have tried. “The stuff that we get to now, we couldn’t have dreamt of getting to,” Baker said.

“From a software development perspective, Anthropic was way ahead. The decision to use Claude wasn’t even a decision.”
Andrew Baker Group CIO, Capitec