Case study | Claude Platform

Carta Healthcare cuts clinical data processing time by 66% with Claude

Industry:
Healthcare
Company size:
Medium
Product:
Claude Platform
Partner:
AWS
Location:
North America

Up to 66% reduction

in time required for clinical data abstraction

+50% cost savings

on abstraction work while maintaining the industry’s highest quality data

Advancing Claude in healthcare and the life sciences
Advancing Claude in healthcare and the life sciences

Transform healthcare from insight to action

Read more
Claude for Healthcare
Claude for Healthcare

Claude helps healthcare organizations move faster without sacrificing accuracy, safety, or compliance. Less administrative work, more time with the people you serve.

Read more

Carta Healthcare began with a simple frustration at Stanford Children’s Hospital: slow, manual data collection was holding back meaningful progress. That challenge sparked a new idea to pair AI with clinical expertise, to make clinical data abstraction faster, higher quality and lower cost, what Carta refers to as “hybrid intelligence.”

With Claude, Carta Healthcare:

  • Reduces clinical data abstraction time by up to 66% while improving data quality
  • Enabled processing of clinically complex questions that were previously impossible to automate
  • Achieve 98-99% Inter-rater Reliability (IRR) scores, which is the healthcare industry’s gold standard for data quality
  • Transformed clinicians from manual data hunters into high-value validators and users of data to drive healthcare improvement

The problem

Every day, hospitals generate mountains of clinical documentation, including physician notes, lab results, medication records, surgical reports, and more. Buried in these records are answers to critical questions that clinical registries need: Did this surgical patient develop an infection within 30 days? What was their BMI at admission? Were antibiotics administered within the correct window before incision? What was the door-to-balloon time?

Extracting these answers is called clinical data abstraction, and it is painstaking work. Trained abstractors spend, on average, one hour per case manually combing through clinical notes and documents, hunting for specific details buried in the electronic medical record. For complex cases, that time can stretch to five or six hours. A single health system might need to abstract more than 22,000 surgical cases per year, spending over 11,000 hours of labor annually.

But the challenge is not only the volume. Clinical documentation is messy, inconsistent, and often scattered across multiple systems and formats. Even within the same hospital, the “right answer” to a registry question may require interpretation, reconciliation of conflicting notes, and deep understanding of clinical intent. That complexity is why traditional automation attempts often fall short, and why purely manual workflows remain expensive and difficult to sustain.

“Hospital information systems are very complex and traditional data extraction and integration workflows inside hospitals are notoriously brittle, vary widely from system to system, and often break when electronic medical records are upgraded,” said Andrew Crowder, Vice President of Engineering and CISO at Carta Healthcare. “We needed an approach that insulated us from these inconsistencies and allowed us to deliver value without being tied to fragile, site-specific processes.”

Choosing Claude

Security was the deciding factor in Carta Healthcare’s model selection. Handling sensitive medical information, including protected health information, requires rigorous data privacy controls. Claude’s availability in Amazon Bedrock provided the confidence Carta Healthcare needed with data privacy protections and assurance that customer data wouldn’t be used for model training.

“While other models were available in Amazon Bedrock, no other model showed the capability for reasoning and understanding we found in Anthropic’s models,” said Crowder. “In addition, the published research on bias and model alignment has allowed us to pass rigorous hospital AI reviews.”

That combination of security infrastructure, reasoning capability, and documented research on model alignment allowed Carta Healthcare to clear the high bar of hospital IT and AI review boards, a prerequisite for any system handling patient data.

Building a clinical-grade AI system

Claude powers Carta Healthcare’s Lighthouse platform, serving as the AI engine for clinical registry abstraction. Claude interprets both structured and unstructured medical data semantically, understanding the clinical context to formulate answers, provide justifications, and surface direct citations from medical records. The system can find evidence that’s easy to miss in manual reviews, such as documentation buried deep in a chart or originating from encounters years earlier.

Carta Healthcare implemented a two-phase extraction pipeline. In the first phase, Claude Haiku 3.5 and Sonnet 4 extracted relevant information from medical documentation, processing both structured data and unstructured clinical notes. In the second phase, Claude Sonnet synthesized all extracted evidence to formulate suggested answers to registry questions, scoring and ranking the evidence. This approach improved accuracy and reduced the validation burden for abstractors. They now validate findings rather than hunt for them.

Because the system is built around Claude’s ability to understand natural language, clinical experts can improve it directly. When abstractors notice an issue, the team adjusts prompts rather than rewriting code—changes that can be tested in production the same day. This keeps the people who understand clinical nuance in control of how the system behaves.

The outcome

For one large health system abstracting over 22,000 surgical cases annually across 14 hospitals, the results were immediate. Time per case dropped from 30 minutes to 15-22 minutes for routine cases. For complex cases—the ones that used to consume five or six hours of an abstractor’s day—time dropped to 90 minutes. Annual time savings reached between 3,667 and 6,050 hours, with Inter-rater Reliability consistently at 99%.

At a large multi-entity health system, manual abstraction for NSQIP cases was a constant strain. With over 22,000 cases annually across 14 hospitals, each taking about 30 minutes to abstract, the workload was immense leading to more than 11,000 hours of labor every year. The process was slow, expensive, and prone to human error. Before using Carta Healthcare’s Lighthouse platform, one experienced abstractor was quite skeptical of AI. She was experienced and clinically sharp, and worried that AI would not meet her expectations.

But she saw potential. She met with Carta Healthcare’s product team, shared detailed feedback, and worked closely with engineering to refine the platform. Her clinical expertise was critical—she knew when something didn’t look right, and her input helped shape Lighthouse into a tool she could rely on.

Today, she trusts Lighthouse completely. For complex cases, she even uses it as a second set of eyes, double-checking occurrences as well as catching subtle details like post-op medications that might otherwise slip through. As she puts it, “Lighthouse doesn’t replace my judgment, it enhances it.” The impact has been dramatic:

Selecting Claude as the core LLM has fundamentally changed Carta Healthcare’s business model. By automating the cognitive work of abstracting unstructured clinical data, Claude and Lighthouse transformed the company’s clinicians “from manual data hunters into high-value validators,” explained Crowder. Carta Healthcare reports 100% customer retention; 90% of customers also expand their engagement over time.

Looking ahead, Carta Healthcare plans to expand their AI capabilities to handle more complex registry scenarios, including cases with multiple procedures. “We are excited to grow both our usage of Anthropic’s models.” Crowder said. “We also look forward to expanding our technical relationship as we explore new possibilities with Claude.”

“Carta Healthcare’s implementation of Anthropic models via Amazon Bedrock has allowed for rapid and secure deployment of the newest models.”
Andrew Crowder VP of Engineering, Carta Healthcare