Case study | Claude

Carvana turns Slack alerts into production fixes with Claude Tag

Try Claude
Contact sales
Industry:
Retail Services
Company size:
Large
Product:
Claude Tag
Location:
North America
56% fewer alerts
after Claude Tag began resolving the root causes behind them
Answers 65% faster
for the wholesale platform team's issue and alert triage

A production alert at Carvana used to wait for an engineer. Now, Claude Tag can begin investigating as soon as the alert reaches Slack. It identifies the team that owns the affected code and posts a root-cause analysis in the team’s preferred format, all before an engineer begins manually working through the issue. Carvana, the online car retailer, had previously built two versions of this kind of Slack-based AI internally before adopting Claude Tag.

With Claude Tag, Carvana:

  • Cut alerts in its retail science channel by 56% by resolving the root causes
  • Gets answers 65% faster for its wholesale platform team by checking tickets and code itself
  • Automatically takes a production monitoring alert from Slack to a pull request, human review, and production
  • Verifies every release against a log baseline from the hour before it shipped
  • Replaced two homegrown Slackbots while giving each team its own scoped access to Carvana’s data warehouse
  • Runs hourly checks that catch failing pipelines and stale feature flags and start the fixes

The challenge

Next

Next

Multiplayer AI Carvana had to maintain 

Carvana wanted AI inside Slack, where entire teams could watch it work and jump in. It built that twice on its own. The first version was a homegrown agent loop: an API call wired to a few tools, sometimes looping back for a second pass. Then, about a year ago, came a second one: the Claude Agent SDK wrapped in a Slack app. Both shipped, and both did the job.

"Our internal tools demonstrated what was possible," said Alex Devkar, SVP of Engineering and Analytics at Carvana, "but maintaining them required time and resources that could be better spent running the business." A small team had to babysit the bots on top of its real work. Access controls presented a bigger challenge. The homegrown bots were limited, especially because connecting them to additional services while preserving team-specific permissions would have required significant additional work. Carvana’s wholesale platform team ultimately chose not to adopt the tools because the team was uncertain how long they would be supported, or whether another migration would soon follow.

The solution

Next

Next

Managed agents with per-team identities

When Claude Tag launched, Carvana didn’t hesitate. "Tag was an obvious next step for us," Devkar said. "It has all the might of Anthropic behind it, from hosting and authentication to the underlying infrastructure, allowing our teams to focus on applying the technology to meaningful business problems." What sold him was one feature in particular: the ability to drop a bundle, a packaged set of instructions, tools, and access scoped to one team's use case, into a single Slack channel. "Bundles are one of Claude Tag’s most valuable capabilities," he said. "They allow us to tailor the instructions, tools, and access to how each team works, making the experience both useful and scalable."

Customization made Tag easy to drop into a single channel. The way it handled access let Carvana deploy Claude Tag everywhere. Claude Tag can run under its own scoped identities, so Carvana set up one connection to its cloud data warehouse, plus separate identities that give individual teams their own slice. "Claude Tag gives us the flexibility to provide teams with access to the data they need while maintaining appropriate controls," Devkar noted. "Previously, we would have had to build and maintain those protections ourselves." The wholesale platform team now relies on Claude Tag in production. When a vehicle’s status needs to be found in an internal system, Claude Tag runs the VIN through Carvana’s data warehouse to trace where it is in the process and what state it is in.

Carvana’s internal testing group, known as the Pathfinders, has been testing Claude models since Sonnet 3.5, using them for coding and other complex, multi-step work. Claude Tag now defaults to Opus 5, which Carvana has found very well-suited to the range of tasks run through Tag. Across the company, teams use Opus, Sonnet, and Haiku based on the needs of each workflow.

Fable is also available to select power users beyond engineering. In one example, a senior attorney at Carvana used Fable to work across large transaction document sets, maintaining consistency even deep into lengthy reviews. The attorney particularly values Fable’s ability to distinguish between facts and estimates and to identify gaps in the source material rather than fill them with plausible answers. “In my work, a confident wrong answer is far worse than no answer,” the attorney said.

From alert to merged fix

The retail science, verification, and wholesale platform teams all get initial alerts the same way: Slack. Claude Tag monitors the Slack channels where production monitoring warnings show up and automatically begins investigating. "Our teams are using Claude Tag to move from a production alert in Slack to investigation, a pull request, human review, and ultimately resolution," Devkar said.

On the retail science team, that flow runs on a standing prompt and a fixed format for root-cause write-ups. Alerts arrive already investigated: Claude Tag works out who owns the broken code, tags them, and lays out its analysis in the exact shape the team asked for. It picked that format up once, from a single prompt, and has kept to it since. Engineers now ask it to open the pull request straight from the analysis, so fixing a bug turns into one more message in the same thread.

Carvana's customer verification team wired Claude Tag into the Slack channel where software releases and errors already land. Every release gets checked against a baseline from the hour before it shipped, comparing errors, warnings, and log volume automatically, with no one asking. The comparison logic lives as a skill in the team's own repo, next to the runbooks and the notes for each alert, so knowledge that used to sit with a couple of senior engineers is now in version control and applied the same at 3 a.m. as at noon. One weekend, a strange deployment came through that the existing logs could not explain. Rather than give up, Claude Tag opened a pull request to add better logging, improving the system it was watching.

The wholesale platform team gave Claude Tag the hardest test: two weeks in its intake and alert channels. It had read-only access to the same resources an on-call engineer would typically consult, including work tickets, build history, and code. Across five cases, Claude Tag traced the initial report to its underlying cause and identified the relevant code rather than restating the symptom. In one case, it investigated an intermittent reporting gap and determined that the issue originated in a downstream service rather than the system initially suspected. It also handled work like: scoping a feature request down to a precise set of changes, catching a design trap the requester had missed, or triaging a build failure and then walking back its own first conclusion when a retry proved it wrong. Told an infrastructure outage was the likely cause of one alert, it stood down, checked that nothing bad had slipped through, and flagged the follow-up for once it cleared. Each case ended the way a careful engineer would, with a ticket filed, a pull request offered, or a fix deliberately not made. "They're letting Tag be a teammate," Devkar said.

Not every issue needs to interrupt an engineer in real time. Some teams schedule Claude Tag to check pipelines and feature flags hourly, identify problems, and initiate the appropriate follow-up. The approach costs less than continuous monitoring while helping engineers stay focused on higher-priority work, Devkar said.

"Claude Tag gives us the flexibility to provide teams with access to the data they need while maintaining appropriate controls. Previously, we would have had to build and maintain those protections ourselves."
Alex Devkar
SVP of Engineering and Analytics, Carvana

Next

Next

The outcome

Alerts that stop firing

Claude Tag spread organically across Carvana. Teams shared successful investigations in open Slack channels, allowing others to see how it worked and identify additional use cases. The wholesale team that had declined to adopt the homegrown bots went all in on Claude Tag. "Once the team saw that Claude Tag had the capabilities and controls it needed, they were able to adopt with confidence," Devkar explained. 

Even the migration off the old bots became a job for Claude Tag. One Pathfinder pointed it at the outgoing chatbot with a single instruction: "Watch all of the answers from that chatbot, which has skills to do the work, and pick up all the things you need to pick up in order to replace it." It spent a week or two working through the old bot's output, and the team switched over soon after. 

In the retail science channel, alert volume declined 56% as Claude Tag helped teams address recurring root causes rather than repeatedly clearing the same alerts. On the wholesale platform team, Claude Tag reduced the time required to reach an answer by 65% by reviewing tickets, build history, and code that an engineer previously would have searched more manually.

The change shows up in more than the two numbers above. People filed issues before Tag, but they raise far more of them now, because they know Claude Tag will pick each one up and carry it toward a fix.

The next frontier for AI coding assistants is bigger than triage. Half a dozen teams inside Carvana are now building multiplayer flows on top of Claude Tag. "This evolution is a more collaborative environment where product managers and engineers can move from identifying a bug or proposing an idea to developing and shipping a solution together," he said. "That work can begin in the tools where teams already collaborate, without every step requiring someone to open a code editor. That's the key in a multiplayer environment."

"That work can begin in the tools where teams already collaborate, without every step requiring someone to open a code editor. That's the key in a multiplayer environment."
Alex Devkar
SVP of Engineering and Analytics, Carvana