Case study | Claude Platform

Caylent turns months of migration work into days with Claude Agent SDK

Industry:
Professional services
Company size:
Medium
Product:
Claude Platform
Partner:
AWS
Location:
North America

90% reduction in engineering hours

on a 2,500-procedure database migration

$600,000 in annual licensing eliminated

alongside a 58% faster migration

One database migration can cost more than 10,000 hours of engineering work before a single workload is validated. For years, that math priced modernization out of reach. Caylent, a cloud consultancy that helps more than 1,200 customers build and run their systems on Amazon Web Services, built Caylent Accelerate™ to break that math: an agentic delivery system that runs hundreds of Claude instances in parallel, finishing migrations in days instead of months.

With Claude, Caylent:

  • Cut engineering hours by 90% on a 2,500-procedure database migration
  • Eliminated $600,000 in annual licensing for a global enterprise SaaS customer
  • Completed database migrations 58% to 82% faster across four additional customer engagements
  • Compressed pre-sales environment analysis from weeks to hours
  • Expedited 70% of cloud operations remediation work and cut mean time to resolution by 40%
  • Reached more than 85% daily Claude use across its 900-plus-person team, with Claude Code as the primary development environment

The challenge

Migration math that priced out modernization

Caylent's work centers on getting customer systems onto AWS and modernizing what already runs there, and database migration was the sharpest pain. When a customer moves from a legacy commercial database to a modern open-source one on AWS, thousands of stored procedures have to be translated one by one — roughly four hours each, by engineers fluent in both platforms. That expertise is rare, and many customers deferred entirely, letting technical debt compound.

Cloud migration assessments had a parallel problem: mapping application and server dependencies for a mid-sized environment consumed months of analysis before a single server moved. "Human bandwidth set a hard ceiling on how many engagements we could accurately scope," the team explained.

Building agents with the Claude Agent SDK
Building agents with the Claude Agent SDK

The Claude Agent SDK is a collection of tools that helps developers build powerful agents on top of Claude Code.

Read more

The solution

Proven on Caylent first

The route to Accelerate started inside Caylent. "We became our own first customer before we built anything for anyone else," the team said. More than 85% of the 900-plus-person company uses Claude daily, and DevBench, an internal harness for large engineering backlogs, compresses hundreds of hours of effort into 10 to 20.

"Caylent runs on Claude," said Randall Hunt, Chief Technology Officer at Caylent. "We’ve deployed Claude Enterprise company-wide and made Claude Code our engineers’ primary development tooling. We’ve already instrumented Claude Tag in several workstreams across departments and we built our global context management and autonomous backlog development systems entirely on Claude models. This daily operating experience, combined with Anthropic’s pace of innovation, has convinced us that we’re building on a compounding technology stack. Through Caylent Accelerate and ACE, our Anthropic consulting division, we put these same patterns to work for our customers."

Model selection for customer deployments started from one constraint: as an AWS Premier Tier Services Partner, Caylent runs Accelerate inside customers' own AWS environments through Amazon Bedrock, so models unavailable on Bedrock were excluded from the start. Caylent then tested frontier and fine-tuned open-source models on security, enterprise suitability, and task performance. Claude stood out on instruction-following, code generation across database dialects, and reasoning over the long contexts migrations produce. "In production, inconsistent outputs are expensive, and Claude's reliability was the deciding factor," the team noted.

How it works: Specialized agents inside a customer's own AWS account

With the model chosen, the question became orchestration. The first version of Accelerate, Caylent's agentic delivery system, ran on a homegrown harness. It proved the concept but was brittle: custom orchestration code, hard to maintain, and slow to extend.

The team rebuilt Accelerate on the Claude Agent SDK, adopting the same agent loop and tool infrastructure that powers Claude Code. Heavier orchestration frameworks added abstraction the pipelines didn't need, while the Claude Agent SDK let the team define agent behavior directly in markdown, keeping orchestration logic in prompts rather than application code. That made Accelerate, in the team's words, "faster to build, easier to iterate, and simpler to debug."

Each workflow Accelerate runs for a customer is now a pipeline of stages assigned to specialized Claude agents, each scoped to only the tools it needs: an inventory parser, a dialect translator, a guardrail validator, a summary generator. An orchestrator routes work between them and selects the right model for each task, Haiku for high-volume parsing, Sonnet for synthesis and executive output. In database modernization, the pipeline parses the full inventory, classifies every object by complexity, and retires dead code before translation begins. Claude translates the active objects into the target dialect and tests them, the guardrail agent validates each translation before it commits, and a summary agent turns the results into a business-ready assessment with time and cost projections. The division of labor is deliberate. "Deterministic scripts handle precision tasks," the team explained. "Claude handles everything requiring reasoning, judgment, or language, which is most of the work." Engineers validate edge cases and final output.

Everything stays inside the customer's AWS account: no data transit to external systems, no customer data used for model training, and an AWS CloudTrail audit log capturing every AI-assisted action. Accelerate also runs before a contract is signed. In hours rather than weeks, it produces a complexity breakdown, a time estimate, and projected savings, so the first sales conversation starts from evidence.

Claude on Amazon Bedrock
Claude on Amazon Bedrock

Build innovative AI applications with safer systems from Anthropic, supported by secure infrastructure from AWS.

"Caylent runs on Claude."
Randall Hunt, Chief Technology Officer, Caylent

The outcome

90% fewer hours and a cleaner database

The flagship engagement, one of Accelerate's earliest, cut migration hours by 90% for Arborgold. The software company had carried its SQL Server estate for more than a decade: 2,500 stored procedures across five database clusters, the kind of technical debt a founder-owned software business keeps deferring because the bill never pencils out. The target was Amazon Aurora PostgreSQL, and translated by hand, the work ran to roughly 2,600 hours.

Accelerate started by reading the whole estate, and the first finding changed the project: 1,850 of the 2,500 procedures were dead code no workload had touched in years, objects a manual team would have translated anyway. Claude classified every object, retired the dead ones, translated the active procedures, and validated each through the guardrail agent. The migration finished in about 220 hours instead of 2,600, with active procedures translated 66% faster than the general-purpose AI tools tried without Accelerate. With projected database costs down 77%, Arborgold ended with a cleaner database than it started with and a modernization path that had been priced out the week before.

A software asset management company brought a smaller version of the same problem: 257 Oracle objects scoped at roughly 1,486 hours. Accelerate finished in about 268 hours, an 82% cut worth $202,000 in savings. "The economics hold whether the migration is large or small," the team said. The pattern repeats: migrations 73% faster at a healthcare IT provider, 75.7% faster at a data services firm that saved 2,374 engineering hours, and 58% faster at a global enterprise SaaS company that also eliminated $600,000 in annual licensing.

Looking ahead: A practice built on Claude from day one

The architecture reaches past migration too: in Accelerate for Agentic Cloud Operations, Caylent's new managed services offering, Claude on Amazon Bedrock AgentCore expedites 70% of remediation work and has cut mean time to resolution by 40%, while Caylent's engineers focus on the work that moves the business forward.

Caylent's newest practice is Claude-powered from day one: in April 2026, the company launched ACE, its Anthropic Consulting and Engineering practice, advancing its role as a Preferred Services Partner in the Claude Partner Network. Forward-deployed teams embed inside customer organizations to build the integrations and internal capabilities that make AI adoption stick. Every stage of the engagement runs on Claude Code, and DevBench is now available to ACE customers. Demand for that work is concentrating among software-intensive enterprises, and the team sees the question changing: "They have stopped asking whether AI belongs in the software development lifecycle and started asking how to operationalize it."