Case study | Claude Platform

Circleback transforms meetings into structured insights with Claude

Industry:
Software
Company size:
Small
Product:
Claude Platform
Location:
North America

Hours saved

daily through automated meeting insights

Shared source

of truth replacing siloed tools

Circleback helps teams generate more value from meetings by transforming conversations into structured, actionable insights that save hours and eliminate information silos.

With Claude, Circleback:

  • Saves customers hours each day while providing peace of mind
  • Enables companies to replace siloed tools with a shared source of truth
  • Created an overall quality and ease of use recognized as a top pick by TIME

Helping organizations keep critical context

Before founding Circleback, Kevin Jacyna and his co-founder, Ali Haghani, witnessed critical information not being captured as effectively as possible. “As a software engineer, I’d call someone who understood a problem, get the context I needed, but then lose critical details after we hung up. Meanwhile, critical information was constantly disappearing into Slack threads across the organization.”

The challenge stemmed from teams creating disconnected meeting documents in isolation. This made it nearly impossible to connect related work or build on previous conversations. When AI models emerged, Kevin and Ali saw an opportunity to transform these scattered conversations into structured, actionable organizational knowledge.

Choosing Claude for human-like writing and precise instruction following

Circleback tested multiple AI models and open-source alternatives before choosing Claude. The key differentiator for Claude was quality over efficiency. Jacyna said, “Claude’s writing feels more human and is nicer to read.”

The founders also noted that Claude offered large context windows and superior instruction following. According to the Circleback team, Claude’s instruction following gave them the precision they needed for automated workflows. They found its context windows and consistent performance made it ideal for their core product functionality.

Powering meeting intelligence across all touchpoints

Circleback integrates Claude Haiku 3.5 and Sonnet 4 throughout their platform to power comprehensive meeting intelligence. Their meeting processing pipelines transform conversations into clear, actionable outcomes, while agentic search capabilities help teams find specific information across their entire meeting history. The platform’s custom automations identify feature requests, create Linear tasks, update CRMs, and route product feedback to the right teams. This functionality extends across all major meeting platforms, including Zoom, Google Meet, Slack huddles, and even in-person meetings captured via mobile apps.

Transforming how organizations capture and use meeting insights

Circleback’s platform has changed how customers approach meeting productivity and knowledge management. Customers report hours saved daily redirected to higher-impact work. “We’re giving customers time back for high-leverage tasks, giving them peace of mind knowing that details from calls can be easily found and referenced,” Jacyna explained.

Companies are deploying Circleback organization-wide, replacing specialized tools that create information silos. This adoption creates a shared source of truth that improves collaboration across departments.

Building the future of organizational knowledge management

Circleback’s long-term vision goes beyond individual meeting notes to organizational intelligence. As co-founder Ali Haghani explains, “What people say in conversations represents the most current reality of what’s happening in an organization—it’s more up-to-date than anything written in documentation.” This philosophy drives their approach to making Circleback the default source of truth for organizations.

Jacyna said, “We’re excited to continue building an insanely good experience for larger teams where content is categorized and surfaced to the right people, at the right time.”

This is why Circleback values what they describe as Claude’s nuanced understanding and reliable performance. Rather than building another AI tool that impresses initially but fails to deliver lasting value, Circleback focuses on perfecting details that make their platform useful. With Claude as their foundation, Circleback pushes toward a future where human conversation becomes a structured, searchable, and actionable organizational asset.