Case study | Claude Platform

How CircleCI built a code validation agent with Claude

Industry:
Software
Company size:
Medium
Product:
Claude Platform
Location:
North America

90% of the engineering team uses Claude Code

with daily usage jumping 9x since structured adoption began

75% reduction in average test run time

when customers use CircleCI’s Smarter Testing feature

Building agents with the Claude Agent SDK
Building agents with the Claude Agent SDK

The Claude Agent SDK is a collection of tools that helps developers build powerful agents on top of Claude Code.

Read more
Introducing Claude Code

See Claude Code in action—from concept to commit in one seamless workflow.

CircleCI, whose CI/CD platform processes billions of jobs annually for teams at Okta, Hinge, and Hugging Face, set out to tackle the growing maintenance burden that slows engineering teams down. The result is CircleCI’s autonomous AI agent Chunk, built with Claude, which identifies and resolves CI/CD-related maintenance issues with minimal human intervention.

With Claude, CircleCI achieved:

  • 75% reduction in average test run time when customers use CircleCI’s Smarter Testing feature
  • 90% of the engineering team on Claude Code, with daily usage jumping 9x since structured adoption began
  • 90%+ prompt cache efficiency in production, meaning context is reused rather than reprocessed across workflows.
  • Multi-quarter internal projects completed in weeks, including an AI-powered PR review system.
  • More than 4 in 5 agent tasks now triggered automatically at the point of failure, with the rate of tasks converted into completed pull requests more than doubling since launch

The challenge: Maintenance backlogs that slow teams

CircleCI’s customers are engineering teams where delivery speed directly determines competitive outcomes. Those teams face a persistent tension: test optimization, build fixes, and pipeline improvements all pile up in backlogs while everyone focuses on shipping new features. Technical debt compounds, and the velocity teams are trying to protect gradually erodes.

CircleCI sees this problem intensifying as AI tools accelerate code output across the industry, generating code faster than teams can maintain it. The company needed to solve this internally before they could credibly help their customers solve it too. The goal: build an autonomous agent that could pick up routine maintenance and validate its own fixes before a human ever sees them.

A decision driven by developer experience

CircleCI’s work with Claude started broadly. The company encouraged teams across engineering, operations, and go-to-market to experiment for prototyping, iteration, and analysis. “We encouraged teams to use AI to reimagine the art of what’s possible,” said JP Leblanc, SVP Engineering. “By providing a single, robust platform for AI exploration, we saw adoption numbers soar.”

When the team selected Claude to power Chunk, the deciding factor was the Claude Agent SDK’s developer experience: a clean, well-documented interface that made it fast to build. MCP integration meant connecting to existing development tools without coordination overhead. The team found Claude’s security posture met their enterprise requirements and rated it the strongest general-purpose model available.

A closed loop from task to validated pull request

CircleCI’s agent Chunk operates as a closed loop: a natural language task goes in, a validated pull request comes out. Because customers have already described their build environment in their CI configuration, Chunk can spin up those environments as sandboxes with confidence because Claude has access to the right dependencies and tools. For build failures, Claude receives logs as context. For tests, it gets results from previous runs. Claude generates a fix, and CircleCI pipelines validate it. If the pipeline fails, Claude reattempts. The customer receives a PR that is already “green,” with the CI pipeline serving as attestation that the change meets testing, linting, and static analysis standards.

“We could not have built Chunk without the Claude Agent SDK,” explained Michael Webster, Principal Engineer at CircleCI. “If we had tried to do this three years ago, the amount of work to support all the language variations, framework integrations, and toolchain connections would have been prohibitive. Now we can build really powerful tools very quickly without all the traditional coordination overhead and custom integration work.”

A team of 8 engineers built Chunk, moving from working prototypes in days to production-ready capabilities in weeks. Tasks can trigger automatically (periodic runs to fix flaky tests), be user-initiated (fixing a failed build), or come as ad-hoc prompts through Chunk’s chat interface. Predictive test selection, which CircleCI calls Smarter Testing, runs only what is new or impacted. This cut time-to-feedback by an average of 75% and up to 97%.

Beyond Chunk, Claude Code has become the daily driver for CircleCI’s engineering team, with 90% of engineers engaged. Daily usage has jumped 9x since adoption. One team built an AI-powered PR review system that scans for code issues, analyzes downstream SQL dependencies, flags query optimizations, and generates impact summaries. It deployed in weeks rather than the multiple quarters it would previously have required.

The results

More than 4 in 5 Chunk tasks now trigger automatically at the point of failure, without a human needing to step in. The rate at which Chunk converts tasks into completed pull requests has more than doubled since launch, meaning Chunk is getting better at knowing when it has enough confidence to propose a fix. For one large enterprise customer, analysis time dropped from 14 hours to 18 minutes. A team that previously waited until the following morning to know whether a change was safe now gets that answer in minutes.

CircleCI’s roadmap builds on Claude’s advancing reasoning capabilities: automated test management, build optimization, and predictive maintenance that anticipates issues before they affect workflows. As code output accelerates, autonomous validation is what keeps the system from falling behind.

“Claude allowed us to bring Chunk to market faster than we would have otherwise,” said Webster. “We’ve put autonomous maintenance, test optimization, and continuous improvement within reach of every developer by giving them an agent that picks up these tasks automatically. Issues that would sit in backlogs for months are now resolved automatically, and customers can stay in flow and focus on innovation rather than dealing with toil.”

‍

“We could not have built Chunk without the Claude Agent SDK.”
Michael Webster Principal Engineer, CircleCI