Case study | Claude Platform

ClassDojo saves teachers time with Claude

Industry:
Education
Company size:
Small
Product:
Claude Platform
Location:
North America

45 million users

kids, families, and teachers in 180 countries

90% of US schools

elementary teachers save hours weekly

ClassDojo transforms education by using Claude to power AI teaching assistants that help teachers focus on what matters most: teaching children.

With Claude, ClassDojo:

  • Reaches 45 million kids, families, and teachers in 180 countries
  • Helps teachers in 90% of US elementary schools save hours each week on instructional content, behavior management, and administrative work
  • Enables class roster setup in seconds instead of 20-30 minutes
  • Processes entire school directories instantly, matching and updating existing records

Combating classroom exhaustion

Every day, teachers face an avalanche of administrative tasks that keep them from doing what they love—teaching children. Brendan Kereiakes, Product Lead for Core, Growth & Teacher AI at ClassDojo, says, “We talk to teachers every day and one thing is clear—they’re overwhelmed and under-supported. When we examined where their time was going, we identified the major time-consuming activities: lesson planning, developing behavior interventions, and writing communications both internally and to parents. Many teachers report spending half their time on paperwork instead of instruction, leading to twelve-hour workdays and burnout.”

ClassDojo was well suited to address these challenges with its fundamentally different approach. Tom Pryor, Head of Product at ClassDojo, says, “Unlike most education companies, we started small—one teacher and classroom at a time. Instead of going top-down to school districts, we built a simple, helpful communication app that teachers, kids and families could start using right away.” This grassroots growth gave them a deep understanding of classroom needs and built trust with millions of users—essential for introducing AI responsibly.

Why Claude stood out for the classroom

After evaluating multiple AI models, ClassDojo selected Claude for three critical factors that set it apart for educational applications—tone, accuracy, and safety.

Brendan explained, “Many AI models struggle with humor, emotion, and conversation. Claude consistently produced responses that felt warm, thoughtful, and aligned with the way teachers and families naturally communicate. This was particularly important since teachers aren’t professional prompt engineers—they need tools that work intuitively.”

Another decisive factor was educational accuracy. Tom shared, “We really prioritized consistency and accuracy. We can’t have hallucinations and factually wrong output—especially in areas like math, where precision is non-negotiable. Claude generated materials that aligned with teaching standards and created accurate assessments that teachers could actually use.”

Brendan added that safety considerations were paramount, given ClassDojo’s responsibility to protect children’s data and maintain trust. “Claude handles inappropriate prompts gracefully, maintaining context better, and staying within age-appropriate guardrails without constant supervision.”

How Claude powers the classroom experience

ClassDojo uses Claude across several key products to simplify teachers’ lives and improve education.

Sidekick: Every teacher gets an AI teaching assistant powered by Claude that helps with lesson planning, creating activities, and developing interventions for individual students—instantly eliminating hours of administrative work.A powerful example: Teachers can now snap a photo of their class roster—or even their entire school directory—instead of manually entering student information. Claude-powered AI makes sense of different data structures and processes the content instantly. This transforms what used to take 20-30 minutes into seconds.

Dojo Tutor: Claude helps tutors prepare by analyzing previous sessions and creating custom lesson plans. It also generates highlight reels from tutoring sessions so families can see their children’s progress.

Safety and Identity Verification: Claude powers conversational verification flows that ensure only authorized users can access school spaces, improving security while creating a more natural user experience.

Future Innovations: ClassDojo is expanding their AI offerings with initiatives like Dojo Sparks (an AI reading tutor), Enhanced Dojo Tutor (with hybrid AI-human tutoring capabilities), and Diagnostic Helper (for personalized academic assessment).

Transforming education for teachers, students, and families

The impact of Claude-powered features extends across the entire educational ecosystem. AI now serves as an essential assistant. “It’s like having a colleague who’s always available, works tirelessly to help me, and never judges my questions,” reports one teacher. Another explains, “When I’m having one of those overwhelming days where I’m completely stretched, Claude helps me articulate my thoughts in professional ‘teacher’ language.”

School leaders also benefit from streamlined administrative processes. Tasks that previously consumed hours now take seconds, reducing both time investment and stress. The photo-based roster import feature exemplifies this transformation—ClassDojo has seen teachers create a half-dozen full classes in under two minutes. Teachers find this both delightful and efficient.

Families gain better tools to support their children’s education. Tom explains, “For parents, Claude helps them stay connected to and monitor their child’s education. Homework Helper breaks concepts down in a way that empowers parents to support learning without doing the work for their child.” Parents notice the difference, with one noting the video highlights feature in Dojo Tutor, “I love seeing their interactions because when I’m present, my child often hesitates before responding to the tutor. This feature gives me insight into their sessions without having to be there.”

Building AI for the future of education

ClassDojo envisions an educational future where AI closes opportunity gaps and makes high-quality learning accessible to all. Brendan shared, “We’re building an ecosystem of AI-powered experiences for kids, families, and teachers. These products will be smarter, more helpful, and more joyful because AI is at their core.”

ClassDojo also sees Claude helping break down language barriers—a critical need when one in five US families don’t speak English at home—with real-time translation and resources in families’ native languages.

“These AI tools fundamentally change how we approach personalized learning,” says Tom. “We can now provide truly adaptive experiences that respond to a child’s unique needs, while also giving teachers back the time they need to focus on building relationships.”

Through their work with Anthropic, ClassDojo is working to fulfill their mission, “to give every child on Earth an education they love.” By combining Claude’s intelligence with their deep understanding of classroom needs, they’re creating AI tools that free teachers to teach, engage students more effectively, and strengthen the crucial connection between school and home.