Japanese cloud integrator Classmethod empowers engineering teams to overcome chronic labor shortages by achieving up to 10x productivity gains through AI-driven development with Claude Code.
With Claude Code, Classmethod achieved:
- Reduced development time for specific coding tasks by up to 90%
- Up to 80% decrease in time spent reviewing code
- 96% reduction in Google Apps Script task processing time, from 24 hours to 1 hour
- Increase in code contributions shipped to production (108 merged pull requests in January to 165 in May-June), enabling the team to deliver features and fixes faster
Efficient utilization of limited engineering resources
Japan’s technology sector is navigating an evolving landscape where demand for skilled engineering talent continues to grow. Development teams are exploring innovative approaches to optimize their workflows and meet expanding business needs. At Classmethod, the team recognized an opportunity to enhance how engineers allocate their time, enabling them to focus more on strategic and creative initiatives alongside their core development work.
“Engineers were unable to dedicate sufficient time to the tasks they should be focusing on.” The gap between available developer hours and project requirements continued to widen, threatening their ability to deliver on client expectations while maintaining code quality.
Selecting Claude Code for superior code generation
After evaluating multiple AI agentic coding solutions, Classmethod chose Claude Code because “the quality of the generated code was significantly superior to that of other products.” During an initial pilot, Claude Code demonstrated exceptional accuracy and faithfulness to instructions, generating practical code optimized for their specific technology stack.
The tool’s design as a command-line interface meant virtually zero learning curve for developers already comfortable with terminal workflows. “It has a low learning curve as a CLI tool,” they said, noting seamless integration with existing development environments.
Transforming the Development Lifecycle Across Various Projects
Classmethod integrated Claude Code across their coding workflows, from initial implementation to final review.
The tool generates entire logic blocks from detailed designs, helps developers understand existing codebases 90% faster, and creates comprehensive test suites. “Claude Code handles GitHub ISSUES-based implementation and test descriptions,” they said, supporting their full technology stack including Ruby on Rails, Next.js, and Terraform.
Their innovation extends beyond traditional coding. Mandatory AI-powered self-reviews before pull requests are being gradually implemented in several projects, with Claude Code detecting security risks and violations of DRY and YAGNI principles—catching redundant code and unnecessary complexity before they reach production. The /explain-pr and /review-pr commands provide instant context and feedback, elevating code quality across the organization.
Achieving multi-service development with small teams
The transformation at Classmethod goes beyond raw productivity metrics.
“Parallelization of thinking enables simultaneous progress on multiple projects,” they share, achieving development structures previously impossible with their team size. Engineers now handle multiple services concurrently, maintaining focus while managing numerous tasks.
When Classmethod developed “rulesync,” an open-source project for their development workflows, 99% of the codebase was implemented using Claude Code. Long-standing backlog items like rich admin dashboards, Grafana MCP chat applications, and dark mode implementations finally became reality.
Google Apps Script automation particularly showcases their dramatic efficiency gains. Tasks that previously consumed 24 hours are now completed in just one hour. “The implementation accuracy is particularly excellent in GAS,” they note, highlighting how Claude Code excels at understanding and generating code across frameworks and environments.
Pioneering the future of Japan’s AI-driven development
Claude Code has enabled Classmethod to drive productivity gains internally and for their clients. In the future, they intend to expand their use cases, including development-adjacent tasks like library updates and detailed design generation, while exploring sub-agents functionality for even greater automation.
They plan to include infrastructure integration for automatic Cloud Run Functions upgrades in technical expansion, alongside improved UI implementation that adheres to design systems. They’re also working to extend these capabilities beyond their own engineering team, democratizing access to AI-powered development tools among their clients.
By sharing AI-driven development know-how and deployment strategies, they’re positioning themselves to help other Japanese companies navigate the transition to AI-augmented engineering.
Their vision is clear: transform how software gets built in Japan, enabling small teams to match the productivity of much larger organizations with Claude Code.

