Case study | Claude Platform
Clay generates personalized sales outreach at scale with Claude
Clay, a platform for RevOps and growth teams, uses Claude to meet user demand for high quality, cost-effective AI-powered sales outreach. Within weeks of adding Claude to their platform, Claude 3 Haiku became a top choice model for Clay customers to identify leads, enrich data, and generate highly personalized sales messaging.
- Hundreds of hours saved with automated data collection
- Improved performance in generating copy and creative messaging
- Increased user satisfaction and engagement
Empowering sales teams with AI-driven personalization
Clay’s AI-powered platform helps RevOps and growth teams run highly personalized outreach at scale. Matthew Quan, Clay’s enterprise growth lead, explains, “We’re automating the mundane. 80% of Sales work today is manual, laborious, data work. In the era of AI, humans can focus on truly human, creative work, and we can leave the data work in the hands of AI.”
The platform offers various features to streamline sales processes. Claygent, the platform’s AI research agent, helps in building and enriching lead lists. The data organization feature transforms broad CRM segments into specific, targeted lists. Additionally, the platform generates personalized messaging, creating tailored content for cold calls and email campaigns, leading to increased revenue at lower costs.

Meeting user demand for Claude
Clay’s user community of AI enthusiasts played a crucial role in adding Claude models to their platform. The platform allows users to choose their preferred model, and the demand for Claude was overwhelming.
“Users were begging us to implement Claude,” says Software Engineer Adam Eldefrawy. Yash Tekriwal, Head of Education, adds, “Hundreds of customers asked us when we were going to add the models.”
Rapid adoption and impressive results
Once added, users quickly embraced the Claude model family, particularly Claude 3 Haiku, which offers an optimal balance of cost-effectiveness and quality. “Our most advanced users were really excited when we were able to ship Claude,” Eldefrawy explained. “You can scale and do a lot more volume on Haiku a lot more cheaply than any other model.”
The Claude integration has led to several notable improvements. Clay customers often report that Claude is the model that performs best for crafting reliable, personalized email messaging. “Customers regularly mention that emails generated via Claude sound more human and natural as compared to those written by other LLMs,” shares Mishti Sharma, Head of Product Marketing.
Tekriwal shares an example of Claude’s capabilities: “With Claude, Claygent can scrape the public web to find a prospect’s thought leadership: podcast appearances, blog posts, media mentions, and so on. Then, using a tailored prompt that includes instructions on tone and examples of good copy, it generates a highly personalized email that references the lead’s thought leadership.” Adoption started high and has steadily increased since Claude’s addition in April.
Seamless implementation and internal use
Integrating Claude into Clay’s product suite was straightforward, according to software engineer Maggie Williams. “People love Anthropic. Claude’s creative ability and speed outperform a lot of the other models we’re looking at.” She also noted that Anthropic’s error messaging while debugging Claude was helpful during the implementation.
Clay has also found internal use cases for Claude:
- Market landscape categorization: Parsing Slack messages for URLs of various relevant tools, scraping info with Claygent, and using Claude to categorize this into a Notion database
- Data collection and resource optimization: Saving hundreds of hours with automated gathering of 10-K URLs, LinkedIn profile summaries, and contact research (podcasts, events, panels) using Claygent + Claude
- Feedback insights: Categorizing and tagging feedback for product analysis
Tekriwal says, “retaining and categorizing data accurately is a major challenge. Manual processes are time-consuming and prone to human error, with accuracy rates often between 50-70% even with incentives for quality.” He emphasizes that AI is better for these repetitive tasks, allowing humans to focus on more complex, creative work.
Looking ahead
Clay’s goal in using AI models like Claude 3 Haiku, both internally and for their customers, is to maximize efficiency and quality.
As Clay continues to refine and expand its AI-powered offerings, the addition of Claude plays a crucial role in meeting user demands and pushing the boundaries of what’s possible in personalized sales outreach.
AI-powered tooling has definitely been a multiplicative force for where we’re at size-wise.It’s about how you help people do more with the same level of resources—and do better, at a higher quality.
– Yash Tekriwal, Head of Education
