Case study | Claude Platform

CodeWords enables non-technical users to build workflow automations with Claude

Industry:
Software
Company size:
Small
Product:
Claude Platform
Location:
Europe

92% of non-technical users

successfully build automations in a single session (up from 43% in open beta)

6 minutes

to build complex multi-source automations, down from 25 minutes

CodeWords is an AI workflow automation platform, built by Agemo, that enables non-technical users to create automations through conversational AI chat. The company serves non-technical professionals in operations, marketing, and administrative roles at startups and small businesses, as well as solopreneurs and freelancers who need powerful automation tools.

With Claude, CodeWords:

  • Increased first-session success rates from 43% to 92% for non-technical users building workflows
  • Reduced build time for complex automations from 25 minutes to 6 minutes
  • Cut simple automation build time from 11 minutes to 115 seconds
  • Enabled non-technical users to create automations for complex use cases such as multi-source knowledge aggregators combining multiple integrations such as Jira, internal documentation, Salesforce, and Supabase
  • Self-improves by reviewing product usage and suggest updates to its own context

Automation platforms still require technical expertise

Workflow automation has remained stubbornly technical despite decades of attempts at simplification. While tools have emerged to simplify website creation for non-technical users, automation platforms still require significant technical knowledge. Operations teams, marketers, and small business owners who need to automate workflows often find themselves stuck choosing between expensive technical hires or abandoning automation altogether.

“Automation still requires a technical mindset and has a high barrier to entry even with visual no-code builders,” said Aymeric Zhuo, Co-Founder of Agemo.

The challenge extends beyond just building automations. Users need systems that can understand their intent through natural conversation, generate clean code that adheres to best practices, and improve themselves over time without requiring technical intervention. Traditional automation platforms force users to think like programmers, mapping out logic flows and error handling manually.

Claude powers CodeWords to generate production-ready complex workflows

Agemo chose Claude for its exceptional code generation capabilities. “By building the agentic architecture around Claude, we designed Cody, our AI workflow builder to excel at producing clean, community-adopted code that aligns with our best practices,” said Ramadan, Co-Founder of Agemo.

Cody, powered by a context-intelligent Claude, is able to self-improve through continuous learning as it orchestrates new workflows and generates new code adhering to CodeWords’ rules and standards, enabling non-technical users to build sophisticated automations at the speed of a conversation.

Building CodeWords: Treating LLMs as infrastructure stakeholders

Agemo started as an applied AI lab focused on building an AI system that could generate back-end systems for workflow automation. The company worked with pioneers like François Chollet, inventor of Keras, and Mike Knoop, co-founder of Zapier, to develop AI reasoning capabilities. This year, their focus shifted to CodeWords, bringing that technical foundation into a product anyone can use.

CodeWords treats LLMs as stakeholders in its infrastructure design. “We built the environment for LLMs from the beginning, considering them as stakeholders in our infrastructure,” Ramadan explained. “This enables us to focus on increasing intelligence rather than model-specific plumbing.”

CodeWords combines Claude’s code generation with surrounding context intelligence to understand what users want to build. When a user describes an automation in plain language, CodeWords interprets the request, generates the necessary code, and deploys it—all through conversation. The system handles complex scenarios, like building a multi-source knowledge aggregator that combines data from Jira, internal documentation, Salesforce, and Supabase to answer support tickets directly in Slack.

“We’re using the Claude Agent SDK as our starting point and are in active discussions with Anthropic’s API team about how we can contribute our work back to benefit the broader developer community,” said Ramadan.

Agemo uses CodeWords internally to build automations for their own product, operations, and marketing workflows, replacing manual processes and reducing reliance on SaaS tools. The company even drafts emails for new feature launches and pushes code for review using AI. “We’ve never been a pre-AI company,” Zhuo noted. “We started in the AI phase and our product has AI at its core.”

The outcome

CodeWords’ traction demonstrates the power of combining conversational AI with production-ready code generation. Success rates for non-technical users building workflows in a single session jumped from 43% during open beta to 92%, driven by Claude’s intelligence and CodeWords’ surrounding context systems.

Build times dropped dramatically. Simple automations that took 11 minutes now complete in 115 seconds. Complex automations decreased from 25 minutes to 6 minutes, largely because fewer iterations are needed to fix issues.

Customer feedback highlights an unexpected benefit: emotional connection. “Claude Sonnet 4.5 has the best emotional maturity compared to other models,” Ramadan explained. “It knows how to empathize with the user, and that created stickiness for us.” Anecdotally, Zhuo reported users saying that “CodeWords knows me” and describing conversations as being like talking to “a workflow therapist” or someone “with so much wisdom and experience.”

This combination of technical capability and conversational quality drives retention. Users see the platform improve with each visit, creating a feedback loop that keeps them engaged.

Looking ahead, Agemo aims to disrupt the workflow automation space by building AI-native products that remove technical barriers. “We want to be known for making automation accessible to everyone,” said Zhuo. “Everyone should be able to build an automation, whether from WhatsApp, for personal productivity, time management, or things related to work. Lovable managed to make accessible website creation—everyone can build a website now. We want to do that for automation.”

‍

“Claude Sonnet 4.5 has the best emotional maturity compared to other models. It knows how to empathize with the user, and that created stickiness...”
Osman Ramadan Co-Founder, Agemo