Case study | Claude Platform

Cogent resolves security threats 97% faster with Claude

Try Claude
Contact sales
Industry:
Cybersecurity
Company size:
Startup
Product:
Claude Platform
Location:
North America
97% reduction in time critical vulnerabilities remain open
Exposure-to-remediation compressed from days or weeks to minutes
Response time to zero-day vulnerabilities reduced to 30 minutes
Down from days of manual investigation and coordination

Cogent is an applied AI lab building agents to automate critical security tasks for Fortune 1000 enterprises. Where many security tools focus on finding vulnerabilities, Cogent focuses on fixing them. Cogent automates investigation, prioritization, and remediation across the full vulnerability lifecycle.

With Claude, Cogent achieved:

  • 97% reduction in time that critical vulnerabilities remain open, compressing remediation cycles from days or weeks to minutes
  • Response time to zero-day vulnerabilities reduced to 30 minutes, down from days of manual investigation and coordination
  • 90% reduction in vulnerability noise requiring human review
  • Reduced average investigation time from days to minutes 
  • 40+ hours per month reclaimed from manual reporting per enterprise customer

The challenge

Reduction in time that critical vulnerabilities remain open

Read more
Next

Reduction in time that critical vulnerabilities remain open

Next
97%

Reduction in time that critical vulnerabilities remain open

The gap between finding and fixing

Security teams at large enterprises are generally effective at discovering vulnerabilities: scanners can surface thousands of findings daily. The hard part is the tedious, time consuming work that comes after that: determining which ones actually matter, who owns the fix, and what the exact remediation steps are. Those answers require pulling data across scanners, endpoint detection tools, asset inventories, threat intelligence feeds, and configuration databases, then synthesizing it manually.

The work is slow and often inconsistent. High-severity vulnerabilities can sit open for days or weeks. “AI has shifted the balance of power in cybersecurity,” said Geng Sng, Cogent's CTO. “Attackers now automate most of the attack lifecycle, compressing what once took weeks into hours. Meanwhile, defenders still rely on fragmented tools and manual coordination.” Cogent's founders wanted to build a system that could do this work continuously and at machine speed, across the full vulnerability lifecycle.

The solution

Response time to zero-day vulnerabilities

Read more
Next

Response time to zero-day vulnerabilities

Next
30 minutes

Response time to zero-day vulnerabilities

Cogent selects Claude for agentic reliability

Cogent evaluated multiple model providers using internal security-focused benchmarks. The decisive factor was performance on complex, multi-step agentic workflows.

In vulnerability investigation, an agent needs to follow a chain of evidence across disparate systems without losing the thread: a vulnerability surfaces in a scanner, which points to a specific software version, which maps to a set of assets, which have varying levels of exposure depending on compensating controls. In workflows involving 10-15 sequential tool calls, Claude maintained coherence and instruction-following where alternatives lost context.

That reliability made Claude Opus and Haiku models the clear choice for production deployment in enterprise security environments, where incomplete reasoning has real consequences. 

"Claude consistently performed best on complex, agentic workflows, especially multi-step investigations requiring policy adherence and sustained reasoning across multiple tools," said Anirudh Ravula, Cogent's Head of AI.

Next

Next

The outcome

How Cogent uses Claude across the vulnerability lifecycle

Fixing a vulnerability requires three things to go right in sequence: understanding what’s actually exploitable, deciding which issues deserve immediate attention, and actually resolving them. Most security teams do all three manually. Cogent automates the full chain by building the end-to-end remediation stack then embedding  Claude as the reasoning layer at each step.

Investigation: Cogent's platform continuously pulls from scanners, logs, asset inventories, and threat feeds, building the environmental context that doesn't exist anywhere in a customer's environment ready-made. From there, Cogent's investigative agent works autonomously: tracing asset ownership across systems, synthesizing threat intelligence and business context into a risk score, and mapping the remediation processes that apply to each asset. For issues that warrant deeper analysis, security teams can ask questions in plain language and get back clear, explainable findings. Investigations that once took days now happen in minutes.

Prioritization: A large enterprise typically faces millions of vulnerability-asset combinations at any given time. Traditional risk scoring treats them uniformly, assigning severity based on the vulnerability itself rather than the environment it lives in. Cogent's agents assess real-world exploitability, how critical the affected asset is to the business, whether it's exposed to the internet, and what compensating controls are already in place. The result is a ranked list that reflects actual business risk, not a generic severity label. False positives drop; the issues that truly matter surface.

Remediation: Once vulnerabilities are prioritized, Cogent's agents generate action plans, identify the responsible owner, and draft implementation steps. Cogent is advancing toward fully autonomous remediation: agents that execute fixes directly within defined guardrails, with verification loops and policy controls at each step.

The results are measurable. Customers have reduced the time critical vulnerabilities remain open by 97%. Response time to zero-day vulnerabilities has dropped to 30 minutes. Vulnerability noise requiring human review has fallen by 90%, freeing security teams to focus on findings that genuinely require attention. Individual analysts have reclaimed more than 40 hours per month previously consumed by manual reporting.

One enterprise customer at a large hospitality brand put it simply: "In meetings, I used to say 'I'll get back to you on that' and spend hours in BI tools and Excel. Now I ask Cogent in plain language and generate charts in seconds. Executive questions get answered in real time, not days later."

Claude is also embedded in how Cogent builds its own product. The team developed an AI-driven software development lifecycle, integrating Claude into engineering workflows from specification through implementation and review. Smaller teams can now move faster and maintain the high security standards their enterprise customers require. 

Looking ahead: Fully autonomous systems

Cogent is working toward two capabilities next: fully autonomous remediation, where systems identify and fix vulnerabilities with minimal intervention, and offensive security simulation, where agents replicate attacker behavior.

“We are exploring Claude-powered agents that simulate sophisticated attackers, chaining misconfigurations and privilege escalations to uncover attack paths before adversaries do,” said CTO Geng Sng. “Our goal is fully autonomous systems, reducing millions of exploitable issues toward zero.”

"Claude consistently performed best on complex, agentic workflows, especially multi-step investigations requiring policy adherence and sustained reasoning across multiple tools."
Anirudh Ravula
Head of AI, Cogent