Q&A | Claude Platform

Building an autonomous AI engineer: A Q&A with Cognition

Try Claude
Contact sales
Play video
Industry:
Software
Company size:
Startup
Product:
Claude Platform
Location:
North America
3.5x increase in merged PRs
per week after adopting Claude Sonnet 3.6

The most driven founders are problem solvers. Watch their unscripted conversations with the Anthropic engineers.

Read more
Next

The most driven founders are problem solvers. Watch their unscripted conversations with the Anthropic engineers.

Video caption
Next

The most driven founders are problem solvers. Watch their unscripted conversations with the Anthropic engineers.

Prev
Next
"There’s so much more for us to do together than separate, and that’s what we’re excited about." —Scott Wu

Cognition is the company behind Devin, one of the first AI software engineers. Devin launched in early 2024 and has since become an established name in AI engineering and enterprise AI transformation. The early move into the emerging AI software engineering space drove explosive demand; Cognition has deployed its AI engineers across enterprises including Goldman Sachs, Mercedes-Benz, and the US Army.

Scott Wu, CEO, and Walden Yan, co-founder and CPO, sat down with Anthropic to discuss what makes autonomous agents fundamentally different from code-completion tools, how Claude's capabilities have shaped Devin's evolution, and what's ahead for software engineering. 

Anthropic: You've always had a bet on autonomous agents, going back to early 2024 when the technology was much earlier. What's uniquely challenging about powering an agent that works autonomously?

Scott Wu, Cognition: The bar for an autonomous agent is fundamentally different from the bar for a code-completion tool. Users systematically under-specify tasks. They have context the agent doesn't. The agent has to clarify, ask the right questions back, and infer intent correctly, because a wrong starting point means the entire trajectory goes off course.

The agent also has to stay focused over long horizons without drifting. A lot of our engineering work goes into trajectory monitoring, which means detecting when an agent is going off track, and steering it back. Before today's frontier models, the primary failure mode was consistency. Some trajectories would work, but the output quality degraded over long contexts, variance was high, and it just wasn't reliable enough to trust autonomously.

Real-world success for us looks like this: a well-scoped ticket comes in, the agent ships it, the PR gets merged. That's the bar our customers hold us to

Walden Yan, Cognition: Claude models were very early on, natively agentic. Devin has a lot of particular behaviors that we like to keep around for our users. Having a long set of evals allows us to have the confidence that when we swap a new model in, we don't regress on any important product behaviors, which is really important for us. We want to be able to speak definitively internally about which models we think are best and use those for our capabilities. 

How would you describe what the overall experience of working with Devin is like? 

Scott: The whole idea is getting you to a point where you as a human can operate in terms of higher level decisions and trade-offs and not have to think about every single little detail in the code. Devin will send you a screen video recording of ‘You told me to fix a bug, I fixed it, here's the PR, but by the way, I actually went through and clicked through myself to make sure it works now.’ And here's like a video of that working.

"The far-out vision is Devin not just being an IC engineer, but giving it much higher-level goals." —Walden Yan

Cognition routes across multiple models. What specifically makes Claude well-suited for the autonomous, long-horizon work you route to it?

Scott: One is just the ability to do long-running tasks. With a lot of models, you generally see that after enough time, they get confused or forget what they were doing. Claude models have been ahead of the curve at being able to follow through and consistently work on a longer-running task.

Two is having intelligent usage of the tools available to it. With Devin, we give the model access to all sorts of different things: the PR itself, the commit history, different files of the codebase, the ability to ask a clarifying question. It takes a certain kind of intelligence to know how to use the different tools at your disposal, or when to use a tool at all.

The third is more subjective. You want to be able to give the agent a two-line description of what you think needs to happen and have it expand from there and already know what you mean about the other details. It’s a little different from the binary of ‘Did it do the task or not?’ We've often found that Claude models perform particularly well at that.

"Claude models have been ahead of the curve at being able to follow through and consistently work on a longer-running task."
Scott Wu
CEO, Cognition

When you get access to a new model, what does the evaluation process look like?

Scott: We have our own set of internal evals that cover all the different parts of software engineering. We have an eval for how good you are mechanically at performing an edit in a file. We have one for how good you are at locating the right files in the codebase that correspond to this issue the user described. And then we have end-to-end evals for what we'd expect a software engineer to do.

When Claude Sonnet 3.6 came out in 2024, that was the biggest leap we'd seen in that benchmark score. We started using it internally, and we 3.5xed merged PRs per week because there were just so many more tasks you could start to work with that model on.

How quickly does a new Claude model typically make it into Devin's production workflows?

Walden: We try to implement it as soon as we have access. If we're confident the model is strictly better than what we have out there, we'll usually straight swap out on day one. The feedback loop goes both ways. Anthropic has sent engineers to work with us to try new capabilities with models. And then the feedback we gave and sent a lot of examples on—that did improve the future models, which was really nice to see.

You've talked about how much engineering sits in the harness around the models. Can you give a sense of what that infrastructure looks like?

Scott: Every time we change which model handles which part of the workflow, the harness has to change with it. Prompts, tool definitions, context management, trajectory monitoring, and guardrails are all tuned to the specific model behind them. Keeping that surface area stable while the underlying model mix evolves is a constant engineering investment. Roughly 50 to 70 engineers work on the model integration surface across the full product.

And there's so much depth in software engineering as a whole. VM sandboxing alone is something we've rebuilt many times. How fast is the VM ready from the moment you kick off the agent? That's a really hard problem, because it's not just the actual spin up. The agent has to be ready to go with the latest code, the latest dependencies, the right repos. 

Enterprise usage of Devin has been accelerating. What's driving that growth?

Walden:  I think our usage of Devin since late last year is up at least 7x. It's partially new use cases like debugging and security scanning. It's also partially that greater long-horizon consistency means people can let these agents run for longer and trust them.

So much of software engineering is actually maintenance and fixing bugs, not building new software. If you can free up their time by having Devin automatically start responding to bugs, that would be massively helpful. We are seeing the new Claude models getting quite good at using third-party MCPs to look at logs and incidents.

"Claude models have been ahead of the curve at being able to follow through and consistently work on a longer-running task." —Scott Wu

As coding itself gets easier with AI, how do you think about where Cognition focuses?

Scott: One thing that happens now that the part of writing the code gets so much easier is you actually start thinking about all the other parts of the process and how to really optimize this. 

I really don't believe that there's just a single product for all of code or all of software engineering. The question for us has always been, what is the thing that we really want to narrow in on and focus on above all else? And how are we going to make that into a true best-in-the-world experience? For us, that is largely the entire flow of how you work with and use a full remote agent.

Looking ahead, what are you most excited about?

Scott: I love typing code, but I don't think it's something that we'll need to do for all that much longer. Right now, our engineers at Cognition don't type code anymore. You can just give instructions and prompts to your agents and have them go work on it. We're pretty quickly getting to a world where you can really just work with the specs and diagrams of what you want your product to be, and English can be the source of truth of how we build software. 

That's exciting because it means way more people will get the chance to build software of their own. Walden has this line I've always loved: for so long we've all been living in survival mode of Minecraft, and pretty soon we're going to be in creative mode. It really feels like we’re living in the golden age of software engineering. There’s so much more for us to do together than separate, and that’s what we’re excited about. 

Walden: The far-out vision is Devin not just being an IC engineer, but giving it much higher-level goals, having it come up with its own tasks, and spin up its own engineering team to go execute on. 

Choosing the right Claude model

Learn when to use Haiku, Sonnet, or Opus to get better results and stay inside your rate limit. A practical guide to picking the right Claude model.

Read more
Choosing the right Claude model
Next

Learn when to use Haiku, Sonnet, or Opus to get better results and stay inside your rate limit. A practical guide to picking the right Claude model.

Video caption
Next
Choosing the right Claude model

Learn when to use Haiku, Sonnet, or Opus to get better results and stay inside your rate limit. A practical guide to picking the right Claude model.

"The far-out vision is Devin not just being an IC engineer, but giving it much higher-level goals."
Walden Yan
Co-founder and CPO, Cognition

Next

Video caption
Next

Prev
Next