Case study | Claude Platform

Coinbase enhances customer support and operational efficiency with Claude

Industry:
Financial services
Company size:
Medium
Product:
Claude Platform
Partner:
Google
Location:
North America

99.9999%

availability for customer fund access

35-50 apps

built with internal CB-GPT platform

Coinbase, a leading cryptocurrency exchange, uses Claude to power its AI-driven customer support chatbot, agent assist tool, and help center search. This enhances customer experiences and improves operational efficiency across its platform, supporting over 100 geographies and $226 billion in quarterly trading volume.

With Claude, Coinbase saw:

  • Increase in automation rate for their customer-facing chatbot
  • Reduced customer service handling time
  • Significant improvements in search relevance for their AI-powered help center
  • Ability to handle thousands of messages per hour
  • Support for several million users

Addressing scalability and consistency in crypto customer support

With unpredictable spikes in trading volume and customer inquiries, Coinbase needed a flexible AI solution to automate routine inquiries, assist human agents, improve help center functionality, scale rapidly to handle demand surges, and maintain strict security and compliance standards.

Varsha Mahadevan, Senior Engineering Manager at Coinbase, explains, ā€œThe crypto economy presents a distinct challenge due to its unpredictable nature. Traffic patterns are volatile, with sudden and intense spikes in activity. This demanded a solution that prioritized high availability to handle these surges seamlessly.ā€

Selecting Claude for performance, flexibility, and security

Coinbase chose Claude for its performance, multi-cloud flexibility, and robust security features. Varsha Mahadevan, Senior Engineering Manager at Coinbase, emphasizes, ā€œClaude outperformed all competitors in our internal tests, making it the top choice for our needs. Its performance and availability in AWS Bedrock and Google Cloud were key in our decision.ā€

Coinbase’s multi-cloud strategy with Claude addresses challenges in the volatile crypto market. Mahadevan explains, ā€œIn our industry, it’s essential that customers have uninterrupted access to their funds. We’re committed to achieving 99.9999% availability for near-constant uptime and reliability.ā€ This approach ensures high availability and effective load balancing, and enhances security through redundancy. The multi-cloud setup optimizes performance and cost by managing AI model quotas across different cloud platforms.

Mahadevan adds, ā€œAnthropic’s multi-cloud solution stands out for its scale, performance and security, aligning with our operational needs and customer expectations. It exceeded our performance benchmarks and met all our security requirements, making it the ideal solution.ā€

Implementing Claude across customer-facing and internal systems

Before releasing their conversational AI system, Coinbase engaged in several collaborative sessions with the Anthropic team. Coinbase guided Anthropic through their system architecture and shared the prompts used in their AI chain. Anthropic provided feedback, best practices, and tips for optimizing Claude prompts. Coinbase incorporated this feedback into their implementation, refining their approach based on Anthropic’s expertise. Additionally, Anthropic shared examples of their own complex internal prompts, inspiring Coinbase to structure their instructions to Claude more effectively.

Coinbase integrated Claude into three key systems:

  • Customer support chatbot: An agentic system using Claude for query rephrasing, response generation, and output styling, with robust financial compliance guardrails.
  • Agent assist tool: Helps human agents draft responses, explain procedures, and access relevant information. Mahadevan noted, ā€œIt’s highly efficient to not spend time or effort refining responses in multiple languages for the customer.ā€
  • Help center search: Uses Claude to enhance result relevance and generate concise answers, leveraging Coinbase’s existing knowledge bases and customer data.

Coinbase also created CB-GPT (Coinbase GPT), an internal platform for building AI-powered applications for rapid experimentation and development. Mahadevan reports, ā€œWe’ve built over 35 to 50 applications.ā€ CB-GPT allows teams to quickly prototype and launch new AI use cases, supporting the company’s vision of providing AI assistance for all employees and customers.

Improving support efficiency and customer experience

The customer support chatbot has increased automation, resolving more inquiries without human intervention. The AI assistant has also improved average handling time for human agents, enabling faster customer service.

Claude has successfully managed unpredictable cryptocurrency trading volumes and support demands. This has given Coinbase flexibility to handle traffic spikes while maintaining high-quality support.

Coinbase’s AI tools have also sped up onboarding and increased support staff productivity. Mahadevan highlighted the benefit, ā€œNew agents join weekly and require proper training and familiarity with procedures. This Agent Assist chatbot streamlines onboarding by enabling them to query knowledge bases, offering multi-lingual support, and efficiently processing a wide range of unstructured text inputs.ā€

Expanding AI capabilities to transform the crypto experience

Coinbase is excited about generative AI’s potential to transform their business. Future plans include expanding personalized support enriched with customer data, applying AI across more business functions, developing custom fine-tuned models for specialized tasks, and exploring AI applications in crypto trading, security, and product development.

Mahadevan outlines AI’s impact on Coinbase and its customers: ā€œAI frees up hours each week for employees across various roles. It’s not just about doing more of the same work; it’s about exploring new frontiers. It’s about unlocking new value and possibilities for our employees. Our vision is two-fold: AI support for every customer and employee.ā€

Coinbase sees Claude as a key partner in achieving their mission.

Once in three decades a technology emerges that impacts every function in an enterprise. I’m optimistic about this and excited to bring this power to Coinbase. We think Claude will help Coinbase build solutions for different customer segments and bring a billion customers to the crypto economy.

— Varsha Mahadevan, Senior Engineering Manager at Coinbase