Case study | Claude Platform
Cove creates the future of visual AI collaboration with Claude
Cove is pioneering a new way to interact with AI through a visual workspace, where users think alongside an AI collaborator. Unlike traditional chatbots or AI assistants, Cove provides a canvas-like environment for exploring ideas visually and non-linearly, mimicking natural thought processes. By implementing multiple Claude models, Cove has created an intelligent thought partner to help users tackle complex projects and ideas.
By integrating Claude, Cove:
- Improved response accuracy and context understanding
- Saw 30% faster response times compared to previous solutions
- Achieved optimal performance by pairing best-fit Claude models to different use cases
Reimagining human-AI collaboration
Founded by veterans from Google Maps, Uber Eats, and Stripe, Cove aims to create a new paradigm for human-AI interaction.
Instead of a single chat thread, each Cove session takes place in a visual workspace. When a user asks a question, AI streams answers into the workspace in the form of cards. The user can also add cards containing text, tables, images, webpages, and PDFs—each element becomes shared context between the user and the AI.
The user and the AI can both edit all content in the workspace, allowing them to build off each other’s ideas. Cove’s AI can even make precise edits without having to re-stream a whole answer. Every step of your journey, Cove suggests many possible next steps, so you’re never stuck.
“People come to Cove to collaborate with AI on a variety of personal and work projects,” says Stephen Chau, co-founder of Cove. “Just some examples include planning kids’ birthday parties, building exercise and meal plans, working on business plans, finding sales prospects, designing home renovations, and more.”

Why Cove chose Claude
Cove evaluated various large language models before selecting Claude. “We were initially uncertain if LLMs could support our ambitious product vision,” explains Chau.
Fulfilling this vision required complex prompting. Andy Szybalski, co-founder and design lead, explains, “Our prompt is complex because there are many commands we want the LLM to access for manipulating the workspace—creating cards, editing text, adding columns to tables. We need to be very prescriptive about syntax in some places while requiring extreme creativity in others. Finding a model that excels at both was crucial.”
Throughout their rigorous testing, Claude consistently outperformed alternatives.
Having worked with many different models, sometimes you reach a point where no matter how you phrase something, the model just stops listening and feels like it has a mind of its own. With Claude 3.5 Sonnet, it keeps listening and follows instructions more reliably.
— Mike Chu, co-founder and engineering lead
Chu also highlighted Claude’s large context window and prompt caching as key differentiators. “Claude’s larger context window allows for nuanced steering of responses in a cost-effective way.” Chu adds, “We cache about 70% of our prompt, mostly examples that drive good outcomes for our users.” The Cove Sidebar browser extension also makes use of Claude’s large context window, allowing users to tap into Claude’s reasoning ability alongside their existing workflows.
Finally, Chau highlights the importance of Claude’s tone, saying, “We think of Cove as your AI thought partner. In considering the best collaborative partnerships you’ve had, the tonality is a big part.”
Inside Cove’s dual-model architecture
One particular challenge is Cove’s requirement for both advanced reasoning ability and fast response time. In order to balance these needs, the team leverages two different Claude models for specific functions:
Claude 3.5 Sonnet is used for much of the core reasoning:
- Interprets user input and determines how to respond
- Edits and manipulates items in workspace
- Generates new content in workspace
- Example: When a user starts a new project, Sonnet analyzes the request and determines the initial cards, content, and other visual elements needed
Claude 3 Haiku is used for real time interactions where speed and cost are key:
- Provides contextual suggestions as users work
- Generates low-latency responses for dynamic interface updates
- Example: As a user edits a table, Haiku might suggest adding relevant columns or expanding certain points
“After Claude 3.5 Sonnet generates an answer, we immediately trigger Claude 3 Haiku for quick suggestions, creating a seamless experience for users,” explains Chu.
The future of collaborative thinking
Cove envisions a future where AI is integral to complex thinking and problem-solving. “Imagine having an AI thought partner with all the helpful context you need. You also have a workspace to workshop ideas and problems, one that is transforming and improving based on how you’re interacting with AI.” As Cove helps more users work through complex tasks, the team will be able to use this data to further improve the AI’s capabilities as a thought partner.
As Cove evolves, the team remains focused on their core mission: empowering people to think brilliantly. Chau emphasizes, “We are excited to see models like Claude continue to advance their capabilities in reasoning and thinking. We hope Cove will be the user interface that complements these model advances so that people can get the most out of AI.” With Claude’s advanced capabilities at its core, Cove is poised to redefine human-AI collaboration, ensuring that in the future, no one has to think alone.
