Case study | Claude

Cox Communications drives a 7x return on AI across its B2B funnel with Claude and Accenture

Industry:
Telecommunications
Company size:
Large
Partner:
AWS
Location:
North America

7x ROI

on Cox Communications’ first year of AI investment

55% faster speed to market,

an early indication of a 2-point lift in B2B conversion, and 40% higher efficiency

June 29, 2026

Cox Communications is the largest private broadband provider in the United States, with 15,000 employees serving six million customers over a fiber network that reaches roughly 12 million homes and businesses. Its commercial business sells broadband, wireless, and connectivity to companies of every size. Cox set out to rebuild how it markets and sells, working with Claude and its strategic transformation partner Accenture.

With Claude, Cox Communications:

  • Achieved a 7x return on its first year of AI investment
  • Drove 55% faster speed to market, an early indication of a 2-point lift in B2B marketing conversion, and 40% higher campaign efficiency
  • Cut the cost of validating and enriching sales leads by 86%, with accuracy up from 18% to 97%
  • Generated personalized campaign content across 120 micro-industries and eight customer segments
  • Cut the prep a seller does before a sales call from hours to minutes
  • Scaled to ~2,500 Claude Code users, more than half of them outside engineering

The challenge

A growth engine that had run out of room

Adopting AI across a company of this size was a challenge in itself: standardizing on tools teams could trust, getting people who had never written code building safely, and deciding what was worth building at all. Leadership set three priorities: revenue growth, customer experience, and cost. Growth was the top priority, and the hardest to deliver.

In the B2B segment of the business, the growth had slowed and was ready for a new playbook. For years, Cox had pushed the same broad campaigns to everyone. “The one-to-many marketing approach was no longer delivering the growth we needed,” said Sarah Kim, Head of Marketing for Cox Business. “To meet our revenue ambitions, we had to shift to a more targeted, personalized approach and orchestrate engagement seamlessly from awareness through close. AI became essential to operationalize and scale this new go-to-market model across marketing and sales.”

Field sales ran on fairly manual effort. A seller heading to a street of small businesses would open Salesforce, research each prospect by hand, and assemble a prep sheet, sometimes printing it to carry to sales meetings. The data underneath was the real problem: lead lists ran only about 13% accurate and were expensive to build, which sent sellers and marketers chasing prospects that went nowhere.

Eric Pace, who leads Cox’s AI Center of Excellence, had been fielding the same request from leadership for five years. “We want actual marketing automation,” he said, “not automated steps in the flow, not more SaaS applications that make it easier for humans to do what they’re already doing.” Until recently, the building blocks for that kind of automation did not exist.

Q&A: Cox Communications
Q&A: Cox Communications

Cox Communications President Mark Greatrex sat down with Anthropic to talk about rolling out AI to 15,000 people.

The solution

A trusted partner, a default model, and a stack they could monitor and control

To rebuild its B2B marketing and sales, Cox partnered with Accenture, a strategic transformation partner already embedded across the company. Before any product, the two settled the operating model: how execution would run between the traditional IT teams and the new AI Center of Excellence. “We had to make the operating model concrete, down to almost a task level, across the AI product development life cycle,” said Katherine Mohrig, who leads the Cox engagement at Accenture. “vs. high level, directional hub-and-spoke.”

Accenture’s approach was to expand the foundation Cox already had rather than impose a top-down program, seeding champions across the company’s different technology stacks and training teams to train others. From there, Accenture built the products: the marketing and sales agents, and the harnesses with context and data systems. Cox steered the work to its highest-value priorities.

Claude Code changed how fast that building went. “Only about 25% of our time is spent on actual development,” Mohrig said. “The majority of our effort is data enrichment, validation and cleansing, security gateways, and partnering with the business for testing and buy-in.”

A default model, accessed with control

Cox runs primarily on Amazon Web Services (AWS), and Claude was the natural default. The team’s side-by-side comparisons on its own use cases confirmed it. “If you’re going to work in AWS, use Anthropic by default,” Pace said. “The outputs are more aligned to the business problems we’re trying to solve, and they align to our responsible AI principles.” For a 128-year-old family business, that responsible-AI focus mattered as much as performance. “We do good, we don’t do harm,” said Mark Greatrex, the company’s president.

Cox accesses Claude through Amazon Bedrock, which Matthew Shorts, who runs the infrastructure organization at Cox, chose because it “already extended our existing footprint, and it fit very well into our security and observability principles that we already had across the organization.” Amazon Bedrock let Cox apply the same tooling and governance to Claude that it used for its other models, including the open-weight models it runs and fully controls on-prem. “We have a strong runtime security requirement, so we can view all calls in and out and potentially jump in and stop if it starts to drift from standards,” Shorts said, whether that meant straying off-brand or against the company’s data-protection rules. Building on Amazon Bedrock kept Claude inside the observability and guardrails Cox applied everywhere else.

Marketing: the CAMI agents

With the model and its controls settled, the work turned to the products themselves. The first went to marketing and sales, a family of agents the team named “ami,” French for friend. Cox’s B2B unit markets across 120 micro-industries and eight customer segments, a level of personalization the legacy one-to-many campaigns could not reach. Working from a shared knowledge base, the marketing member of the suite, CAMI (Content and Audience Mapping Intelligent assistant), generates the campaign brief, plans the work, and produces content tailored to each micro-industry and segment, factoring in how many products a customer already has, how they use them, and what competitive intelligence suggests about their area.

A single campaign can produce roughly 32 pieces spanning marketing content and sales collateral, all of it flowing into Salesforce, for 50-100 campaigns annually. The B2B marketing team runs its campaigns through CAMI, and the personalized content began lifting conversion where the broad approach had stalled and getting campaigns to market faster.

Sales: SAMI, from prep to order fulfillment

Sales came next. SAMI, the sales side of the suite, picks up where CAMI leaves off, running on Claude through Amazon Bedrock like the rest of the ‘ami’ agents. SAMI can help proactively identify high priority opportunities for a seller, and then help them pursue it. Where a seller once built a prep document, a call script, or a customer email by hand, SAMI assembles it automatically: account history, product usage, prior call-center sentiment, propensity to buy, and a recommended, micro-industry-specific script, alongside competitive intelligence pulled from public signals.

New capabilities in development let a seller dictate notes between visits and have the system enrich the opportunity and update Salesforce. The suite reaches further down the funnel, too, helping order-fulfillment specialists organize and execute their work. All of it shares the knowledge base and connects to Cox’s tools through the Model Context Protocol (MCP).

A cleaner data layer: The Cube and lead validation

The agents were only as good as the data beneath them, so the team rebuilt that layer too. The result is an AI-curated data architecture, six-layer model Cox calls The Cube. The lower layers references the classic machine learning the company already has, and adds new signals and feature stores. The upper layers, Pace said, are “where we inject Claude models behind the scenes to drive insights or intelligence that we couldn’t get before.”

On that foundation, Cox built data products to fix specific problems, starting with the unreliable, expensive-to-build lead lists. A validation pipeline now uses Claude to research and verify each lead, turning messy lists into clean, usable records. To keep costs down, Cox matches the model to the task: Haiku for retrieval and summarization, Opus for the heaviest reasoning, and Sonnet in between.

Citizen development with Claude Code

The enterprise products were only part of the build. Cox opened Claude Code to its broader workforce, and adoption ran well past engineering to roughly 2,500 people, more than half of them in non-technical roles. Employees built their own agents with Claude Code, separate from the enterprise systems built with Accenture. The marketing team, for one, used it to fill the gaps those systems left. Cox kept that work governed, with guardrails and open visibility into usage and spend, rather than letting it become shadow IT.

An agentic engine for the whole funnel, now in pilot

The most ambitious system is still in pilot. Cox and Accenture are building an agentic go-to-market capability that runs from a prospect’s first signal all the way to contract close. It generates and places ads through Amazon Ads, builds a tailored landing page for each prospect, and moves the opportunity along on its own. Rather than script every step, the team gave the agent room to define its own process. It tunes itself against goals like qualified-opportunity conversion and velocity, and carries lessons forward through persistent memory. Humans don’t run the funnel; they validate, oversee, and audit it.

Guardrails were added around brand, action, profitability, and spend. “You can’t spend $10,000 on Amazon ads to acquire this customer who will spend $1,000 total,” Mohrig said. “But the agent can choose to place an ad if it believes that will further its goals, and it will generate content for that ad.”

To capture the judgment that used to live only in people’s heads, Accenture also built a “Skill Studio” where business users document tacit knowledge as reusable skills the agent calls on when it needs them.One of the skills includes how to interpret competitive data and formulate actions from it. The majority of these skills are optional, meaning the agent can choose to leverage them but is not required to. The agent can also modify skills over time as it optimizes its actions and learns based on its results.

Cox is running the pilot on a broader segment of small business buyers who purchase a single product digitally, a slice challenging to serve with dedicated human attention. The target is on the order of 1,000 new customers in four to six weeks. Pace frames it as a chance to “push the envelope and test our chops” on what an agentic system can do.

Cowork
Cowork

Give Claude access to your local files and let it complete tasks autonomously. Agentic capabilities for non-technical knowledge work.

Read more
“We inject Claude models behind the scenes to drive insights or intelligence that we couldn’t get before.”
Eric Pace Head of AI, Cox Communications

The outcome

Tangible returns, and a template to scale them

The clearest proof is at the top line. Cox saw a 7x return on its first year of AI investment, a number Greatrex’s team tracked deliberately by building business cases and reading back the ROI. That result, and the ones beneath it, kept the company investing even as other discretionary work was trimmed.

Underneath the top-line return are the operational gains. The marketing suite drove 55% faster speed to market and saw an early indication of a 2-point lift in conversion, as well as 40% higher efficiency. Cox redeployed that capacity against new growth rather than cutting. Lead validation got cheaper and more reliable at once: the cost to validate and enrich a lead fell by 86%, accuracy climbed from 18% to 97%, and each lead now processes in under a minute, so sellers spend their time on prospects worth pursuing. On the sales side, SAMI cut the work a seller spends preparing for a call from hours to minutes.

The cost of running these systems is real, and so far the value has outrun it. “Every time we show up, we say, ‘Yes, this sounds expensive, but look at the value it’s producing,’” Pace said. “And they say, ‘Okay, keep going.’”

Iteration sped up too. “You’re not doing traditional A/B testing where you do a hundred a year,” Shorts said.“You’re doing a hundred or more a day, because you’ve been able to make those changes that much quicker and with less risk.”

The agentic go-to-market pilot is meant to prove a pattern the company can repeat across every function. “It’s a blueprint we can apply everywhere,” Pace said, “ultimately driving toward our goal, which is to make the company 10x what it is.”

“Every time we show up, we say, ‘Yes, this sounds expensive, but look at the value it’s producing.’”
Eric Pace Head of AI, Cox Communications