Case study | Claude Platform

Cox Automotive transforms car sales with Claude in Amazon Bedrock

Industry:
Professional services
Company size:
Large
Product:
Claude Platform
Partner:
AWS
Location:
North America

2x increase

in consumer lead responses and test drives

80% positive

feedback from sellers using AI listings

Cox Automotive, the world’s largest automotive services and technology provider, is leveraging Claude in Amazon Bedrock to generate high-quality, tailored content across its portfolio of software solutions, helping dealers and consumers save time on marketing, vehicle merchandising, and routine communications.

With Claude, Cox Automotive is delivering client and consumer benefits, including:

  • More than doubling consumer lead responses and test drive appointments through the VinSolutions CRM platform.
  • Achieving 80% positive feedback from sellers using AI-generated listings descriptions.
  • Reducing dealer website content creation time through managed services platform, achieving same-day deliverables for blog posts and landing pages while also maintaining SEO performance and generating more than 9,000 client deliverables to date.

Meeting modern automotive industry challenges

Fueled by the largest breadth of first-party data and fed by 2.3 billion online interactions a year, Cox Automotive tailors leading solutions for car shoppers, auto manufacturers, dealers, lenders and fleets. The company has a portfolio of industry-leading brands that include Autotrader®, Kelley Blue Book®, Manheim®, vAuto®, Dealertrack®, NextGear Capital™, CentralDispatch® and FleetNet America®.

Over the past decade, their data teams moved from siloed operations focused primarily on vehicle valuations to building a centralized, governed data platform that powers AI applications across all its solutions.

Why Cox Automotive chose Claude

As Cox Automotive started exploring generative AI, they needed a solution that matched their rigorous standards for enterprise deployment. Early on, the team built a sandbox environment to methodically evaluate major large language model providers through direct API testing.

Claude stood out for its strong performance across three critical metrics: latency, cost, and accuracy. Ben Flusberg, Chief Data Officer at Cox Automotive, said, “Claude consistently ranks among the most advanced generative AI models available, and continues to push innovation forward with each update.” The team particularly valued Claude’s model family approach. “The flexibility of having Sonnet and Haiku models easily available via API in Amazon Bedrock lets us optimize for latency, cost, and accuracy based on each specific use case.”

Cox Automotive could select Claude 3.5 Sonnet for complex tasks requiring deeper comprehension, like analyzing its internal data catalog and generating detailed dataset table and column descriptions, while using Claude 3.5 Haiku for high-volume, rapid-response scenarios. This flexibility allowed them to balance performance and cost across their diverse automotive use cases.

As a long-time AWS customer, Cox Automotive also found that accessing Claude models through Amazon Bedrock significantly streamlined their generative AI deployment. “Integrating Claude through our established technology infrastructure made everything easier,” said Flusberg.

How Claude powers automotive content creation and personalized communications

Cox Automotive is currently leveraging Claude to enhance three key products:

  • VinSolutions CRM transforms dealer-consumer communications by generating personalized emails and texts based on real consumer shopping interests. The system verifies vehicle information against Cox Automotive’s proprietary database, ensuring accuracy while driving more engaging dealer-consumer interactions that lead to appointments and sales.
  • Autotrader Private Seller Exchange (PSX) powers consumer peer-to-peer vehicle sales by automatically generating compelling used vehicle listing descriptions. The system combines seller input with verified vehicle data, while maintaining human review and editing to ensure quality and accuracy. enabling private parties to market their vehicles more effectively while maintaining marketplace trust.
  • Dealer.com managed services creates SEO-optimized blog posts and landing pages for dealer websites that previously took multiple days to produce manually. This content maintains each dealership’s unique voice and can be tailored for specific audiences, leveraging Cox Automotive’s deep vehicle knowledge for technical accuracy. Through these enhancements, Cox Automotive clients are getting high-quality marketing content online faster than before.

Additionally, Cox Automotive is using Claude to improve its own internal data governance processes. Leveraging sparse metadata as a starting point, the system generates comprehensive descriptions of datasets within their enterprise data platform. This enhanced data foundation enables teams across Cox Automotive to better understand and utilize data assets, reducing friction and creating a flywheel effect for powering further AI applications.

In all these cases, Cox Automotive’s systems present the AI-generated content to the user for validation and acceptance, providing an extra layer of oversight to ensure accuracy.

Building an AI-powered future for the automotive industry

Cox Automotive sees AI as key to transforming the automotive industry through differentiated customer experiences and more streamlined operations. They invest heavily in maintaining a high-quality data foundation, generating actionable intelligence across automotive domains, and fostering a data-driven culture of testing and learning. Their methodical approach to AI innovation guides their strategy. Flusberg said, “Driving value for our customers and for consumers is our North Star. We seek ways to improve processes using data and AI, and then we prove it out through rapid prototyping.” This focused experimentation allows Cox Automotive to move from successful pilots to broader implementations that benefit their entire ecosystem. By combining their automotive expertise, vast connected data resources, and Claude’s cutting-edge capabilities deployed in Amazon Bedrock, Cox Automotive is well positioned to continue leading an AI-driven transformation across the automotive industry.