Q&A | Claude Code

Cox Communications on scaling Claude across largest privately-held telecom company in US

Industry:
Telecommunications
Company size:
Large
Partner:
AccentureAWS
Location:
North America

7x ROI

on the first year of AI investment

~2,500 Claude Code users,

more than half of them outside engineering

Cowork
Cowork

Give Claude access to your local files and let it complete tasks autonomously. Agentic capabilities for non-technical knowledge work.

Read more

June 25, 2026

Cox Communications is a family-owned company and the third-largest cable provider in the United States, serving six million customers over a fiber-powered network that reaches roughly 12 million homes and businesses. Mark Greatrex, the company’s president, and Eric Pace, who leads its Center of Excellence for AI, sat down with Anthropic to talk about rolling out AI to 15,000 colleagues, why leadership and values shaped the path, and what they are building next.

Anthropic: Cox has been around for a long time, serving millions of residential and commercial customers across the country. How has your approach to AI evolved to get you here?

Mark Greatrex, President, Cox Communications: When I arrived as chief marketing and sales officer, we had a big focus on data, marketing and sales science, and on ROI. We then applied machine learning to network management, to real-time decisioning for revenue growth, and to retention, which built the capability to embrace AI early. We created our Center of Excellence for AI in 2024, and I asked for three things: AI to accelerate profitable revenue growth, which is our number one priority; AI to step-change customer experience; and AI to take real cost out of operations.

What’s the biggest barrier to getting 15,000 people to actually adopt AI?

Eric Pace, Head of AI, Cox Communications: The first barrier to adoption is literacy, and the second is leadership support. If your leaders aren’t talking about it, using it, and demonstrating publicly that these things are okay, and that they’re not here to take jobs but to amplify the work people do, you won’t see the adoption you need. Without Mark standing up and showing we’re behind it, it would be very hard to sell our value proposition to the rest of the company.

With so many possible places to apply AI, how did you decide where to focus?

Pace: Mark created a space where he said: revenue growth, experience, and expense are our focus, but you have carte blanche to find the best ways to get the benefits. When you give a team that kind of freedom inside a clear framework, you can run with it in really innovative ways. Most companies we talk to are going after efficiency AI, which everyone needs. But Mark pushed us to pay attention to top-line growth and experience too. The governance we had in place let us say no to a lot of ideas and focus only on the ones we believed would drive real benefit.

Greatrex: I trust our teams: We set a high bar, create a framework, and in return Eric and the team gave us security, governance, and the discipline to build the business cases. They’ve earned the credibility to decide which are the best tools.

“I built a personal-brand engine the other day in Cowork. After a couple of months, there’s infinite power there for the everyday person.”
Eric PaceHead of AI, Cox Communications

How much do the values of an AI partner factor into which AI companies Cox works with?

Greatrex: As a business leader, I’ve become much more discerning about the values of the LLM partners we work with. When I look at who’s in the consideration set, I ask who is going to shape and steer a path to the responsible use of AI. Anthropic comes to the fore. That matters enormously to us. We’re a family-owned business focused on doing good. The responsible use of AI is huge, and I lean toward the partners where I see that values alignment.

Pace: That alignment of company values made it easy. Our default guidance to teams is: if you’re going to use an LLM in the cloud, use Anthropic through Amazon Bedrock unless there’s a specific reason to deviate. A lot of what we need in order to adhere to our responsible AI principles comes out of the box. With other options, we’d have to go double down on some of that. There’s a trust layer with Anthropic that makes the alignment to those values very easy for us. When teams run their own comparisons, the results back it up. I’ve never seen anybody say, “I was using Claude and I found this other model was better.”

What has your team actually built with Claude so far?

Pace: We’ve built a set of multi-agent systems, all backed by Claude through Bedrock, against our B2B marketing and sales funnel: lead validation and enrichment, campaign creation and brief execution, and seller enablement. Those are running in production now and starting to scale. On top of them, we’re building our most ambitious piece: an agentic system that can take a whole sales segment from the first signal to a closed order.

Claude Code is one of your biggest use cases. How is it being used, and has it spread beyond engineering?

Pace: We did an enterprise rollout of Claude Code before we ever gave anyone access to Chat or Cowork. So many employees were building their own agents on other platforms that when we told them we also had Claude Code, they rebuilt those workflows in it and started handing the hardest tasks off to richer environments Claude could help them build.

We’re on our way to 2,500 Claude Code users and climbing, more than half of them non-development engineers, business folks building their own agents to see what happens in the “software for me” era. We give them guardrails and say, so long as you stay in this frame, happy hunting. Because we proxy all the calls through our gateway, we have visibility into everything they’re doing. The way we put it: You have an everything maker and an anything doer, and you just have to be clear about what you want. If you’re comfortable in an IDE, use Claude Code; if not, Cowork will get you there.

Are the two of you using these tools in your own work?

Pace: The last 12 months have completely inverted how much I do with AI versus without, just because of how comfortable I’ve gotten in the CLI and the IDE. I use Claude Code for pretty much everything. I’ve also moved back upstream and started using Cowork for long-running research tasks. I built a personal-brand engine the other day in Cowork. After a couple of months, there’s infinite power there for the everyday person.

Greatrex: I try to model behavior, and first and foremost that means being curious. I use Claude all the time now as my thought partner. It broadens my field of view, makes me a lot more creative, and a heck of a lot more productive.

What results have convinced the business to keep investing?

Greatrex: We now know we got a 7x ROI on our first year of investment. And we’ve kept up the pace of AI investment even as a lot of our other discretionary development has been trimmed. The belief in AI has remained because of the results.

Claude on Amazon Bedrock
Claude on Amazon Bedrock

Build innovative AI applications with safer systems from Anthropic, supported by secure infrastructure from AWS.

“Our default guidance to teams is: if you’re going to use an LLM in the cloud, use Anthropic through Amazon Bedrock.”
Eric PaceHead of AI, Cox Communications

How did you bring skeptical leaders along?

Greatrex: We’re pioneering a new frontier so it’s natural to have some healthy skepticism. But it’s important to stay curious and open your mind to what’s possible. Eric and his team took building the business cases and reading back the ROI very seriously. I spent enough time with Eric to see the vision and the value, and I knew there was a real there there.

Pace: For example, we have a project we call The Cube. The Cube is a six-layer set of data and AI-generated inferences about customer behavior, built on top of the classic machine learning and data science we already had. What Claude adds is the layer on top. It’s one thing for a classic machine-learning model to give you a churn prediction. It’s another to extend that prediction, make it situational and context-aware, and then lay out all the situations in which we need to treat that churn, because churn isn’t treated equally in every scenario. When you tell people you’re going to extend ML models, they ask what you’re even talking about. So you tell the same story a thousand times, you get Claude to help you rewrite it, and you have the conversation once more. Once you see it click in the room, the ideas start flowing, and that’s when you go build something together.

With 15,000 colleagues full of ideas, how do you keep the work from fragmenting into disconnected projects?

Pace: We’re a company of 15,000 colleagues full of ideas, so we put them through a funnel: latitude to build, but in the construct we provide, where we can gate the use cases. I don’t need a thousand flowers to bloom, I need 10 that produce value. We bring people together and say, before you build the thing, go talk to the team that already built it, and you can both use it.

What are you most excited to build next?

Greatrex: One of the toughest challenges is finding new sources of profitable growth. If we can restart growth in our core business—whether residential broadband, wireless and video, or commercial services—that would be huge.

The one I want to crack is the revenue side. My expectation is that 70 to 80% of the value will come through effectiveness, not efficiency. We sell high-margin services, so if we can drive volume and revenue growth, that will dwarf any cost savings. I’m looking for demand generation and sales conversion.

Pace: The moment that proves the investment paid off is the prospect-to-order agentic function we’re building for B2B marketing, where we go full lifecycle against an entire segment. Not with humans at the helm, but with humans auditing the right parts of the flow. We want the next three months to show us what the next three years could look like. Once we prove the pattern, we have a template we can take to any department in the company. I’m over the moon excited about it.

Claude Code

Anthropic's agentic coding tool. Claude Code understands your codebase, edits files, runs commands, and helps you ship faster.

Read more