Case study | Claude Platform

Crunched transforms Excel modeling for investors and advisors with Claude

Industry:
Software
Company size:
Small
Product:
Claude Platform
Location:
North America

>50% time savings

on Excel modeling for finance and consulting workflows by leveraging Claude Opus 4.5 and Sonnet 4.5

10+ hours reduced to 1 hour

For core workflows of a $100M real estate transaction analysis including tenant research, valuation model building, and analysis error validation

Crunched is an AI Excel analyst built for Excel power users, serving management consulting, investment banking, private equity, and investment firms.

With Claude, Crunched:

  • Delivers up to 50% time savings across Excel modeling tasks for investor and advisor workflows, by leveraging Sonnet and Opus 4.5
  • Error-checks models of any size, catching linking mistakes, logical flaws, and finance-specific methodology errors
  • Enables autonomous model building and template linking that delivers up to 10x speed improvements on complex workflows
  • Integrates data from PDFs, images, web sources, third party financial data providers, and customer-specific databases

The problem

Consulting and finance professionals working on high-stakes deals face a persistent challenge: Excel modeling is manual, error-prone, and slow. Private equity associates spend days building financial models from investment memorandums under tight deadlines. Investment banking analysts waste iteration cycles when VPs catch linking errors and logical flaws in first-pass reviews. Consultants building market sizing models or business cases need granular, verifiable assumptions but lack time to gather and structure data from multiple sources.

Philip Borge and Michael Sakowski built Crunched after spending 10,000+ hours in Excel at McKinsey’s private equity practice experiencing these exact problems. For the top 1% of Excel users worldwide, models are either the main deliverable or the backbone of every presentation. These professionals needed speed and accuracy to complete more deals, dive deeper into analysis, and deliver outputs their clients could trust.

“Excel modeling is too slow and too error-prone,” said Borge, CEO and co-founder. “We were solving our own problem, and we knew millions of other finance and consulting professionals faced the same challenges.”

Claude enables high-speed, accurate modeling for power users

Crunched needed an AI foundation that could handle complex Excel models—workbooks with 50+ tabs and thousands of formulas—while maintaining accuracy on finance-specific calculations like DCF and LBO modeling. Before Sonnet 4.5, they built a sophisticated context searching and management system, their core differentiator, that gathers precisely the right information for each task, enabling accurate operations on workbooks of any size.

Sonnet 4.5 dramatically extended what that system could do. The model’s parallel tool calling lets Crunched gather context from multiple workbook locations simultaneously, while its extended context window allows the system to process more information at once, reducing the risk of missing critical dependencies. Low latency enables the real-time iteration speed that power users demand. “Sonnet 4.5 is the best booster of our context searching system—it increased its range by a lot,” said Sakowski.

Crunched builds financial and Excel-specific knowledge on top of Claude’s foundation, augmenting the model with deep domain expertise in Excel modeling best practices, finance methodologies, and consulting frameworks. This includes proprietary logic and a dedicated system for detecting finance-specific errors that generalist Excel AI solutions on the market wouldn’t catch—like logic of net working capital estimations, missing add-backs in cashflow calculations, or mislinked revenue assumptions across tabs. They evaluated multiple LLMs before choosing Claude for its combination of speed, accuracy on quantitative tasks, and reliable performance on complex, multi-step financial modeling workflows.

Crunched brings AI-powered Excel analysis to finance workflows

Backed by First Round Capital, Y Combinator, 20VC and others, Crunched took a different approach to AI implementation. While generalist AI tools are increasingly adding spreadsheet capabilities, Crunched is purpose-built for the top 1% of Excel power users in investment banking, private equity, and consulting—combining Claude’s foundation with proprietary solutions and forward-deployed tailoring to each firm’s specific modeling and data integration needs.

“Driving Excel productivity is not only about building models from scratch” Sakowski explained. “Professionals aren’t asking AI to create another DCF template—they already have those. They need help solving firm-specific pain points one at a time to drive productivity.”

The forward-deployed model means Crunched solves concrete problems. For understanding and error-checking models, Crunched analyzes models of any size, identifying everything from linking mistakes to logical flaws and methodology errors specific to finance. Customers use the error-check as a review layer between analysts and VPs, where Crunched handles the first-pass model review. This saves iteration cycles, reduces embarrassing moments for analysts, and gives VPs higher confidence in the work they receive.

For financial model building and editing, Crunched fills out templates, links into input sheets, in addition to building out valuation models, business cases and analyses from scratch. When a private equity associate receives a counterpart’s model and needs to link a “management scenario” into their own LBO model, Crunched handles it. When a consultant needs a fully-linked market model sizing the total addressable market for online beauty products in Florida, Crunched builds it with granular assumptions, verifiable rationales, and clickable links.

“Anthropic allowed us to be more specific in the workflows we tailor to, delivering higher time savings on tasks like building business case projections across all three financial statements for private companies based on Crunched’s own research and uploaded investment presentations,” Sakowski said.

For data gathering, Crunched pulls information from PDFs, images, web sources, and customer-specific external and internal databases. A private equity associate can upload an information memorandum and build an LBO with granular drivers and assumptions tailored to the specific case, arriving well-prepared for a first meeting. A consultant tasked with reviewing a business model can have Crunched scan all assumptions and assess whether they’re optimistic, realistic, or pessimistic, complete with rationales and verifiable links to sources.

The outcome

Customers report over 50% time savings on Excel modeling tasks with Claude Sonnet 4.5, with some workflows showing dramatic improvements: financial spreads that took 8+ hours now take 1 hour, and company write-ups dropped from 8 hours to 20 minutes. Crunched implemented the Claude integration in less than a day.

For an investment banking team, first-pass model reviews that typically required VP oversight now happen in minutes, reducing iteration cycles and accelerating deal timelines. A management consulting firm uses Crunched to build fully-linked market sizing models in hours instead of days, arriving at client meetings with granular, verifiable assumptions that strengthen recommendations.

For one real estate investor, the impact was immediate and measurable. A deal-specific task combining automated model building and web-based company research dropped from 10 hours to 1 hour—a 10x speed improvement.

Transactions happen under tight deadlines with finite resources. Senior dealmakers constantly identify analyses that would be valuable but remain too expensive given time and capacity constraints—the transaction size often doesn’t justify allocating more associates to a deal.

With Claude Opus 4.5, Crunched enables this economically useful work that was previously cost-prohibitive. The pattern extends across project and deal types. Private equity teams bring full analytical rigor to early-stage deals that previously only received deep analysis at later stages. Investment bankers run additional scenarios that strengthen client recommendations. The ability to economically pursue inherently valuable analyses earlier and more comprehensively resonates with senior dealmakers across finance and consulting.

“We’re fundamentally changing how power users work in Excel,” Borge said, “Automating all grunt work, one pain point at a time, tailoring Crunched to each firms’ specific needs.”

“Anthropic allowed us to be more specific in the workflows we tailor to, delivering higher time savings.”
Michael Sakowski Co-Founder, Crunched