Q&A | Claude Platform

A conversation with Cursor on building coding agents for professional developers

Industry:
Software
Company size:
Large
Product:
Claude Code
Location:
North America

60% of the Fortune 500

builds software with Cursor

15 to 700 people

in two years

Problem Solvers landing page

The most driven founders are problem solvers. Watch their unscripted conversations with the Anthropic engineers.

Read more
"We started working on Cursor at the end of 2022, and the premise was that eventually all of software was going to flow through models." —Michael Truell, Cursor co-founder

Cursor is an AI coding platform used by software engineers at more than 60% of the Fortune 500 to build and ship production software, increasingly by directing coding agents rather than writing every line by hand. Co-founder Michael Truell sat down with Anthropic to talk about the role Claude plays in the product, how the work of building software has changed, and where coding is headed next. The following conversation has been edited for length and clarity.

How do you describe Cursor these days?

Michael Truell, Cursor: For the longest time, building software was about writing in a language that only computers could understand. You write very basic statements: if this then that, loop over this many times, take this piece of data and move it over there. The thing that made it hard is that computers couldn't fill in the gaps. You had to spell out everything exactly for them. What's changed over the past few years is that building software is starting to feel like working with a human colleague. With Cursor, it looks like asking a bunch of helpers to go and build parts of your software. People with no engineering background at all can build their own internal tools, purpose-built for their workflow.

Plenty of people try coding and bounce right off it. What made it stick for you?

Truell: I started coding when I was 12 and rapidly became obsessed with it. That came from the feeling of being able to build without barriers, which I think is one of the special things about programming. In so many other domains, you're limited by the people you know, or the resources you can pull together, or even lab space. But with coding, you just need a computer, and you can build things that you dream up in your mind.

Early on, Cursor ran on other models by default. Sonnet 3.5 was the model that changed that. What did you see in it back then?

Truell: We started working on Cursor at the end of 2022, and the premise was that eventually all of software was going to flow through models. We were a very scrappy team back then, and we were using some other models by default. A couple of folks went and really went deep on evaluating the various models in the market, through offline evals, through internal dogfooding, and then also through A/B tests. They came back surprised. Sonnet 3.5 was this big jump, and so we moved quickly on it. That was the start of a multi-year run of improvements with each model since.

"Over the last 12 months, the models have gotten capable enough to do longer and longer range work, which has been really consequential for us."
Michael Truell Co-founder, Cursor
"Each model release is a moment where new things become possible in the product." —Michael Truell, Cursor co-founder

What is it about the models, specifically, that's mattered most for what Cursor can build?

Truell: Sonnet 3.5, then 3.7, then Sonnet 4 were big step-ups. They improved in intelligence, but also in things like the UX of the model, its personality, and its ability to write clean code. The most important one was the ability to take action and take on whole tasks instead of just answering queries. A lot of that capability now arrives inside the models themselves, so each release is a moment where new things become possible in the product.

Over the last 12 months, the models have gotten capable enough to do longer and longer range work, which has been really consequential for us. Beyond the models themselves, a few of Anthropic's API features have mattered for agentic coding. Prompt caching is incredibly important for models doing longer and longer range work. And having access to fast versions of Anthropic models has been big for making coding agents useful, including one of our earliest features, called Tab, which predicts the next set of things a programmer is going to do across a codebase.

Models aside, what made you decide to build on Anthropic?

Truell: Anthropic’s commitment to principles is well known when it comes to the safety side of things. But it also extends to how you serve customers. From the start, there's been a commitment to really being a platform that folks can build lasting businesses on top of, and that comes from being principled.

What does the newest generation of coding agents look like?

Truell: AI coding has moved through a few eras: the tab era, the assistive editor era, the coding agents era, and now remote agents. One of the important blockers to tackle is giving coding agents their own computer. We've been doing a bunch of recent product work on remote coding agents that can run for long periods of time. The agents can come back to you and show their work with a video of what they've run and tested. That work is enabled by the computer use capabilities coming out of new Claude model releases. We're also seeing folks use coding agents programmatically, not just interactively. They fix issues in an issue tracker automatically, address customer bugs as they come in, upgrade dependencies as they need to be upgraded, and patch security issues as they're found.

Cursor has grown incredibly fast. What does this moment feel like from the inside?

Truell: This is a great time to be working on a company, because a whole new set of companies have been made possible that have different business physics. Two years ago, we were 15 people in a room, and now we're 700 people and serve over 60% of the Fortune 500. It’s not lost on us just how special and unprecedented it is historically.

AI agents
AI agents

Build powerful AI agents that reason through complex problems and execute tasks autonomously with reliable results.

Read more
"Two years ago, we were 15 people in a room, and now we're 700 people and serve over 60% of the Fortune 500."
Michael Truell Co-founder, Cursor
"The biggest trend we're excited about is coding agents that can run for hours or days productively and really work with you." —Michael Truell, Cursor co-founder

Coding has changed faster than almost any other kind of work. Where do you think this goes next?

Truell: Coding has been a bellwether for what's going to happen in a lot of other spaces. The move from asking questions to really taking on action is fertile ground for people who want to build companies in other fields. For us, we want to give folks more autonomy and help them be more empowered. The biggest trend we're excited about is coding agents that can run for hours or days productively and really work with you. We're also excited about companies starting to have software factories internally that are always improving their software on autopilot.

You're helping run a 700-person company now. Do you still build things yourself?

Truell: I do, regularly, each week. One of the fun things about AI coding getting so good is that people can build their own personal tools. I'm kind of an infovore, so I've built utilities that pull from our wikis and team communication systems and keep me in touch with projects as they move. It's amazing how much you can see into what's going on across the company.

Choosing the right Claude model
Choosing the right Claude model

Learn when to use Haiku, Sonnet, or Opus to get better results and stay inside your rate limit. A practical guide to picking the right Claude model.