Case study | Claude Enterprise

Cyera scales agentic AI across 1,500 employees with Claude Enterprise

Industry:
Cybersecurity
Company size:
Large
Partner:
AWS
Location:
North America

88% weekly active usage of Claude

across roughly 1,500 employees

40 tools connected to Claude Cowork

making one agent the front door to company systems

Cyera’s AI Security platform gives organizations the confidence to embrace AI by making data the foundation of security. It discovers and classifies data everywhere it lives, and knows which AI agents and identities can reach it. Internally, Claude is the default way its 1,500 employees work: Claude Code for R&D, Cowork for everyone else.

With Claude, Cyera:

  • Reached 88% weekly active usage of Claude across roughly 1,500 employees
  • Connected 40 tools and seven homegrown MCP servers servers to Claude Cowork
  • Opened self-service data analytics to the whole company over a governed Snowflake semantic layer
  • Cut daily triage of its internal Ask Claude channel from five or six hours to roughly 30 minutes
  • Gave its legal team a Cowork plugin with 20 playbooks that pre-reviews inbound NDAs

The challenge

Everyone wanted what R&D had, but not the terminal

Most of Cyera’s employees could see what agentic AI was doing for the engineering org and didn’t have access themselves. Claude Code had spread across most of R&D, and the engineers driving that adoption began teaching go-to-market leaders to install it. A few took to it; most stalled at the command line.

“I spent a lot of time teaching non-technical folks how to get into the terminal,” said Joe Tustin, Principal Technologist, Applied AI at Cyera. “It was great to see them navigate their computers using the command line and understand where they are from a file directory perspective, but they were uncomfortable to run commands and connect to Snowflake through an API. These were all new things for them.”

Cyera’s own customers show where that leads: employees without an AI tool at work find one anyway, without their security team’s oversight. “Saying no AI is not a strategy,” Tustin added. “You end up with people that use AI on their own, completely outside their company’s network. If you’re worried about shadow AI, you need to give them a sandbox environment to test in.”

Q&A: Cyera on Claude Cowork
Q&A: Cyera on Claude Cowork

Read how Cyera uses Claude Cowork as the front door to 40 tools.

Read more

The solution

One governed agent connected to 40 tools

The team considered building its own wrapper around Claude Code, an app it would maintain and push to laptops, and surveyed the open-source projects appearing around agentic AI. Everything required an engineer at the keyboard: the interfaces made sense to someone who already knew what a cron job was, but at the time there was little else built for business users.

The answer was Claude Cowork. “We knew we wanted a general-purpose agentic tool so that people could solve their own workflows,” Cyera VP of AI Steve Klementowski said, and Cowork put that capability into an approachable interface for the company to use.

“I test as many models as possible,” Tustin said. “I look for how models keep the thread through the task and how it handles arriving at crossroads—does it take the distraction bait or evaluate when to stop? Claude holds context, follows instructions, and has been consistent as my daily driver.”

The Cyera team paired that intuition with concrete measures.

“One thing that doesn’t get talked about enough is model knowledge cutoff dates: the time elapsed between the first day of the models’ training and when the user is interacting with it,” Tustin said. “Claude Opus 5 has the most recent training data of any major model. That matters because when the model already knows about a recent API change or a new library version, you skip the step where you have to explain it. That new information is exactly where models get in trouble and trapped. It prevents delays, wasted time, and tokens.”

Cyera then connected Claude to Slack, Salesforce, Asana, Google Drive, Notion, and dozens of other systems. “We’ve connected 40 tools now to Claude Cowork, and we have built four or five homegrown MCP servers,” he added. “It’s tough to replicate that. You can only create so many central focal points.”

The wiring came with rules. Before rollout, the team ran data-mapping exercises: which systems Claude would connect to, which contained production data, and how Cyera would maintain observability.

To solve questions about access, Cyera relied on what Tustin calls “Cyera on Cyera”: using its own platform to map who could reach which Snowflake tables, then re-scoping permissions where needed. A rollout to 1,500 employees raised the stakes: opening analytics company-wide put Snowflake in front of people who had never queried it. Plus, while Cyera’s research across 2.4 million workers found employees typically access only 4% of the data they’re granted, agents can use whatever their permissions allow. To make the newly governed data usable, the data engineering team built a semantic layer of 40 documented tables by department, paired with a built-in skill on company-specific definitions and conventions.

After a brief pilot to iterate on feedback from cross-departmental leaders, Cyera’s AI team rolled out Cowork to the entire company in just 17 days. A full day of livestreaming showing off the tool’s capabilities, twice weekly office hours, and 20 dedicated sessions for specific departments all helped drive rapid adoption of Cowork. So did close partnership with the data and RevOps teams to make sure the tool would provide actual value to a wide range of employees.

“We had to do a lot of work with the system and business owners for each system we connected to in order to understand what people wanted to use it for, what type of data they needed, and how Claude could access it,” Tustin said. “So that was a huge unlock.”

Cowork
Cowork

Give Claude access to your local files and let it complete tasks autonomously. Agentic capabilities for non-technical knowledge work.

Read more
“I test as many models as possible. Claude Opus 5 has the most recent training data of any major model.”
Joe Tustin, Principal Technologist, Applied AI

The outcome

88% of the company, every week

Weekly active usage of Claude Enterprise across Cyera’s 1,500 employees has reached between 88%, including the newest hires. “We had someone three weeks into the job respond to a 60-page RFP using Claude to give it an initial pass,” Klementowski said. Behind the number, the workflows share a shape: an agent takes the repetitive first pass, a person reviews before anything ships.

Employee questions about Claude flow into an internal Ask Claude channel. A scheduled task checks it about every 30 minutes, reads new messages against Cyera’s knowledge bases and past answers, and drafts replies for the owner’s review, turning five or six hours of daily triage into roughly 30 minutes.

On the marketing side, the team runs more than 1,000 events a year, from CISO dinners to DataSecAI gatherings with hundreds of executives. Ahead of a New York event, the team used Cowork to query Salesforce for every tri-state opportunity and contact, build a 3,500-person list matching the target demographic, and reach out to every salesperson and their manager. Registrations went from 105 to more than 400 overnight. The team’s Asana tickets and requests used to get reviewed in a weekly meeting that ran an hour or more, and bounced back and forth when a Figma file or a URL was missing. Now every member has an Asana agent: gatekeepers catch the missing pieces before a ticket is submitted, and the marketer who runs the review has an agent that polls the rest to keep everything current. “It saved her maybe 12 hours a week, which is insane,” Tustin added.

Sales took the same idea to outreach. BDRs build targeted prospect lists for upcoming events and webinar follow-ups, then draft with a skill built from the top performers: intros that “memorialize the best work from the best BDRs,” reach Gmail in minutes instead of hours. “It’s not only a time-saving thing,” Klementowski noted. “It’s also trying to drive quality improvements.”

The legal team launched a Claude plugin with 20 playbooks on day one. Inbound vendor NDAs get assessed against Cyera’s positions, whether terms overstep or run too weak, with response bullets drafted for a lawyer to review and send.

Individual workflows stack underneath the team ones. Cyera’s privacy and GRC analyst pointed an agent at his own back catalog: whenever he publishes something new, it scans everything he has ever posted in the domain, flags what newer policies have invalidated, and opens tickets assigned to him. A cleanup he’d get to maybe once a month now runs every week.

Klementowski runs one too: a DM triage that reads his Slack messages, checks whether he has replied, researches his calendar, Google Drive, Notion, past call recordings, and Snowflake, and drafts responses he sends with a click, saving up to 30 minutes per run.

The broadest effect runs through Snowflake. “Everyone in the company is doing self-service analytics now,” he added, and the analytics team spends less time producing reports and more time improving the data and context people query against.

The same reallocation shows up company-wide. “People are finding it’s not that it was never part of their job, but they never had time to do that part of their job,” Tustin explained. “Once people get to that point where they’re like, now I’m creating things because I’m having fun, I think people are enjoying it a lot more.”

With access solved, attention turns to what teams do with it. “Learning these tools requires time in them, so we have to invest in enablement.” Klementowski said. “Now we’re focusing on the most strategic projects that we can take on, and how we can help level up our teams.”

“Saying no AI is not a strategy. You end up with people that use AI on their own, completely outside their company’s network.”
Joe Tustin, Principal Technologist, Applied AI