Case study | Claude Platform

Decagon delivers white-glove customer service at scale with Claude

Industry:
Software
Company size:
Small
Product:
Claude Platform
Location:
North America

70% reduction

in over-inferencing rates

98% positive

developer feedback on AI comments

Decagon, a software platform that powers customer support, uses Claude to create AI agents that deliver hyper-personalized, 24/7 customer service. By integrating with existing ticketing systems and customer databases, Decagon allows enterprises across diverse industries to provide white-glove support at scale, handling simple inquiries to complex processes that previously required human agents.

With Claude, Decagon:

  • Reduced over-inferencing rates by 70%
  • Powers support for both B2B and B2C companies across multiple industries - from consumer platforms like Eventbrite to business software like Rippling
  • Sees higher customer satisfaction due to Claude’s ability to follow complex instructions and policies exactly
  • Decreased their own customer support volume, freeing up times and resources for growing their business

Delivering AI-powered support that doesn’t feel like AI

Decagon addresses a critical challenge for enterprises: providing affordable, high-quality, personalized customer support. Traditional automated systems frustrate customers with irrelevant help articles or generic responses. As Ashwin Sreenivas, CTO and co-founder of Decagon, explains, “Most automated solutions either point you to a generic help article or give you a list of steps to follow. Even recent AI-powered tools feel impersonal and put the burden on the customer to do all the work. We saw an opportunity to create something that truly acts like a skilled support agent - understanding your specific situation and taking care of everything for you.”

Proven excellence in navigating business logic and enterprise security

After evaluating various AI models, Decagon selected Claude for its ability to digest and act on complex instructions and for its enterprise-grade security. “Claude is uniquely skilled at understanding and following intricate, multi-step processes with high accuracy,” says Sreenivas. “It can navigate the nuanced business logic of each company’s support processes, while catching potential errors before they happen.”

Flexible, reliable AI that customers use a million different ways

Thanks to Claude, Decagon’s customers are deploying AI agents that adhere to their policies and practices with remarkable accuracy, representing their brand voice with high fidelity in every interaction. Substack, a self-publishing platform, uses agents to assist writers with platform-specific questions, troubleshoot publishing issues, and explain monetization options. Rippling, a back-office platform for small businesses, replaced their automated decision-tree logic with a Claude-powered agent to guide clients through complex HR and payroll processes while ensuring compliance with local regulations.

With Claude, end-users resolve issues without human intervention in most cases. Sreenivas explains, “It’s not just about answering questions - our AI agents actually complete tasks for customers. Rather than giving instructions for a refund, the agent checks your eligibility, processes the refund through the payment system, and handles all the steps a human agent would have done. From the customer’s perspective, it’s as good as talking to a skilled support representative.”

The future of personalized support across the customer journey

Decagon sees AI-powered support as the start of a broader revolution in customer experience. Sreenivas says, “We’re in the business of understanding how organizations want to interface with their customers. Once we understand that core DNA, we can help scale it across every touchpoint.” Beyond basic support, Decagon envisions AI agents that proactively guide customers to success, educate prospects, seamlessly handle sales qualification, and accelerate onboarding. By automating routine interactions, these AI solutions enable employees to focus on building relationships and growing the business.

Looking ahead, Sreenivas envisions a future of universal personalized service, saying “For consumers, the impact will be transformative. Everyone will have access to hyper-personalized, on-demand support - even at 2AM on Christmas morning. For businesses, it’s a game-changer because they can finally give all customers a white-glove experience without breaking the bank. And for support agents, it’s a positive shift. They can move away from repetitive questions and focus on what humans excel at - building relationships and solving complex problems that require empathy and nuanced understanding.”

With Claude’s help, Decagon is working to make this vision a reality for businesses of all sizes across diverse industries. By combining Claude’s advanced capabilities with their deep understanding of customer interactions, they’re not just improving support - they’re transforming how businesses and customers connect, one conversation at a time.