Case study | Claude

Deepgram ships 4–10x more durable code with Claude

Industry:
Software
Company size:
Startup
Location:
North America

4–10x durable code output

from regular and power Claude users vs. non-users in an internal cohort study

Minutes to triage customer incidents

compared to multi-day back-and-forths, with agents that verify their own diagnoses

Deepgram builds the speech models that let software hear and talk: real-time speech-to-text, text-to-speech, and a Voice Agent API with Claude built in. It also rebuilt its own engineering on Claude, end to end.

With Claude, Deepgram:

  • Produces 4–10x more durable code output among regular and power Claude users than non-users, per an internal cohort analysis
  • Cut customer incident triage from multi-day back-and-forth to minutes
  • Runs roughly 95% Claude-written code on its most productive engineering team
  • Documented 3–5x gains on team projects, with individuals reporting more than 2x on routine work
  • Migrated the entire company to Claude Enterprise with SSO, centrally managed compliance, and organization-scoped MCP allowlists
  • Replaced roughly 80% of its legacy research stack with a new agent-native environment

The challenge

A product surface outgrowing human-speed workflows

Deepgram’s engineering surface is enormous: inference, APIs, SDKs, billing, integrations, infrastructure, and apps. Traditional workflows couldn’t cover it fast enough. “Our competitors and startups we haven’t even heard of yet are building AI-native now, and the cost of code generation is approaching zero,” said Kris Efland, Deepgram’s VP of Engineering. “If we don’t ship it, someone else does, and customers follow whoever ships.”

Incident triage showed the cost most plainly. When a customer reported a spike in text-to-speech errors, a Deepgram engineer pulled logs and metrics by hand, pieced them together, and wrote a response, often over a multi-day back-and-forth. The data lived in five places, and the engineer fielding the report wasn’t always the one who owned the affected service.

Claude adoption, meanwhile, was outrunning any official plan: engineers moved from personal API keys to out-of-pocket Claude Max subscriptions. “If your best people are paying out of pocket to get around your limits, you’ve already lost more than the license would’ve cost,” Efland said.

Claude for Statrtups
Claude for Statrtups

Join the founders building on Claude. Access community and resources to accelerate your growth.

Read more

The solution

A bake-off, a cohort study, and a hard cutover to Enterprise

The conclusion was to rebuild as an agentic company or get out-shipped, an effort Deepgram calls DG2. The rebuild started with data: a real-world bake-off of Claude Code against other coding agents. What mattered most was raw model quality on Deepgram’s Rust, Python, and infrastructure-as-code codebases, fit with existing internal tools, ability to verify its own work, and zero-friction access for every engineer. “The model is just better, full stop,” said one of Deepgram’s power users after Claude Opus 4.6 arrived. “Everything else is moot.”

An internal analysis grouped developers by Claude usage and tracked how often code was later replaced; code that stayed in the codebase counted as durable. Regular and power Claude users produced durable code at roughly 4–10x the rate of non-users, while the heaviest use drove about 9x higher churn. So Deepgram set test-coverage standards for Claude-generated code higher, not lower.

Formalizing engineer access meant a hard cutover to Claude Enterprise in mid-2026. Deepgram handles customer data under HIPAA, SOC 2, GDPR, PCI-DSS, and CCPA, so it requires Enterprise licenses where training is off by default and not changeable by users. Retention, tool permissions, and MCP allowlists are centrally managed; new-hire accounts are auto-issued before day one.

The commitment outlasts any single release. “Claude is the only frontier model where the surrounding system is good enough that we’ve reshaped our own infrastructure around it,” Efland said. Deepgram open-sourced a terminal API so agents could drive terminal I/O directly, changing its tooling to suit the agent rather than the reverse. Code review runs through Claude on rubrics that encode where each project sits in its lifecycle, with explicit instruction not to block on nits while staying alert to security issues. Claude also runs in Slack for ambient briefings and standup recall. “The differentiator is the ecosystem with Claude Code, Cowork, MCP, skills, and subagents,” Efland said. “These create so much more than value any single model’s ceiling. That’s a depth of integration we haven’t reached with any other provider.”

Solve a problem once, ship it as a skill

The default engineering loop runs through Claude Code: start in plan mode, iterate until it’s right, then let Claude execute and verify. Claude Code connects over the Model Context Protocol (MCP) to the systems engineers already live in, from Slack and Asana to GitHub and Grafana, and drives daily CLI work. All of it runs on a CLAUDE.md file and a few slash commands. “A tight setup beats elaborate configs all day long,” Efland explained.

When a solution is reusable, it becomes a SKILL.md in the shared deepgram/agents repository for the whole company to use and improve. Non-coding work runs the same way: Slack messages become Asana tickets or incident investigations.

Underneath, Opus, better at tool use, handles heavy coding and reasoning, and Haiku covers high-volume automation. Claude shows up on the product side too: the Voice Agent API pairs Deepgram’s own Nova, Flux, and Aura voice model with Sonnet on the Advanced tier and Haiku on Standard as its reasoning step, with end-to-end latency under about 700ms.

Multi-agent support for customers

One engineer, Jake, built Deephive, an in-house multi-agent support system, using Claude Code. A central Opus-class agent reads a problem and spawns parallel, read-only Sonnet-class workers that pull context from Slack, DevRev, Notion, GitHub, and Asana, then synthesize a diagnosis and draft internal handoffs and customer replies. Anything sent or changed needs human approval. Deepgram supports its top accounts this way, Anthropic among them, moving from root cause to pull request in hours and to GPU-spec recommendations in minutes.

The clearest moment was a sustained text-to-speech degradation a customer reported. A Deepgram engineer pointed the incident-response skill, Claude Code with Loki and Prometheus access, at the problem. It came back with the correct diagnosis, a low-baseline server-side stream error, not an outage, and the exact client-side fix, reconnect-on-1011, correcting the engineer’s earlier guess. The reply went out signed “Sent using Claude.”

“Getting ‘water through pipes’ is easy now,” Efland said. “Getting all the bugs out still requires reading the code.” Every production change carries human sign-off; every deliverable has one responsible human.

Claude Code

Anthropic's agentic coding tool. Claude Code understands your codebase, edits files, runs commands, and helps you ship faster.

Read more
“Claude is the only frontier model where the surrounding system is good enough that we’ve reshaped our own infrastructure around it.”
Kris Efland VP of Engineering, Deepgram

The outcome

Shifting from writing to validating code

With Claude built into daily engineering, regular and power Claude users now produce 4–10x the durable code of non-users, and incident triage that once ran multi-day returns verified root causes in minutes.

Deepgram’s restaurant and drive-thru team, its most productive group, runs roughly 95% Claude-written code; one new hire shipped 40+ substantial pull requests in six weeks. Company-wide, new hires onboard in hours and days, not weeks. The research team replaced roughly 80% of its legacy stack with an agent-native environment; porting models to new hardware is now routine. Non-engineers stand up tools too, from ops reconciliations to MVP apps in days, and recruiting uses Claude Code for its applicant surge. Together, these workflows run on the same skills and MCP infrastructure, expanding Deepgram’s capacity to build and support its voice AI products across engineering, research, and customer support.

Cheap code generation moved the constraint to validation, so Deepgram writes more tests, not fewer, and engineering shifts from writing code to defining behavior and reviewing results. “The future is agents driving not just code authoring but infrastructure, deployment, testing, and support triage,” Efland said, “with humans in the loop to defend product integrity as non-negotiable.”

“The differentiator is the ecosystem with Claude Code, Cowork, MCP, skills, and subagents.”
Kris Efland VP of Engineering, Deepgram