Case study | Claude Code

Inside Delight.ai’s AI/ML team: Building internal tools with Claude Code

Industry:
Software
Company size:
Startup
Product:
Claude Code
Partner:
AWS
Location:
North America

1 week → 1–2 days

Time to fix and redeploy a production AI agent issue

Every customer deployment regression-tested

through Claude Code-built internal tooling

Claude on Amazon Bedrock
Claude on Amazon Bedrock

Build innovative AI applications with safer systems from Anthropic, supported by secure infrastructure from AWS.

Delight.ai builds AI agents for customer support on top of Sendbird’s messaging, voice, and video infrastructure, which handles 7 billion monthly conversations for enterprise companies. With Claude as its primary model, its AI concierge resolves complex, high-stakes interactions across retail, travel, B2B SaaS, and marketplaces that previously needed human escalation.

We sat down with Clara Park, a software engineer on Sendbird’s AI/ML team. Using Claude Code, she builds the internal tooling that gets every customer’s agent ready for production.

Anthropic: For people who aren’t familiar with Delight AI, what does the product do, and where does Claude Code fit into your team’s work?

Clara Park, Sendbird: We deploy AI agents for companies like Mixpanel and on-demand services across retail and travel, handling high-volume conversations around subscription changes, order support, and the kinds of edge cases that used to get escalated to a human. Claude is one of the primary models powering those agents. On the AI/ML team, Claude Code is also what we use to build the internal tooling that gets every Delight AI deployment ready for production. We’ve essentially built our whole debugging and regression testing workflow on Claude Code. It lets us test agents at scale and catch issues before they reach customers, which we couldn’t really do before.

After Claude Code, the time to fix a production AI agent issue dropped from about a week to one or two days. Walk us through what changed.

Park: AI agent conversations are never perfect, and errors like wrong pricing or incorrect legal language would demand an immediate fix. After an agent goes into production, it used to take us about a week to fix issues, test, and deploy. Now it takes just one or two days max. The week was mostly manual work. Every AI engineer had their own Python notebook for generating test conversations and labeling them, which was inefficient. After we integrated everything into one tool all the engineers use, the time dropped. If we see a conversation in production with issues now, we can fix it directly.

Since adopting Claude Code in November, our weekly pull request creation and PR merge counts have roughly doubled. In early November, we had around 700 PRs created and 600 merged per week; by May, we were closer to 1.6K PRs created and 1.3K merged per week. This also aligns with our Claude Code token usage growth.

“Since adopting Claude Code in November, our weekly pull request creation and PR merge counts have roughly doubled.”
Clara Park Software engineer, Delight.ai

How has Delight.ai’s approach to AI evolved to get to where you are now?

Park: Early on, our agents were plain RAG chatbots. Then the industry moved into a deflection era, where the goal was keeping tickets away from human agents, with AI resolving the simple ones. As models got better at tool calling, longer context, and reasoning through multi-step problems, our agents evolved to covering the full lifecycle of a request. For example, a customer comes in to change their plan, realizes they were overcharged last month, and wants to update their payment method. The agent handles all three in one conversation.

Anthropic: You’re running a multi-model architecture. How do you decide which model handles what?

Park: Different tasks have different criteria. During support conversations, we run safeguards against prompt injection, like someone falsely claiming a paid membership is free, for example. After the conversation ends, we run a separate analytics pass: classifying topics, analyzing sentiment, and checking for hallucinations.

The tradeoffs shift depending on the task. Summary generation needs to be fast. Hallucination detection can afford to be slower, but accuracy matters more there. We maintain an internal test set built from real examples of the behaviors we care about: hallucinations, out-of-scope handling, and intent classification edge cases. Whichever model performs best on a given task is what we use.

You’ve built a system that clusters issues from production conversations and surfaces AI suggestions to customers about what to fix. Why Claude Opus for that work?

Park: Analyzing production conversations is genuinely complex work. As an engineering team, we cluster issues by topic across thousands of conversations, then generate suggested fixes. Not one-off patches, but general improvements the customer can act on. That output goes directly to the customer, so it has to be right. We tested lower-cost models first. They produced repetitive labels and kept surfacing minor issues while missing the critical ones. For a multi-step pipeline like that (cluster, synthesize, recommend) where the result is what the customer sees and acts on, we needed a model that could hold the whole thing together. That’s why we use Opus 4.8.

Walk us through the internal tooling your team has built with Claude Code.

Park: The first is a conversation debugger. When an agent has a problem in production, the tool fetches the conversation log, surfaces the system prompt, and shows us expected versus actual behavior side by side. We run that analysis through Opus to pinpoint where to fix it. The second is our regression testing tool. You give it a user persona and a scenario to test, and it automatically generates conversations and runs them at scale. We use it to validate every customer’s agent before it goes into production. After that, the customer’s own QA team runs through it and gives us the go-ahead to ship.

Beyond the tools, how has Claude Code changed your day-to-day as an engineer?

Park: Volume, mostly. Before, I could get through one or two tickets a day. Now I can hand something off to Claude Code, step away, and come back when it’s done. It’s also changed how I approach architectural decisions. I used to take those straight to my manager or a senior engineer. Now I work through them with Claude Code first and come to the conversation with options already on the table. That’s been genuinely useful.

Claude Code

Anthropic's agentic coding tool. Claude Code understands your codebase, edits files, runs commands, and helps you ship faster.

Read more
“We’ve essentially built our whole debugging and regression testing workflow on Claude Code. It lets us test agents at scale and catch issues before they reach customers, which we couldn’t really do before.”
Clara Park Software engineer, Delight.ai

What does Delight’s infrastructure look like behind the scenes?

Park: We run Claude on Amazon Bedrock and the direct Anthropic API as peer routes. An internal proxy picks between them per request based on real-time latency, error rates, and capacity. Whichever path is responding faster and cleaner gets the request. Rate limit errors are critical for us: customers buy an AI agent specifically because they want 24/7 support, so any gap there is a product failure.

Bedrock is valuable because it gives us additional enterprise-ready infrastructure, regional flexibility, compliance alignment for some customers, and another capacity path for reliability.

Running both paths improves reliability in two ways. It gives us provider-level redundancy, so a slowdown or throttling event on one route doesn’t automatically reach the customer. And it gives us more regional and infrastructure flexibility than running on a single path. On the integration side, once a model is set up, adding a new version is straightforward. We update the model name, set parameters for new features like extended thinking, and we’re running.

Has the Claude Platform shipped any capabilities recently that impressed you?

Park: The advisor tool in Claude launched last month. A faster, cheaper model handles the work from start to finish. When it hits something too complex to figure out on its own, it pauses, consults Opus, gets a plan or a correction, and keeps going. Opus only steps in at the hard moments, not for every response.

That was exactly what we were trying to build ourselves. For lighter tasks, you don’t need Opus on every turn. But for genuinely complex queries, you need that reasoning power, and we wanted a system that could tell the difference automatically. It solves the exact problem we were going after.

What’s next? Where is the team taking this?

Park: The biggest is what we call Zero-Touch Improvement, which is really AI improving AI: the agent learns continuously, customers can see what’s going wrong and why, and fixes happen without a human in the loop. Today they have to come to us to diagnose and deploy a fix. We want them to own that themselves.

Voice is the other push, where latency isn’t just a metric, it’s the product. A small delay breaks the feeling of a real conversation.

Finally, there’s memory. Most agents in the market still start every conversation from zero. When a customer comes back, the agent should already know their history and what’s been resolved. That’s the shift from a support interaction to a relationship with the brand.

Claude Code on the web

Delegate coding tasks directly from your browser. Kick off multiple sessions in parallel across repositories, with real-time progress tracking.

Read more