Case study | Claude Platform

How Delivery Hero’s agent merges 100+ pull requests a day with Claude

Industry:
Software
Company size:
Large
Partner:
Google
Location:
EMEA

>100 merged pull requests per day

From Herogen, Delivery Hero’s autonomous software delivery agent

85% success rate

Most tasks completed with zero to one developer interactions

Delivery Hero operates in about 65 countries, connecting customers with restaurants, grocery stores, and shops through local brands. The company’s tech teams are spread across dozens of these regional operations, many of which were independent startups before being acquired, each with its own cloud providers, programming languages, and engineering culture. When Delivery Hero centralized its developer platform, it needed a way to give thousands of engineers access to the best AI models without months of procurement delays. Google Cloud provided that path, and Claude quickly became the model of choice.

With Claude, Delivery Hero achieved:

  • >100 merged pull requests per day from Herogen, Delivery Hero’s autonomous software delivery agent, about 9% of all PRs
  • 85% success rate on assigned tickets, with most requiring zero to one developer interactions
  • 18x the original quarterly goal for merged pull requests in Q1 2026
  • Cross-repository changes across hundreds of codebases, previously a multi-day effort, completed in minutes
  • 95% Claude model usage across central engineering teams
  • A 9-to-2 preference for Claude over the next closest option in a survey of the company’s CTO group

The challenge

Centralizing engineering across a global network of teams

Since its founding in 2011, Delivery Hero has brought local delivery leaders into a global group of brands that now processes over 11 million orders daily. For years, each of these local brands ran with near-total autonomy over technical decisions. That approach worked during hypergrowth, but as the company began centralizing around 2021, it created a problem: every team had different build systems, different infrastructure setups, and deeply held preferences about all of it. Some teams still had traditional structures with strict distinctions between developers, testers, and system administrators. Others had adopted cross-functional teams that owned, tested, and operated everything they built.

“There’s always a certain history and attachment to whatever engineers have at the moment,” said Rodrigue Schäfer, Vice President of Platform at Delivery Hero. “Convincing everybody that a global developer platform might be a good idea took around a year and a half.”

The challenge extended to AI tooling. Starting in mid-2024, Delivery Hero entered an experimentation phase, allowing different teams to pilot different solutions. The results were promising across the board, but the decentralized approach made it hard to measure success consistently or push for adoption at scale. Many engineers within the platform organization remained skeptical about the competitive edge of agentic engineering until late 2025, when a new generation of models changed what was possible.

Claude on Google Cloud
Claude on Google Cloud

Build advanced AI agents with Claude on Google Cloud.

Read more

The solution

Selecting Claude on Google Cloud

Delivery Hero centralized its approach using Google Cloud, which hosts Claude and other AI models as a managed service. The company needed a way to give engineers across the entire organization access to the same models without locking them into a single tool, and without months of procurement delays for each new integration. “The tooling itself wasn’t the main driver of the success of agentic engineering,” Schäfer said. “The main driver was the new models that were substantially better in terms of quality.”

Google Cloud solved the access problem. By placing a proxy called LiteLLM in front of the platform, Delivery Hero could route engineers to the best available models regardless of which coding tools they preferred. “Google Cloud allowed us to set up a proxy and give our engineers choice by offering all Google Cloud models, hooked up with whatever tools they use,” Schäfer said. “This combination lets us move forward with the newest models. Otherwise, we might need to wait several months.”

Once the infrastructure was in place, the preference became clear. A survey of Delivery Hero’s CTO group showed nine votes for the Claude setup versus two for the next closest alternative. Usage data confirmed the pattern: across the company’s central engineering teams, Claude models account for roughly 95% of all LiteLLM requests.

Claude Code
Claude Code

Anthropic's agentic coding tool. Claude Code understands your codebase, edits files, runs commands, and helps you ship faster.

Read more
“Google Cloud allowed us to set up a proxy and give our engineers choice by offering all Google Cloud models, hooked up with whatever tools they use.”
Rodrigue SchäferVice President of Platform, Delivery Hero

The outcome

Herogen: an autonomous agent for software delivery

The biggest product to emerge from this infrastructure is Herogen, an autonomous software delivery agent built on Claude Opus 4.5 as its primary coding model. The origin was scrappy, reflecting Delivery Hero’s approach to intrapreneurship. “We had a strong belief in this product and the technology,” Schäfer said. “We pulled in a principal engineer and two staff engineers and put them on this as a virtual team, self-funded within my organization.”

Herogen picks up tasks assigned through Jira, writes the code, runs and iterates on tests, then submits the result as a pull request, a proposed code change for review. A “council of agents” that includes both Claude and Gemini reviews the code from different perspectives before a human does a final check. Using multiple models for review is intentional: it reduces the chance that blind spots in any single model’s training data slip through.

The team shipped an MVP with a single merged pull request in Q4 2025. From there, the trajectory was steep. “Our goal for Q1 was 100 merged pull requests,” Schäfer said. “We met that before we went GA in February. Then we set 500, met that, doubled to 1,000, met that. We ended the quarter at 18 times the original goal.”

Herogen now processes more than 100 merged pull requests per day, a volume that Schäfer noted is what a typical engineer produces in an entire year. Only about 15% of the company’s engineers are using it so far. The agent is particularly effective at tasks that span large numbers of code repositories: infrastructure configuration updates and refactoring work that would otherwise require an engineer to open each repo individually. Schäfer’s team has seen pull requests that refactored over 50 files in a single repository.

“Agentic engineering replaces rigid programming syntax with the fluidity of natural language,” Schäfer explained. “By embedding this technology into the heart of our software delivery via Herogen, we have moved the primary interface to the change request itself. This allows our engineers to lead with intent rather than code, liberating them to focus on high-level innovation and complex problem-solving. It’s about achieving quality as high as possible and going toward zero interactions with developers.”

Claude Code fills a different role alongside Herogen. Where Herogen is designed for autonomous task completion on existing code, Claude Code supports engineers in more exploratory work: building new projects from scratch, experimenting with design approaches, and features that benefit from back-and-forth between the developer and the model. Schäfer described the relationship as one of “symbiosis between the engineer and the agent.” One team used Claude Code to overhaul a design system across 100 UI components, a task that would have taken an engineer at least a week. Claude Code finished it in minutes.

Looking ahead

Schäfer is set to expand Delivery Hero’s Herogen team and raise its year-end ambitions significantly. The roadmap includes coordinating changes across multiple connected services, Slack integration for human handoffs, and the ability for engineers to call Herogen into existing pull requests. Beyond Herogen, Schäfer is building a dedicated team that will provide a Claude-based tool stack tailored to Delivery Hero’s internal infrastructure, with built-in context for connecting to the company’s payment APIs, order APIs, and proprietary infrastructure definitions. The goal is to deploy Claude to approximately 50% of its over 4,000 engineers.

Schäfer is also candid about what comes next. As agentic engineering accelerates the development phase, the constraint shifts downstream. “If you churn out five times more changes to your production environment, you will have five times more incidents if the change failure rate remains at the same level,” he noted. The team is investing in agent-driven operations and safer rollouts alongside expanding what Herogen can build.

“Every fifth pull request that’s merged, we want that to be done by Herogen in 2026,” Schäfer said. “It’s a very ambitious target, but we’re betting on the improvement in LLMs, especially in Claude, to help us with that.”

“This allows our engineers to lead with intent rather than code, liberating them to focus on high-level innovation and complex problem-solving.”
Rodrigue SchäferVice President of Platform, Delivery Hero