Case study | Claude Platform

Descript brings creative taste to agentic video editing with Claude

Industry:
Software
Company size:
Small
Product:
Claude Platform
Location:
North America

13–23% higher intent adherence than leading competitors

Claude Opus 4.6 outperformed other frontier models on Descript’s evaluation criteria for translating creative intent

Two thirds of users select a Claude model in Descript’s agent

Descript also ships Claude Sonnet as the default model for its agent

Descript makes video editing work like editing a document: users change the text, and the video updates to match. Last year, the team launched Underlord, an AI agent powered by Claude, that automates complex edits users would otherwise do manually. In January 2026, Descript shipped major updates to Underlord, with Claude Sonnet 4.5 as the default model for self-serve, and Opus 4.6 for enterprise customers.

With Claude, Descript achieved:

  • 13–23% higher intent adherence for Claude Opus 4.6 over leading frontier models in internal evaluations, measured across 100+ real-world test cases
  • Two-thirds of models manually selected in the model picker are Claude models
  • 9% higher export rate for agent users compared to non-agent users, with nearly 50% more edits made per export demonstrating a deeper creative process
  • 46% higher free-to-paid conversion among users who engaged with Underlord compared to otherwise active free users who did not
  • 30%+ of all Descript projects now using its agent Underlord at some point in the project lifecycle
  • Integration of new Claude models in as little as half a day
  • Opus 4.6 outperformed other frontier models on Descript’s “Do What I Asked” evaluation criteria, which measures how well the model translates a user’s creative intent into concrete editing actions.

The challenge

From workflows to an open-world agent

Descript’s AI journey didn’t start with agents. The team initially built structured AI workflows: features like “Edit for clarity” or “Create clips” that ran through predetermined orchestration steps, using an LLM as an API call within a fixed pipeline. Descript first integrated Claude in mid-2024 for these workflows, where it excelled at understanding the flow of content and creating compelling clips from longer videos.

These workflows worked for their specific use cases but broke down at the edges. The old system had hard-coded pipelines for specific tasks: “Edit for clarity” would chunk a script, send it to an LLM, and batch-apply cuts. But if a user wanted something slightly different, like targeting only a few paragraphs for edits, or putting edits in a new composition instead of changing the original, the rigid orchestration couldn’t accommodate it. “Sometimes users would want something that was a little bit different, and even with an open prompt box, it just wasn’t going to work,” said Rachel Bloch Mellon, Head of AI Engineering.

Claude Platform
Claude Platform

Use the Claude API to create new user experiences, products, and ways to work with the most advanced AI models on the market.

Read more

The solution

Selecting Claude for creative intent

Building Underlord as a fully agentic system meant the underlying model needed to reason about creative intent, coordinate dozens of tools, and make judgment calls about narrative flow.

Descript evaluated frontier models using an internal framework built around three dimensions: “Don’t break things,” “Do what I asked,” and “Do it well.” The team ran more than 100 test cases drawn from real user queries, weighted toward nuanced and difficult edits. Each test is scored by an LLM-as-judge that the team has calibrated against human reviewers. Opus 4.6 outperformed other leading frontier models by 13–23% on intent adherence, with corresponding advantages on quality.

That first dimension—whether it preserves the integrity of the user’s project—mattered most. Users are far more tolerant of Underlord not quite nailing their creative preferences than of it overstepping, the team shared. “The degree of anger you see when people say ‘it did too much’ is much greater than when it didn’t quite get the taste right,” said Aleks Mistratov, Head of AI Product.

A lot of video editing comes down to taste. “We’ve found that Claude models do a better job converting very vague and high-level descriptions of taste into concrete edits that are holistically aligned with the user’s intent,” said Mistratov. “This produces more polished final videos with less required direction from the user.”

Introducing Claude Opus 4.6
Introducing Claude Opus 4.6

We’re upgrading our smartest model. The new Claude Opus 4.6 improves on its predecessor’s coding skills. It plans more carefully, sustains agentic tasks for longer, and features a 1M token context window.

The outcome

How Underlord with Claude changes the editing process

Descript offers all three Claude model tiers through Underlord’s model picker: Sonnet models as the default for most users, Opus for enterprise customers who prioritize quality, and Haiku for fast, iterative sessions. More than two thirds of Underlord users default to or select a Claude model.

The advantages show up most clearly on tasks that require creative reasoning. A user uploads a hypnotherapy recording and asks Underlord to recommend where to lengthen or shorten pauses for therapeutic effect. A podcast host provides a detailed list of audio refinements: adjusting music transitions, balancing levels between speakers, adding chapter markers. “Opus outperforms the other leading models on those sorts of things,” said Mistratov.

The collaborative workflows are where Underlord really comes alive. A user might ask: ‘Can you highlight parts of the script where an infographic might help me deliver my point?’ Then they review the suggestions and push back where they disagree. “Those types of collaborative workflows were impossible with one-shotting and workflows, and are far more possible now with the agent,” Mistratov said.

Descript’s philosophy is that Underlord should be a “co-editor to assist in creation, rather than a tool that can one-shot to a final result.” That keeps users in the director’s chair while Underlord handles the tedious work. “There is so much more of a positive reception of cutting out the drudgery, but keeping the user and the creator in control,” Mistratov said.

The numbers tell a similar story. Agent users export at an 8.6% higher rate than non-agent users and make nearly 50% more edits per export, suggesting Underlord isn’t replacing the creative process but deepening it. Over 30% of Descript projects now involve agentic editing at some point in the project lifecycle.

Looking to the future

Descript’s thesis was that building a generalized agent with broad context and low-level tools would let them ride improvements in frontier model intelligence. That bet has paid off: when Descript upgraded from Opus 4.5 to 4.6, quality metrics improved across the board on offline evals—with no changes to the agent harness. Opus 4.6 was also their fastest model integration yet: half a day from release to understanding the model’s strengths and weaknesses. The team is now focused on multi-turn success metrics, moving beyond single-query evaluations to understanding how well the agent performs across entire collaborative editing sessions.

For the Descript team, the most meaningful impact isn’t efficiency gains for power users. It’s expanding who can make videos in the first place.

“Underlord might make a pro user who produces five videos a week much more efficient,” Mellon said. “But it’s an even bigger unlock for the teacher who wants to make engaging content for their students but doesn’t have the time to learn complex NLE software, or the time-constrained small business owner who wants to elevate their brand messaging.”

“It’s an unlock for the teacher who wants to make engaging content for their students but doesn’t have the time, or the time-constrained small business owner who wants to elevate their brand messaging.”
Rachel Bloch Mellon Head of AI Engineering, Descript