Case study | Claude Code

Doctolib accelerates developer productivity with Claude Code

Industry:
Healthcare
Company size:
Large
Product:
Claude Code
Location:
Europe

47% more pull requests per engineer

handled on average between January and September 2026

25% shorter change lead time

across Doctolib engineering over the same period

Since 2013, Doctolib has been transforming healthcare across Europe, serving 580,000 health professionals and 90 million patients. The platform provides practitioners with an operating system that organizes their workflows through electronic health records, diagnostic support, prescription management, and AI-powered clinical solutions. Patient management tools handle scheduling, teleconsultation, and practice operations. For patients, Doctolib simplifies access to care with secure, proactive health management.

With Claude, Doctolib:

  • Raised the average number of pull requests each engineer handles by 47% between January and September 2026
  • Cut change lead time by 25% over the same period
  • Has about 90% of its roughly 900 tech and product staff using Claude every day
  • Runs its own remote coding agents, built on Claude Code and powered by Claude Opus 5.5, which now open 10% of all pull requests
  • Found in A/B tests that Opus 5.5 produced better results at 2.5 times lower cost per pull request than its previous default model
  • Roughly halved the share of engineers’ time spent writing code over about a year, by internal estimates, shifting that time toward review and specifications
  • Lets product managers and designers ship changes by describing what they want, with the agents handling the code
  • Keeps technical documentation current automatically with every code change

The challenge

Keeping review up with the pace of code

Doctolib first brought in Claude Code to take repeatable work off engineers’ plates. Documentation, tests, pull request reviews, and technical debt kept pulling developers away from the problems that matter most on a healthcare platform. “Engineers were spending valuable time on repeatable tasks instead of solving complex healthcare challenges,” said Jean-Claude Kuo, Staff Product Manager at Doctolib.

That rollout worked, and it moved the bottleneck. Once writing code got faster, the hard part became everything around it: reviewing each change with the care healthcare software demands, checking it for privacy and security risk, and confirming it behaves once it ships. Those checks protect 580,000 health professionals and their patients, so cutting corners was never an option. Running every check on every change by hand was not realistic either. “Our goal is to implement comprehensive checks that humans cannot consistently perform due to time constraints,” said Nicolas Klarman, Staff Engineer at Doctolib.

The solution

Opus 5.5 for the work where quality is not negotiable

The foundation was already in place. After a pilot with 30 engineers, Doctolib rolled Claude Code out to its whole development team, and engineers self-onboard in under five minutes from VS Code, JetBrains, or the command line. The platform team maintains a shared repository of prompts, custom commands, and subagents that every engineer pulls at setup. Today, about 90% of Doctolib’s roughly 900 tech and product staff use Claude every day, and Claude Code remains the most-used AI tool in Doctolib engineering.

The team revisits its default configuration as new models arrive. “The Opus plan mode currently brings the best setup possible between quality of results and cost optimization,” Klarman noted.

The bigger decision concerned Doctolib’s remote coding agents, which handle pull request reviews, risk analysis, security checks, post-merge checks, and implementation. “For these tasks, the quality of the final result is not negotiable,” Kuo said. “We want to push adoption of the remote agents as the new default for delivery.”

To pick the model behind them, the team ran A/B tests across a set of real tasks. Opus 5.5 produced clearly better results than Sonnet 5.0, the agents’ previous default, at 2.5 times lower cost per pull request. Doctolib made Opus 5.5 the default for its remote agents and now favors it for high-impact tasks.

Agents that carry a ticket from first change to production check

Doctolib’s own remote agents run on Claude Code in headless mode through GitHub Actions, and they work as a connected system rather than a set of single-purpose bots. Starting from one ticket, they generate a code change with the right context, update the pull request, work through feedback left in review comments, and run a full check once the code is in production. Their scope covers code review, risk assessment, documentation, and bug resolution. They now account for 10% of all pull requests at Doctolib, and for every bug identified, an agent proposes a fix. Half of those fixes are accepted and merged by the team that owns the affected product.

Review is changing shape too. Instead of one review agent, Doctolib is building a multi-agent risk assessment framework, with agents covering privacy, security, and other critical dimensions, to decide how much attention each change needs. “This approach allows us to collect concrete evidence of what works in practice, while progressively strengthening the security and reliability of our entire system,” Klarman explained.

The agents build on workflows that have run for more than a year. A scheduled job updates technical documentation with every code change, and automated Claude reviews run on Doctolib’s main infrastructure repository. Early on, the team used Claude Code to replace its entire legacy visual regression testing infrastructure. “We completed the migration in hours, not weeks,” Klarman said.

The agents are also opening delivery to people outside engineering. Because a pull request no longer has to belong to the person who writes the code, product managers and designers can ship changes by stating clearly what they want. The agent breaks the work down and adjusts the requirements to fit the codebase, best practices, and guardrails. It opens the pull request, keeps it current, and folds in feedback from human reviewers and review agents. Once the change is approved, the agent merges it and runs checks to confirm the outcome.

“The Opus plan mode currently brings the best setup possible between quality of results and cost optimization”
Nicolas Klarman Staff Engineer, Doctolib

The outcome

More changes, moving faster, with closer review

Between January and September 2026, the average Doctolib engineer handled 47% more pull requests, while change lead time fell by 25%. Teams are shipping more, and each change spends less time waiting.

The work itself looks different. By Doctolib’s own estimates, writing code took 40 to 45% of an engineer’s time before AI. About a year later, it takes roughly 20%, and the time spent on review and specifications has grown. “Overall, this shift illustrates how Claude is helping our teams move from execution-heavy workflows toward more thoughtful, review-driven, and cross-functional ways of working,” Kuo said.

Doctolib’s next priorities follow the bottleneck. The team is replacing line-by-line code review with a risk-based model, where AI assesses how much scrutiny each change requires, and then turning to the stages after review: deploying and validating code.

“Our vision is a software factory where engineers build and maintain the agentic loops,” said Mike Aidane, VP of Platform Engineering at Doctolib. “Agents write most of the code. Engineers decide when to step in, steer, or raise a concern. The next step is focusing human attention where it matters most.”

“Overall, this shift illustrates how Claude is helping our teams move from execution-heavy workflows toward more thoughtful, review-driven, and cross-functional ways of working”
Jean-Claude Kuo Staff Product Manager. Doctolib