Case study | Claude Platform

Dolly helps teachers reclaim their work-life balance with Claude in Amazon Bedrock

Industry:
Education
Company size:
Small
Product:
Claude Platform
Partner:
AWS
Location:
Europe

60-70% reduction

in marking time for digital assessments

8-10 hours

saved per teacher per week

Dolly helps UK teachers save time by using Claude in Amazon Bedrock to instantly grade assignments, generate research-backed lesson content, and create detailed student progress reports.

Key results with Claude

  • 60-70% reduction in marking time for digital quizzes and assessments
  • 8-10 hours saved per teacher per week across multiple classes
  • Quiz marking reduced from 1.5-2 hours to instant feedback for a class of 30
  • 50% reduction in report writing time with AI-generated narrative summaries

The teaching profession faces a workload crisis

UK teachers face a mounting crisis. According to the National Foundation for Education Research, workload pressures have pushed teacher supply to a critical state. Educators routinely carry home stacks of papers to grade, sacrificing their evenings and weekends to administrative tasks.

But volume is only part of the problem. “We discovered that teachers lack the time and proper tools to maintain quality records of student performance,” said Owen Morgan, co-founder and CTO of Dolly. “Most rely on basic applications that pull generic comments from pre-written libraries, providing no real context or personalization.”

Without meaningful student data, teachers miss crucial opportunities to intervene and support struggling learners. The repetitive administrative burden drives talented educators away from the profession entirely. Dolly’s founding team, former teachers who left the classroom for software engineering roles because of these exact frustrations, experienced this firsthand.

The team recognized AI’s transformative potential. Morgan explained, “With the right AI model, we could automate the time-consuming but necessary aspects of assessment. Teachers could get high-quality, personalized feedback for every student without grading on weekends. AI agents could research topics and generate engaging assignments. The technology existed to give teachers their lives back.”

Choosing Claude for accuracy and educational alignment

Dolly needed an AI model that could handle educational content with absolute accuracy while understanding nuanced requirements. “Claude’s large context window was crucial,” explained Morgan. “It lets us include full essays, curriculum standards, and historical student performance in a single prompt without losing focus on the grading task.”

Technical capabilities were only part of the equation. Claude’s approach to feedback sealed the deal. “Claude consistently delivers the kind of clear, constructive feedback that teachers would write themselves,” Morgan noted. “It’s encouraging, academically appropriate, and focused on helping students improve.”

The structured output capabilities were essential for their use case. Morgan said, “Claude’s accuracy in generating structured outputs surpassed that of other models in our evaluations.” This reliability meant teachers could trust the system to format feedback consistently and extract key information from student work without errors.

The platform also needed to handle handwritten work, common in most classrooms. Claude’s vision capabilities were essential. “We use Claude’s vision features to convert handwritten student work into digital text while preserving the original formatting, spelling errors, and grammar mistakes,” said Morgan. “Teachers get accurate digital copies of physical assignments.”

Amazon Bedrock provided the perfect deployment solution. Morgan explained, “Using Amazon Bedrock ensures we maintain control of data sovereignty and it fits into our existing deployment and monitoring processes.” For schools handling sensitive student data, this level of control was non-negotiable.

How Claude powers efficient teaching workflows

Dolly built a custom Amazon Web Services (AWS) Step Functions workflow to manage multi-stage prompting with Claude. Morgan explained, “We break complex tasks into focused steps, each handled by a separate Claude prompt. This improves output quality and makes our system easier to maintain.” The architecture leverages Amazon Bedrock for model inference while ensuring data sovereignty, a critical requirement for educational institutions.

The platform transforms how teachers work. Claude-powered agents research topics before generating assignments and provide sources for verification. Digital quizzes receive instant grading with detailed feedback for each student. Teachers can create differentiated materials for various ability levels in minutes instead of hours. The system maintains real-time student reports based on AI-analyzed performance data.

Morgan emphasized that teachers retain full control, saying, “Teachers always have the final say. They can edit any content or feedback before sharing it with students. Dolly acts as an assistant, not a replacement.”

Teachers reclaim their time while students receive better support

The results have been transformative. Grading quizzes for a class of 30 students used to take 1.5 to 2 hours. Now it happens instantly with detailed feedback for each student. “What used to take hours now happens in seconds,” Morgan shared. “And since quizzes are fundamental to checking understanding and strengthening recall, this is saving time and transforming how teachers track and support student progress.”

Teachers describe a profound shift in their daily experience. Morgan said, “It’s like having a teaching assistant who’s always available, never gets tired, and can instantly adapt materials to match their students’ needs.” One teacher shared that it was the first time in years they’d left work without taking a stack of papers home to grade.

Students benefit from personalized feedback on every assignment, receiving individual attention that’s often impossible in large classes. Parents appreciate the richer reports that go beyond simple grades to describe their child’s strengths and areas for development. “Teachers are amazed by the depth of detail Dolly provides for each student,” Morgan explained. “It lets them focus on actually teaching while still delivering better outcomes.”

Building the future of AI-enhanced education

Dolly’s ambitions extend beyond administrative efficiency. Morgan said, “Dolly is evolving into a trusted collaborator for teachers. Next, we’re focusing on personalized learning at scale.”

The team envisions Claude in Amazon Bedrock helping generate fully personalized assignments based on individual student ability, prior knowledge, and engagement patterns. They’re developing support for inquiry-based learning, with AI scaffolding open-ended questions and practical tasks aligned with proven educational frameworks.

“Our goal is to help teachers do what only humans can do,” Morgan explained. He sees teachers focusing on insight, creativity, and genuine care while Dolly handles repetitive tasks. “With Anthropic as our AI partner, we’re reimagining what’s possible in education, giving teachers the tools to achieve more with less stress.”