Q&A | DoorDash

Office Hours: Building the case for leaders who ship with DoorDash

Office Hours with Boris Cherny
Office Hours with Boris Cherny

The best engineering teams are rethinking how they work with AI. Boris Cherny talks with technical leaders to uncover what's changing for their teams, from how they’re building with Claude Code to organization design, and the shifting workflows that come with it.

Read more

At DoorDash, Claude Code runs across the entire company, all 4,000 employees have Cowork, and co-founder and CTO Andy Fang is shipping production code again for the first time since the dorm room. Boris Cherny sat down with Andy to talk about giving everyone tokens to experiment, landing projects in 3 to 5x less time, and why leaders have to play with the tools themselves.

Read the full transcript:

Boris Cherny, Creator of Claude Code, Anthropic: I want to get into it a little bit. But before we do, I want to, like, step back a bit. Sure. How did you get into coding?

Andy Fang, Co-founder and CTO, DoorDash: I grew up in the Bay Area. So very exposed to the tech industry as a kid. So the first exposure I actually had to coding was, when I was nine years old. And, my mom was trying to get my brother to be occupied for the summer, and so she sent him to this random coding camp, and then I had nothing to do. She just had me join this camp with him. It was intended for him, but I ended up being the one who picked it up. Since then, I just stayed with it. Rewinding back a bit, in terms of the journey I went on with coding at DoorDash: back in 2013, I was writing all the code directly myself in our dorm room at Stanford. And then after a while, as the company was scaling, I kind of stopped coding. It wasn’t until I was using Claude Code that I actually was shipping production code in our code base again. So I had a major comeback.

Boris: And then fast forward to today. Tell me a little bit about your setup. How do you use code? Do you like a terminal or desktop, or are you on a laptop or on screen?

Andy: For coding, I’ll just use the terminal usually, or I’ll experiment with using the desktop app. I set a goal for myself to, like, not write code manually. So, I try to have the agent Claude Code basically write everything.

Boris: Do you have like one session at a time? Do you have like a bunch of sessions? Oh, yeah.

Andy: So I have multiple repositories set up, and then I will basically, if I have a repository that I want to have multiple sessions on, I’ll use like a git work tree to basically allow myself to code in the repo without conflicts. And then, I try to have a couple of sessions going at a time.

Boris: What was the first experience using Claude Code? Do you remember?

Andy: I distinctly remember like, okay, I’m going to try to like code actual features in production. And I made it a goal for myself to not ask anyone for help and see how far I went. Unfortunately, at that point, I did not make it to shipping the code to production without help, because I wasn’t able to get the agent to understand how to configure my local environment correctly. Then fast forward to, like, I think it’s probably the beginning of this year, 2026, I did the same thing and it just worked. And I think, I mean, you’ve definitely seen this. I’ve heard you talk about this where like, there’s really been an inflection point with the latest models of being able to just figure things out. Yeah. And I’ve gotten to a point where, like, I was shipping in five different languages to production. And I think it’s just super powerful, and I think it’s very hard to believe it until you actually force yourself to play with it.

“It wasn’t until I was using Claude Code that I was shipping production code again. I had a major comeback.”
Andy Fang Co-founder and CEO, DoorDash

‍Boris: Funny. There’s this thing that happens where you try something and you use an old model, and the product doesn’t really work. Yeah, this doesn’t work. And then you just, like, try again in a couple of months. It might just work. And this used to be like the worst idea before LLMs because it’s sort of dysfunctional to take the same idea and then just, like, try it over and over again. It’s like you should be learning, but actually now trying just that same exact idea with the newer model. Sometimes it just works.

Andy: I think something that we’ve tried to get the teams to unlearn at DoorDash is like, it’s okay to throw away your idea. Like, because I think sometimes with engineers, you have a real strong affinity to something you’ve built that works. But I think as the models change to the capabilities, channels like, hey, look like whether it’s your setup or like maybe an agent that you’re building, it’s like you got to reimagine how you’re building this stuff with how the capabilities are changing so fast. And so I think it’s as a leader, if you can really lean in and play with this stuff yourself. I set a goal for our engineering managers like, hey, every engineering manager, you should try to set a goal to ship production code. Not like a prototype, because you can ship a prototype on your own local setup pretty easily. But try to go through all the hoops at DoorDash to get something merged in production and do it yourself. It’ll open your eyes both in terms of the capabilities of the models, but also like, hey, for the engineers on the team, what’s blocking them or what’s causing them to not move as fast as they ideally could?

Boris: How has this worked? Is it working well? Is every manager like, yeah, let’s go?

Andy: I think what’s really landed with people, DoorDash is we are here to invest in you all, to give you all the token budgets and the tools for you to play around, explore these coding agents and get them to work well for you. And I think that message is really stark. And I think for managers and particularly, as they’ve kind of played around with it, they start to understand it too. And so I think, you know, I wouldn’t say we’re perfect by any means, but I think we’re definitely getting people to, to go along the curve.

Boris: This is something that I hear over and over from leaders. And it’s something I feel myself too, that this is just the most fun I’ve ever had coding. Yeah. And just building in general to the part that I, you know, I enjoy the act of writing code, but also the thing that I always cared about the most is the result. And now I can just prototype really fast and iterate really fast and it’s so much fun. But then it has this other side of like, you just have all these agents running and you’re constantly context switching. Absolutely. And it’s hard. It’s a different way of working.

Andy: I think it’s very mentally taxing at times. And then there’s also things that new problems that come up, which I’m sure you guys are dealing with as well as like if there’s all this code that’s being shipped now, people start complaining about, oh my gosh, how long it takes for the code to get merged. And like, there’s so many processes on CI/CD that we need to reimagine or overhaul as well. And you know, we’ve invested in AI code review agents to make it easier for people to review the code. But now that there’s so much code, people are kind of just rubber stamping the code reviews, based on whatever the agent’s telling them. So it’s like a very interesting time where, for example, with security-related issues, a lot more security-related issues are cropping up, not just at DoorDash. Industry wide, now we need to figure out how to get AI to also help catch these security issues before we ship it to production as well. So it’s kind of like a cat and mouse game and a little bit it’s like, as the capabilities are increasing as the throughput’s increasing, making sure that people are catching up and we’re using AI to help streamline the automation.

Boris: When did you first introduce Claude Code to DoorDash and how did you think about it?

Andy: So sometime in 2025, we introduced Claude Code and then people started using it. We worked pretty closely with our IT security teams to make sure that, like, hey, for this type of stuff, like we’re going to have a special like procurement and review process for these AI tools because the industry and the landscape is moving so fast, we want to make sure people get access to the stuff pretty much right away. I would say the true inflection point was probably at the beginning of this year or late last year. And since then, with our coding velocity, we’ve seen a correlation with the adoption of Claude Code and basically like throughput for the teams. But I would say it all kind of stemmed back to, both executive leadership support, but also like partnership with IT, security and engineering to just make sure that like, hey, with the tools that are available, like try to get people access to it as quickly as possible and not be so stringent on budgets to start with. And just optimize for letting people explore the landscape.

Boris: Yeah. So it’s like ‘Give people the ability to explore,’ but then also set the right controls. Yes. Like security is not negotiable.

Andy: Exactly. Security was very much in the loop. And I think our security team has done a phenomenal job of moving quickly with the industry while partnering closely with us to make sure that they have their eyes on the types of tools that we’re getting access to.

Boris: So with all these all these different tools, with this totally new way of working, how do you like, make people feel safe experimenting with it?

Andy: Early on our mindset was like, give it, give the tools to the people and see who the early adopters are and just see what they feel like is working. What we’ve done since then is try to plug examples of success cases, whether it’s particular projects or people who have done a good job, and get them to be the advocates within their team. And I think one thing we’ve tried to emphasize is try to, as much as possible, get people to produce written artifacts. So because like, yes, you can maybe do like all hands or maybe you have some sort of team Slack channel where you’re talking about all the cool workflows you’ve done. But like when it comes to written artifacts and stuff, I can share with the entire company. And so that’s why we’ve seen some success there. But with an organization of our size, it’s kind of hard to uniformly enforce that. But that’s generally the mindset I’ve tried to encourage across the organization is like each team needs to have their own channels and forums for people to feel comfortable sharing. Both the wins and the like, the shortcomings, to be honest, it’s like it’s just as important to showcase, hey, here’s something I did that was cool is also important to show, hey, here’s this workflow that I tried that didn’t work, or here’s this integration that I did that like wasted a bunch of tokens. You know, I think we want people to feel comfortable sharing that type of stuff as well. And then return artifacts to that because that’s scalable for both for the agents to pick up and learn from. But also just for people to see more across the company.

Boris: Yeah. When I talk to, like, engineering leaders, this is something that I hear all the time, like people are trying to figure out, how do I just give everyone tokens and then, you know, like let them experiment? Or do I start with, like, a pilot with some subset of the org? Yeah. And the advice I usually give is actually really similar to this: give everyone tokens because you don’t know who the innovation’s going to come from.

Andy: Exactly. Yes. I think that’s actually really interesting. I 100% agree. It’s like it’s hard to predict who the early adopters are going to be, because when there’s something so disruptive to your workflow as coding agents, there are some people who are going to be initially resistant to it who might be very productive in their current setup. But there are people who might be really embracing it, who you would not have guessed. And so I think, yeah, it’s hard to predict sometimes who the who, the early adopters and the power users are going to be.

Boris: So you started, you know, using code and people started advocating for these tools. And then fast forward to today. How does DoorDash use Claude Code?

Andy: It’s pretty much widespread across the org. In terms of people either using Claude Code or using Claude models within like other harnesses. We’re investing a lot more in automation and basically able to tap into the increased throughput. How do you make sure that’s as frictionless as possible? So investments into CI/CD, using Claude to build AI code review agents for us, we actually have built an internal platform, that we call Flex. It’s an infrastructure investment where we have VMs that are in the DoorDash cloud, where you can spin up Claude sessions that are, blessed by security, that have access to the right type of tools. And that way you can actually fire off Claude sessions in the cloud. And that’s actually how our AI code review agent is powered as well, on top of that platform.

Boris: Super cool. That’s like the Claude Agent SDK.

Andy: Yeah. Using the Claude Agent SDK. And the Claude models are cool. And so that’s been super helpful for us to use those frameworks to basically build that.

Boris: Yeah. Like the thing that you were saying before about how you start with the coding and then you kind of go like a bottleneck at a time and just break down the next wall, like over and over and over again. That’s that’s just like, so similar to what we’ve been going through too.

Andy: Actually, one thing that I forgot to mention in terms of how Claude’s being adopted in software engineering is, we’re actually encouraging adjacent functions to really adopt as well. So we actually set some goals for our designers to actually start shipping code to production. It didn’t go 100% smoothly, but I think directionally it was very good because it really forced designers to think about how to get directly embedded into the software development process. So I think that’s been really cool to see. And I think we’ve gone to a point now where I would say a lot of our best teams have designers and product managers embedded directly in the software development cycle. And they’re all using Claude to basically empower themselves. So now that we have a bunch of Claude adoption across the org, and we’re seeing, you know, massive increases in throughput, the challenge I’ve posed to the entire team is like, try to get projects done in 3 to 5x less time. So, like, if a project last year would have taken you 12 weeks, try to get it done in at max four weeks and using AI to do so. And I think when you set those kind of constraints, it it’s pretty eye opening in terms of the types of challenges people run into. And so a lot of it is around how they use coding agents and how people use standardized skills so that people can all get the learnings of the most prolific people. There is an engineer who did a massive code migration that would have historically taken four engineers over a quarter to do. One person did it in three weeks.

And I think, there’s other products where we shave the timelines by more than half of these massive products that we’re trying to launch. And we pulled the launch timelines in significantly. And so I think it’s like finding pockets where we’re seeing those and figuring out, okay, what did you do that was so successful getting them to publish written artifacts, as I mentioned earlier, so that people can, like, see what’s going on. Right now what we’re doing is we’re like, handpicking a couple of teams to really dive deep and, and give this kind of charter to, and just see what they come up with and like, kind of in a like, you know, in a blameless way in terms of like, you know, it’s okay. Like, this is a stretch goal. We’re going to see if we can hit it. And just we want to maximize obviously, the effort, but also the learnings in terms of what’s causing you friction or what are the hurdles that you’re facing.

How Anthropic teams use Claude Code

From debugging production issues to navigating unfamiliar codebases to building custom automation—here's how teams across Anthropic use Claude Code.

Read more
“The challenge I’ve posed to the entire team is like, try to get projects done in 3 to 5x less time.”
Andy Fang Co-founder and CEO, DoorDash

Boris: So what are some of the learnings from that from you know like experimenting and figuring out what are the pockets of adoption, what works to accelerate development, what doesn’t work like what’s like one surprising thing that works and one thing that doesn’t?

Andy: One thing for sure is smaller teams, is a great accelerant. Each person can kind of own a thing or a couple different domains, and you don’t have to, like, coordinate as much with each other or like, hey, I accidentally like stepping on your toes or whatever. Another good learning was actually like, it actually pays off to do some upfront investment to setting up your code base to be agent friendly. And one of our successful examples, the tech lead he jotted down on it like a couple dozen, maybe 50 plus like principles of architectural principles that he cared about for a particular code base. And he jotted it down in these markdown files within the GitHub repository and, basically so that when the agent was coding that he could reference these architectural principles. And it actually was super helpful. Another thing that was really helpful was standardizing skills across the team. So for example, for our mobile development, the team put together skills around basically making it really easy to spin up the simulator and test particular workflows, things that would be super manual and annoying for an engineer to instrument themselves is now just like a skill that you can call and kind of run in the background.

So I’d say those are some positive use cases that we saw in terms of AI adoption. The challenge that we ran into was particularly for more user facing features where you’re not just coding a platform change or code migration. It requires cross-functional buy-in. You need the designs to be aligned. You need to make sure that from a product perspective, you’re solving the right problems. And we have a lot of these processes that we’ve put in place for good reason, like product review or ship review or design review, things that historically were very important for us to get alignment with each other. But now, given how fast things are moving, it’s just like it’s a huge friction point. And so we’ve had to really build alignment with cross-functional leaders to make sure that if we want to really take advantage of AI velocity, it’s not just an engineering problem, it’s a whole company problem. Cross-functional leaders need to be brought in to change the way they work in order to unlock this type of velocity. Like we need to be okay with not necessarily having product review work in the same way. Or do we even need to have product review?

If we want designers to be coding directly, making changes. You know, historically, an engineer would have to spend a lot of time getting the design to be pixel perfect. But if the engineers can get it in a workable state, and then we can pass it off to the designer who can get to pixel perfect self sufficiently, that’s really powerful. I think something that we’ve generally found to be true is the more self-sufficient a team is or an individual is, the faster they can move. And so that’s kind of the philosophy that we’re trying to really push when we are encouraging people to be more AI forward.

Boris: So less process, less design docs, less reviews.

Andy: And just like working directly in prototypes, if you’re a designer, like working directly in the code. Yeah. Basically streamlining a lot of the process or reimagining it maybe because like some of this process is there for important reasons. Maybe there’s compliance related things that need to go on, but then it’s just asking the team like, hey, if we want to shrink the timeline by 3x, like, what’s a way we can leverage agents to automate a lot of it, or make it faster? And I think the mindset in terms of how teams should change is like, hey, you don’t necessarily need everybody to be a domain expert, and in fact, you should encourage people to be as fluid across the code base as possible.

A lot of our mobile engineers, we actually encourage them now to try to be more full stack, which is a lot more accessible now than it was even a year ago. We still need domain experts in, for example, iOS to make sure that there’s particular parts of the architecture or kind of how we manage memory or latency and performance. There’s certainly domain expertise is important, but you don’t need your whole team to be an iOS expert. You can have much fewer of them. Be gatekeepers and figure out how to build agents to basically check for the things or write in MD files. Their architectural principles are things they care about. And you have a lot more people who can be generalists and moving fluidly across the codebase. And I think that’s like a mindset change. Also that we need to get people more comfortable with.

Boris: Yes. So when you have one of these small teams working on something, but you want to give them the space to experiment and to kind of figure out the process, how do you think about staffing this team? What’s the ideal kind of profile for it?

Andy: We try to make sure that for these teams that we’re giving these remits to, we want to make sure that they feel safe and experimenting and pushing here. So I will actually directly lean in or I’ll ask, like executives from like the engineering or, various adjacent functions to actually lean in with these teams and basically have like executive VP level sponsorship on that particular workstream to figure out, hey, what do you whatever you need to do to get unblocked, like you have the sponsorship from high up leadership to do so? Because one thing that I’ve seen not necessarily work as well in the beginning is if you ask people to do this, but they’re working within the same confines of, kind of their normal job, where, okay, like I need to go through all these processes or all this stuff, then they’re going to give up pretty quickly. Unless you empower them to be like, hey, you actually, not only are you going to get a token budget to kind of reimagine the things of AI, but I want you to raise to us your cross-functional leadership team, what is hindering you outside of just generating code?

And so I think that’s worked really well to make people feel safer. We’re still trying to figure out how to scale that. But ideally what would happen is as we see these success examples crop up, we share those written artifacts with various leaders. So that people can kind of organically try to adopt these practices.

Boris: Like the limiting factor used to be the speed of coding and that limited kind of the speed of delivery that dictated the team set up, that dictated having to have process in these org reviews and kind of like the cadence of exact check ins and all this stuff. Absolutely. And now, because engineering is so fast, it kind of forces you to rethink all stuff.

Andy: There’s actually so much more that a team of 3 to 5 can do. It’s almost like you kind of want to invest in making that unit move as fast as possible. Because like if you can get that unit to work 3 to 5 times faster, then that’s totally game changing for the org.

Boris: Okay. I wanted to touch on maybe a few, a few final things. So, how were you thinking about ROI? So you talked a little bit before about the first when you’re kind of early in the journey, you just want to give people as many tokens as possible with the experiment. Now you’re thinking a little bit more about ROI. How do you think about it?

Andy: I think for engineering it’s a little bit more straightforward because you can actually, I know, like code throughput, it’s not a perfect metric and it’s a gameable metric, but it’s directionally kind of correct in a lot of ways. And also the fact that, like, you can get more, you can get the same project done faster with fewer people means that the people you have today, you want them using it as much as possible. I think in knowledge work, I think we’re so early and I think to a point you made, I think there’s a lot of things outside of just like the triaging my email type use cases that I think are really powerful with Cowork that we’re just scratching the surface on, like, I think for sales teams, having to do outreach with like tens of thousands of merchants. Right? Like that’s a lot of manual work. And if we can really streamline that and make it more accurate and vetted, like with consistency via AI, that’s super powerful.

There’s two ways that we are thinking about it right now. One is just in terms of raising the baseline, like how much time are we saving the average person in terms of tasks that everybody needs to do? And then there’s where I think actually might actually end up being more impactful is on a per department or domain basis. Can we identify particular workflows to automate that would make it significantly more efficient to run that department. So that’s kind of how we’re thinking about it right now, but in the knowledge workspace, to be honest, we’re so early that we’re in an exploration phase right now.

Boris: Yeah. So for coding, it’s about like the volume of code increases. So like the code throughput you can measure and then the speed of delivery, you can measure pretty easily. And just like freed up people to do stuff.

Andy: Yeah. And I think ultimately for engineering well it’s not just engineering because it involves like design involves cross-functional support. But at the end of the day, we want customer value to be delivered faster. So if we can actually prove that out, not just in terms of code getting merged, but also like customers seeing the product live faster, I think for us that’s like the ultimate success metric.

Boris: Yeah, yeah. And then yeah, and like for knowledge work, we’re still figuring it out. It’s still domain dependent.

Andy: I think there is a lot of value to be had if we can get everybody to be even 10% more productive with this stuff, that’s huge, at a company of our scale. And so I do think there is value in terms of raising the floor. But I do think with knowledge work, there’s still a lot of explorations to be had around domain specific workflows.

Boris: And I guess it’s like it’s just back to the way that innovation actually happens. Like if you’re a top down, like, hey, you go automate this workflow, you might actually just pick the wrong workflow or the wrong person to automate it. Totally. But if you give everyone the freedom to experiment, you’re going to be surprised by, you know, some person over here automates this thing. Some person over here automates this thing, and you might not even have known it’s a bottleneck.

Andy: Totally. And that’s why, like, we’re trying to call them AI champions internally right now. It’s like we’re trying to identify champions within each domain, like sales or marketing or operations or, you know, support. And so we’re trying to identify who organically is cropping up, who’s doing this in their spare time. We’re just naturally gravitating and being prolific with these tools to really help figure out, okay, like if you’re the champion for this thing, one, I’m going to call you the champion for your domain. And then two is like, what can you what’s what are the big pain points within your domain? Because I don’t know. And then, can you figure out a way to either make that workflow a lot more streamlined using agents, or can you figure out a way to make it much easier for your coworkers to be streamlined using a shared set of skills

Boris: So like famously you started using AI in coding interviews pretty early, I think, before even we did. How do you think about it? Like, how do you find these people that succeed in this kind of environment that are happy, you know, experimenting and that enjoy this kind of work?

Andy: I think our mindset is give people the tools and just see who ends up naturally picking it up. One thing I’ve also found to be true is the people who are the most AI-pilled, they tend to find it fun. You know, you want people who are having fun with it, and those people will naturally, you will naturally find out about those people, whether it’s through Slack channels, or…

Boris: They’re going to tell.

Andy: They’re going to tell you. Yeah. Because they’re having so much fun and enthusiasm around that they can’t help but share the enthusiasm with their peers. So I think it hasn’t been that hard for us to find a champion, especially on the non-technical side. And then on the technical side, I think we’ve just found people who’ve naturally become power users and taken off of that.

Boris: Okay, I want to close with one last question. What is your advice for engineering leaders? So like other CTOs and leaders at other companies? And then on the flip side, what’s your advice for new grads? Sure. In college, right now you’re graduating. What would you tell each of them?

Andy: So I would say for the engineering leaders, make sure you use the AI so that, like, you can encourage your teams to use AI. But I also think it also gives you a sense of empathy in terms of the types of anxiety or stress that engineers might go through to change how they work. And it’s kind of an identity crisis in some ways for engineers who are so historically, a lot of people are tied to the craft of the code that they’re writing. But you kind of gotta let go of that a little bit. And I think as a leader, I think you really need to understand that. And the best way to understand this is play around with it yourself and understand how powerful these tools are, but also how drastically your workflow needs to change.

And then also encouraging people to share written artifacts. I’ll say it again. It’s like that’s, in my opinion, the most scalable way to distribute learnings at scale. It’s also a byproduct of it if you actually end up having artifacts that agents can read. So that’s what I would say to engineering leaders. New grads are picking this up so quickly in a lot of ways. My encouragement is like, like stay curious, play around with the tools. I think a lot of companies like DoorDash, what we are really excited about with the new grad talent is people who’ve grown up with this paradigm of working, who can surprise us in terms of ways that we can leverage technology that we didn’t think was previously possible.

Boris: Andy, thank you so much.

Andy: Yeah. Boris, it’s a pleasure to be on here. Thanks for having me.

Claude Code

Anthropic's agentic coding tool. Claude Code understands your codebase, edits files, runs commands, and helps you ship faster.

Read more