Case Study

How Doppel is building phishing defenses that repair themselves with Claude

Industry:
Software
Company size:
Small
Product:
Claude Agent SDK
Location:
North America

Within hours

to create and test a detection fix, down from days, weeks or months

About 68% fewer

legitimate emails flagged as malicious, with no dip in malicious recall

Doppel is a unified platform that stops phishing and other social engineering attacks aimed at people and, increasingly, the AI agents acting on their behalf. More than 300 customers, including dozens of the Fortune 500, rely on Doppel. They are enterprise security teams led by CISOs in financial services, healthcare, defense, tech, retail and more, and they count on Doppel to catch fake login pages, cloned executive voices and convincing emails from “IT” across every channel an attacker might use. Because attackers now use AI to launch new campaigns in minutes, Doppel needs its defenses to improve just as quickly without letting accuracy slip. Using Claude models, Doppel’s harness handles the most demanding part of that work, diagnosing detection failures and proposing fixes, and Doppel’s engineers build with Claude every day.

With Claude, Doppel:

  • Creates and tests detection fixes within hours of a miss, down from days, weeks or months
  • Raised accuracy on its sealed holdout set from about 90% to 97%, as of December 2026
  • Cut legitimate emails flagged as malicious by about 68%, with no dip in malicious recall
  • Mapped a dozen targeted phishing lures from a single URL that no scanner had flagged
  • Found about three times as many distinct domains with Opus in a deep-pivoting test, at about 30% lower cost per domain
  • Re-tests its model choices against its evals within a day of each new release

The challenge

Detection has to change as fast as attackers do

Before Doppel, security teams fought social engineering with tools that didn’t talk to each other. Email filters caught some messages, analysts investigated what got through, and impersonation campaigns spanning domains and social accounts were taken down one at a time, sometimes over weeks. Teams could see individual threats but rarely the campaign behind them.

AI has raised the pace. Attackers can now create phishing pages, lookalike domains and voice clones in minutes and run them across email, SMS, phone and social media at once. “A defense that depends on someone investigating each miss and patching detection weeks later can’t keep up with that,” says Rahul Madduluri, Co-founder and CTO, Doppel. “Our systems need to evolve at the rate attackers do.”

To keep pace, Doppel built a self-healing system that learns from real-world email threats. Claude helps identify the pattern behind an attack and suggests changes that help Doppel detect similar threats in the future.

The solution

Claude assists with the step where judgment matters most

Doppel picks models by testing them. For each main workload, its Applied Cyber team of red-team and blue-team specialists keeps a golden dataset of labeled examples, plus a sealed holdout set that models are never tuned against. For high-volume work such as alert triage, the team sets an accuracy bar first, then picks the model with the best cost-performance tradeoff. The most capable models go to the hardest problems. When a new model ships, an automated suite runs it against the golden datasets and holdout set and compares its accuracy and cost with the current model, usually within a day. The machine learning engineer who owns that problem area makes the call on whether to switch.

In a self-healing system, the highest bar for accuracy is diagnosis. The same request to share a document could be routine collaboration or an impersonation attempt, and whatever the model decides gets distilled into the rest of the pipeline. Diagnosis is the step where a wrong call costs the most: the model has to read a miss and the classifier’s reasoning, then work out the general principle behind it instead of writing a rule around that one email.

An early test showed the kind of reasoning Doppel needed. In June, the team ran its investigation agent, then on Claude Sonnet, against a suspicious subdomain that every scanner read as an error page and that had zero detections. The agent tried a fabricated subdomain, saw that it resolved to the same IP address and identified that the attacker was using wildcard DNS to create a separate lure for each victim. It also flagged that the “410 Gone” error page was still loading content, which made it a decoy. From that one URL, the agent mapped a dozen lures aimed at employees of specific companies and identified the single abuse report that would take them all down.

Doppel ran its self-healing loop on Claude Opus and moved it to Claude Fable in November. “Claude is a strong fit for the work that requires deep reasoning and cybersecurity judgment,” says Victor Luo, Machine Learning Engineer, Doppel. “In the self-healing loop, that means understanding why a detection failed and turning that insight into an improvement that works.”

Claude at work across Doppel

A detection pipeline that improves itself

Every email passes through a funnel. Fast machine learning models screen it first, and suspicious messages get deeper analysis from a small LLM that looks at the content, the sender’s behavior and authentication, links and attachments, and attacker infrastructure mapped in Doppel’s Threat Graph. Each email gets a verdict of malicious, spam, graymail or benign, with a plain-language explanation. When an email is malicious, Doppel traces the sender domains and links to their source. Where authorized, Doppel can request takedowns of related infrastructure.

The self-healing loop starts from outside signals, such as a customer correcting a verdict, an analyst reclassifying an alert or a new threat vector. Claude triages each signal to decide whether the gap is in how Doppel understands email threats or in the pipeline itself. For gaps in understanding, Claude diagnoses the miss and proposes a detection change, and a separate Claude validator checks that the change generalizes beyond the example. Changes that hold up against the evals go to a person for final sign-off, and the improvement carries through to Doppel’s faster models.

Doppel has strict guardrails. The loop can change detection logic but not the evals it is graded against, and the model that proposes a change is never the one that approves it. A change that only fits the examples it was shown appears as a regression on the sealed holdout, which the system doesn’t see. Doppel built a system that identifies noisy evaluation cases, gives them extra scrutiny and caches judgments at the case level, which gives it the statistical significance of multiple evaluation runs at a fraction of the cost.

In one case, routine Google Workspace notifications were being flagged as malicious across customer mailboxes because the classifier leaned too heavily on a mismatch between the sender and the name in the signature. The loop proposed a change to the rubric, checked that it generalized and scored it against the evals. Within hours of the initial miss, the patch was ready, with no action required from the customer.

Investigations that build on each other

Doppel’s investigation agent goes deeper than a standard scan to see what a suspicious site is really doing, then pivots on anything unique to the threat actor, such as a phone number, a phishing kit or a dedicated server, to find related sites and infrastructure. What it confirms goes back to the Doppel Threat Graph, so the next investigation starts with more of the actor’s infrastructure already mapped.

Doppel weighs model cost by results. In a deep-pivoting test from October 5 to 14, 2026, the team ran Claude Opus and Claude Sonnet on the same stream of alerts. Each Opus run cost about twice as much but found about three times as many distinct domains, so each domain it found cost about 30% less. The more capable model was the cheaper one per result, which is why Doppel looks at cost per task completed, not cost per token.

Building with Claude every day

Doppel’s engineers code with agents daily, many using Claude Fable for planning and Claude Opus for execution, and they use Claude for code review and code security. Some of Doppel’s agents are built on the Claude Agent SDK. Beyond engineering, everyone at Doppel has access to Claude, and every team uses it in some way. Sales uses it to turn a narrative into a technical document and to red-team an argument before it reaches a customer, marketing uses it to find keyword and content gaps in SEO data, and it answers product support questions in Slack.

Customer data stays protected

Before a real case goes into an eval or training set, a redaction step strips the recipient and other personal details, and emails that touch sensitive categories such as health information or anything about children are dropped. Doppel’s customer agreement bars any third-party AI provider from training on customer data, and Doppel’s agreements with those providers also prohibit this use. Doppel holds SOC 2 Type II and ISO 27001, 27701 and 42001 certifications.

“Claude is a strong fit for the work that requires deep reasoning and cybersecurity judgment,”
Victor Luo Machine Learning Engineer, Doppel

The outcome

Fixes in hours, and more time for judgment

A detection fix can now be created and tested within hours, where it once took days, weeks or months, and fixes reach production in daily releases. As of December 2026, accuracy on Doppel’s sealed holdout had risen from about 90% to 97% in the last month, and benign email flagged as malicious had fallen by about 68%, with no dip in malicious recall. Most proposals never reach a person, because the validator and the evals filter them first, and a human reviews only the best candidate from each run.

Across the platform, alerts are triaged without an analyst. As of mid-November 2026, false-positive takedowns stay under 0.1% of the alerts Doppel acts on. Among confirmed mitigations, the median time from request to mitigation was under 30 minutes. Nearly all paid-ad takedown requests and a little over half of domain and social media requests are filed automatically.

That efficiency frees Doppel’s analysts for work that needs human judgment. Instead of moving alerts through queues, they label the hard cases that become evals, run investigations and red-team exercises, and write threat intelligence reports for customers. A report that took two to four days by hand now takes hours, because AI agents, including ones built on Claude, handle the evidence gathering and synthesis. Engineers spend less time firefighting and more time on new products. “Instead of patching one miss at a time, they’re building the systems that patch themselves,” says Natasha Mohanty, SVP of Engineering, Doppel.

Currently, a person still reviews, validates and deploys each fix, and Doppel is exploring related uses for this workflow. Doppel is building the same self-healing approach into the rest of its products as it expands its platform to protect agents and people.

“We’ve learned it’s important to invest in how much we measure performance as much as the agent itself. Building evaluations early, making sure they reflect real customer value, and making sure there is a feedback loop from the real world is important. This foundation provides the confidence to move faster as the models get better.” says Davis Craig, Head of Applied Cyber, Doppel

“We’ve learned it’s important to invest in how much we measure performance as much as the agent itself. Building evaluations early, making sure they reflect real customer value, and making sure there is a feedback loop from the real world is important. This foundation provides the confidence to move faster as the models get better.”
David Craig Head of Applied Cyber, Doppel