Case study | Claude Platform

Dust enables agents to go deeper at lower cost with Claude

Industry:
Software
Company size:
Startup
Location:
Europe

$10k/day saved

on model spend after optimizing prompt caching

8+ tool-calling steps per agent run

up from 4–5, with no engineering changes needed

Dust is a multiplayer AI platform for human-agent collaboration. It gives companies a shared workspace where teams can build, deploy, and manage model-agnostic AI agents connected to their company knowledge, tools, and workflows. The agents read from a company’s stack and write back to it: updating the CRM, drafting the report, or kicking off the workflow, without writing code. Teams at companies like Datadog, Vanta, and 1Password use Dust and together have deployed more than 300,000 agents.

With Claude, Dust achieved:

  • An 18% reduction in overall model spend, roughly $10K per day, after optimizing prompt caching
  • Increased cache reads from 30% to 65% of input tokens, cutting input spend by 22%
  • An increase in autonomous tool-calling depth from 4–5 to 8+ steps per agent run, with no engineering changes
  • A redesigned execution loop supporting up to 24 tool calls per run
  • Deep Research workflows, orchestrated by Claude, that run for 10+ minutes across data warehouses, the web, and internal sources
  • A standard integration layer built on Model Context Protocol (MCP), with Dust operating as both client and server

The challenge

Agents enterprise teams trust with real work

Dust’s premise is that the people who build the most useful AI agents are the ones closest to the work. That includes the RevOps lead automating deal prep, the chief of staff rebuilding onboarding, or the support manager who turns ticket routing into a system. Dust calls them AI operators. “They’re not always engineers,” said Stanislas Polu, co-founder and CTO of Dust. “They’re the people who understand the work deeply enough to build the systems that automate it.”

For that premise to hold, the agents those operators build must be able to act reliably across a company’s systems. What makes this possible is the model behind them. As Polu put it: “You can’t save time with AI you don’t trust. Our goal was to make AI agents accurate and capable enough that enterprise teams trust them to do real work, not just answer questions.”

Claude Code

Anthropic's agentic coding tool. Claude Code understands your codebase, edits files, runs commands, and helps you ship faster.

Read more

The solution

Choosing the model agents could trust

Dust allows customers to pick the model behind any Dust agent from a dropdown menu, with no code changes required. In those comparisons, one pattern held, Paul said: “Claude consistently stood out on the criteria that matter most: instruction-following, nuanced writing, and reliable tool use.”

The difference showed up most clearly in autonomous research. As Claude’s agentic capabilities improved, the number of sources it consulted for a single research task grew from five to fourteen. “The new Claude models didn’t just answer the question; it proactively explored adjacent information and synthesized across sources,” Polu noted. “That behavior is exactly what enterprise agents need.”

Complex workflows with optimized prompt caching

Dust provides the orchestration, trust, and enterprise infrastructure around models like Claude. This includes an LLM picker and soon an automatic router, a retrieval pipeline connecting more than 100 data sources, a framework for delegating work across sub-agents, and the no-code agent builder itself. It also includes robust governance to control how Dust agents operate across a company’s systems: permission-aware retrieval, role-based access, and audit logs keep each agent within the data and tools its user is cleared for. Each model, including Claude, gets its own prompting and context strategy beneath the interface, so more capable models never translate into added complexity for users.

Earlier models produced truncated or unreliable results past a handful of tool calls; once Claude could chain many steps accurately, Dust raised the limit. “Our existing defaults, three tools per run with a maximum of eight, were too restrictive,” Polu said. “The model would hit the tool limit and produce truncated results.” Dust redesigned its execution loop to support up to 24 tool calls per run.

That autonomy opened up complex workflows that weren’t practical before. Dust’s Deep Research agents now orchestrate sub-agents across data warehouses, the web, and internal sources, running for ten minutes or more to produce a single synthesized report. But the trade-off to longer runtime was increased token consumption. To offset this, Dust worked with Anthropic’s Applied AI team to optimize prompt caching, landing on a three-tier structure: globally shared instructions cached for an hour, with workspace and per-user context on shorter windows.

Dust also adopted Model Context Protocol (MCP), the open standard Anthropic created for connecting models to tools. As an MCP client, Dust’s agents reach any compatible tool through one standard interface, creating an issue, updating a CRM record, or querying a database without a custom integration built for each; as a server, Dust exposes its own agents and context to other MCP-aware systems, the wiring that makes it the orchestration layer between Claude and a company’s tools.

Choosing the right Claude model
Choosing the right Claude model

Learn when to use Haiku, Sonnet, or Opus to get better results and stay inside your rate limit. A practical guide to picking the right Claude model.

“The new Claude models didn’t just answer the question; it proactively explored adjacent information and synthesized across sources.”
Stanislas PoluCo-founder and CTO of Dust

The outcome

$10K a day saved, and agents that run deeper

The caching work paid off first on the bill. Cache reads doubled from about 30% to 65% of input tokens, input spend fell 22%, and overall model spend fell 18–19%: roughly $10K saved per day. That efficiency gives Dust more capacity to run agents deeper and longer, instead of spending it on repeated context.

Use cases like deep research and workflow orchestration have helped Dust spread across teams, driving an average of 70% weekly active usage across customer organizations. That same pattern is visible inside Dust’s own team, where engineers use their day-to-day work as a testing ground for what the platform can bring to customers. “The role of an engineer at Dust is evolving from writing code to directing, reviewing, and orchestrating AI-generated output,” Polu said. More attention now goes to architecture, product judgment, and quality.

Claude Code is one of the tools driving that: a day-to-day coding partner, a GitHub Action reviewing pull requests, and a way to turn well-scoped tasks into ready-for-review PRs. One engineer built a skill that pulls company context from Dust mid-session. It is part of a broader move that took AI-written code at Dust from roughly 30% in early 2025 to between 60% and 90% today, depending on the engineer. The transition happened in weeks instead of months. “We’re still figuring out what it means to be a great engineer in this paradigm,” Polu said. “But we’re pushing the envelope of what a small, focused team can ship when AI handles more of the mechanical work and humans focus on the decisions that actually matter.”

“The role of an engineer at Dust is evolving from writing code to directing, reviewing, and orchestrating AI-generated output.”
Stanislas PoluCo-founder and CTO of Dust