Case study | Claude Agent SDK

Duvo automates enterprise operations across legacy systems with Claude

Industry:
Software
Company size:
Startup
Product:
Claude Platform
Location:
EMEA

€2.8M+ in annualized savings

captured in three months for one multi-billion-euro retailer

Eight weeks from first conversation to production deployment

with measured savings, on average

Building agents with the Claude Agent SDK

The Claude Agent SDK is a collection of tools that helps developers build powerful agents on top of Claude Code.

Read more

Duvo builds AI agents that run procurement, supply chain, and category management processes for multi-billion-euro retail and CPG companies. The agents work across every system involved: ERPs, supplier portals, spreadsheets, email, even phone calls. Duvo is built entirely on Claude, using the Agent SDK to orchestrate across workflows, with every API call running under Anthropic’s Zero Data Retention mode.

With Claude, Duvo achieved:

  • €2.8M+ in annualized savings within three months for its customer Rohlik Group, across processes that had never been systematically run
  • Annual supplier negotiations shortened by one month at Rohlik Group, with approximately 80% automated from preparation through contract generation to ERP write-back
  • 40%+ of team capacity freed up on average across enterprise procurement, supply chain, and retail operations by reducing manual work
  • Eight weeks on average from first conversation to production deployment with measured savings
  • Production deployment within days of adopting the Claude Agent SDK

The challenge: The cost of “abandoned work” in enterprise operations

Duvo’s customers have operations teams that know exactly what needs to happen but can’t get to all of it. Buyers manage ordering across SAP, supplier portals, and email. Category managers track commodity prices in spreadsheets they built themselves. Procurement coordinators chase confirmations by copying status between systems. These teams cover the top 20 suppliers and the most urgent issues. But the long tail, hundreds of smaller actions worth millions in aggregate, never get touched.

“The real process lives in people’s heads: which supplier needs chasing, which portal field actually matters, which exception to escalate and which to just fix,” said Marek Paris, co-founder and CPTO at Duvo. “The reason no one has automated these processes before is that the work crosses too many systems.”

The blocker isn’t a missing dashboard. The work spans systems that don’t connect, and no two companies use the same stack. Traditional automation stalls because there are no clean APIs, the IT backlog is years long, and every exception requires judgment. Duvo calls this “abandoned work”: processes worth millions that nobody runs because there aren’t enough hours in the day.

The solution: Selecting Claude for messy, multi-step work

After evaluating multiple model providers, Duvo committed to a single-provider architecture on Claude. The product defaults to Sonnet 4.6, with browser-use agents often using Opus 4.6.

“What set Claude apart was its performance on messy, ambiguous tasks,” explained Tomas Čupr, co-founder and CEO. “Parsing a supplier email that half-confirms a delivery while raising a pricing dispute. Navigating a SAP GUI screen with dozens of fields. Making judgment calls on exceptions without hallucinating business rules.”

Two factors cemented the decision: First, the model’s reasoning depth was especially strong for multi-step work. Second, the developer tooling then closed the gap. MCP, the Agent SDK, and computer use gave Duvo a complete foundation for running agents in production, with structured human-in-the-loop workflows and Zero Data Retention on every API call. Building on a single provider’s stack meant fewer integration seams and a consistent security model across every agent run. “Other providers offer a model. Anthropic offers the infrastructure to run agents in production with the governance enterprises require,” Paris said. “When we saw all of these working together, with Claude’s model quality as the foundation, going all-in was straightforward.”

“When we saw all of these working together, with Claude’s model quality as the foundation, going all-in was straightforward.”
Marek Paris Co-founder and CPTO, Duvo

Agents that cross every system boundary

Duvo’s agents operate these systems through their actual interfaces, not through APIs that may not exist. “Claude’s computer use and MCP integrations are what made this technically possible,” said Ondrej Romancov, Head of Product Engineering. “Before that, the heterogeneity of enterprise stacks was an unsolvable problem for automation.”

A single agent run might log into a supplier portal, extract delivery status for 50 purchase orders, cross-reference against SAP, identify discrepancies, check contract terms, decide whether to escalate or auto-correct, send follow-up emails, and log the outcome—all in one session.

“Before the SDK, critical context disappeared between agent handovers,” Romancov said. “Now we run one capable agent per job with access to all the tools it needs. Context stays intact across the entire operation.”

High-risk actions require human approval. When a human responds, the agent persists that decision for future runs. Over time, the system accumulates the operational judgment that used to exist only in people’s heads.

The outcome: Recovering millions in abandoned work

The results from Rohlik Group, Europe’s leading online grocer with more than €1.5 billion in revenue, illustrate what becomes possible. The retailer tracks thousands of commodity-linked SKUs across five markets. Before Duvo, this happened quarterly at best, often not at all. Duvo now monitors continuously, builds negotiation cases, and initiates supplier outreach. The result: €1.45M in annualized savings in the first week, from continuous price monitoring and automated supplier outreach across 120+ SKUs and 15+ suppliers. Not from a process that was slow, but from one the company had never been able to run. “This is the clearest example of ‘abandoned work’ becoming real value,” Paris said.

“That was one process,” said Olin Novák, CRO at Rohlik Group. “We’re now running dozens.” Across three months, that number grew to €2.8M+ in annualized savings.

Across other Rohlik workflows, promotional setup dropped 65-70%, supplier onboarding chasing fell 50-70%, and supply chain planning moved product availability from 78% to 93% in two weeks. “Not because someone built an integration,” Paris said. “Duvo works through the same screens the team was using. It just doesn’t forget, doesn’t deprioritize, and doesn’t stop at the top 20 suppliers.” Annual supplier negotiations shortened by one month, with approximately 80% of the process automated. Inbound delivery confirmations jumped from 52% to 90%, covering every supplier daily.

With routine execution handled, operations teams can focus on the work their expertise was built for: supplier negotiations, exception strategy, cost optimization, and the judgment calls that require institutional knowledge.

Expansion within accounts happens naturally. Automated ordering surfaces supplier lead-time issues that the returns team can act on. Cost monitoring reveals pricing discrepancies that ordering can prevent upstream. On average, Duvo moves from first conversation to production deployment with measured savings in eight weeks. The team also estimates that 40% of team capacity is freed up on average across enterprise procurement, supply chain, and retail operations by reducing manual work.

Duvo is doubling down on retail and CPG, with manufacturing and logistics next. “There are dozens of high-value operational processes in this industry that have never had a proper system of action,” Paris said. “We wanted to close that gap between knowing what should happen and actually making it happen. Across every transaction, every supplier, every system.”

Introducing Claude Opus 4.6
Introducing Claude Opus 4.6

We’re upgrading our smartest model. The new Claude Opus 4.6 improves on its predecessor’s coding skills. It plans more carefully, sustains agentic tasks for longer, and features a 1M token context window.

“What set Claude apart was its performance on messy, ambiguous tasks.”
Tomas Čupr Co-founder and CEO, Duvo