Case study | Claude Platform

DXC brings Claude to the insurance backbone running billions of policies

Try Claude
Contact sales
Industry:
Insurance
Company size:
Large
Location:
North America
Days to minutes for claims document backlogs,
classified in under a second
8 hours to stand up a regulated benefits calculation,
80% right on the first pass

DXC Technology runs the core systems behind the global insurance industry: 1,100 customers, from carriers to brokers and third-party administrators, run billions of policies on its platforms, which touch between five and seven trillion dollars in annual premiums. Assure is the orchestration platform that ties that portfolio together, and Claude now runs inside every layer of it, from reading claims documents to logging every action an agent takes for regulators.

With Claude, DXC:

  • Cut claims document backlogs from days to minutes, with documents classified in under a second
  • Embeds new regulatory rules in days, work that historically took 12 to 18 months
  • Stood up a working version of a complex, regulated benefits calculation in eight hours, 80% right on the first pass
  • Runs governance by default across Assure: every action logged, traceable, and replayable end to end for regulators
  • Scaled Claude-powered capabilities to thousands of employees across its 14,000-person insurance business
  • Routes work across model tiers, reserving frontier models for hundred-page claims files

The challenge

Choosing the right Claude model

Learn when to use Haiku, Sonnet, or Opus to get better results and stay inside your rate limit. A practical guide to picking the right Claude model.

Choosing the right Claude model
Next

Learn when to use Haiku, Sonnet, or Opus to get better results and stay inside your rate limit. A practical guide to picking the right Claude model.

Next
Choosing the right Claude model

Learn when to use Haiku, Sonnet, or Opus to get better results and stay inside your rate limit. A practical guide to picking the right Claude model.

An industry that runs on judgment and paper

Insurance runs on two decisions. First, underwriting, whether to take a risk and at what price, and second claims, what to pay and when. Together, they are "two decision points which drive 100% of the value this industry creates for its shareholders, its policyholders, and society as a whole," said Bill Pieroni, DXC’s Global AI, Strategy & Growth Executive. Today, Pieroni estimates 70% of those decisions on human judgment rather than structured rules. That judgment has to happen at industrial scale: “For an average carrier, millions of these decisions are made in less than an hour," he said.

That judgment runs on documents. Submissions and claims arrive by email, fax, paper, and phone, requiring manual rekeying or optical character recognition (OCR). The industry sits on four exabytes of data, and Pieroni estimates that less than 15% of it is usable. Before Claude, making sense of those documents took at least 40 to 50% of expert time in claims operations. "Backlogs for claims ran days, exceptions waited, errors compounded," Pieroni said. 

Those backlogs carried real cost. Time is one of the key drivers of claim severity: claims that take longer to settle cost more, even adjusted for type. And a mishandled claim is one of only two reasons customers leave a carrier at all, the other being a price increase of more than 10% in a year. For property and casualty carriers, running 1% margins over the long term, neither is affordable. And that workload runs through DXC: carriers worldwide underwrite, service their books, and settle claims on the company's platforms.

The solution

Claude Platform

Use the Claude API to create new user experiences, products, and ways to work with the most advanced AI models on the market.

Read more
Claude Platform
Next

Use the Claude API to create new user experiences, products, and ways to work with the most advanced AI models on the market.

Next
Claude Platform

Use the Claude API to create new user experiences, products, and ways to work with the most advanced AI models on the market.

Reasoning that holds up in an audit

DXC set its bar before picking a model: governance by default, with every action traceable; production over pilots; a focus on the core, since 25% of an insurer's cost sits in underwriting and 75% in claims; returns measurable decision by decision; and speed to value. Claude cleared it in the evaluations and benchmarks DXC ran to make the call. Commercial claims files can run hundreds of pages, and in testing Claude held context where other models, as Pieroni put it, "just lost the thread." First-pass correctness on complex logic came "far better from the onset," without the retry loops other models needed, and instruction adherence held on DXC's ten-case demo. Explanations came out ready for a compliance officer to sign off on without a translator, which the team found "truly differentiating and a unique moat,” Pieroni said. 

"Claude reasons in language a client can read, defend, and audit," Pieroni explained. "It's a unique differentiator. Claude honors the policies, constraints, and guardrails. Here, the policy is the contract. It's the document. Claude honors that more so than anyone else."

Behavior mattered as much as capability. "Claude does a better job at flagging uncertainty and asks when there's uncertainty rather than guessing," he said. "That type of behavior is what regulated work like insurance demands." On safety, he added: "Anthropic is truly unique in that it engineers safety into the model versus bolting it on as some kind of afterthought." That evaluation settled it: DXC has been building on the Claude Platform for about a year to create Assure, its orchestration platform. Because Assure is API-driven and tied to its existing solution portfolio, clients connect without custom setups.

Claude in every layer of DXC’s Assure platform

Assure gives that reasoning somewhere to run. Document intelligence reads and structures what comes in: a document lands, and Claude classifies its type in under a second. It extracts what matters, the policy, the party, the amount, the date, and flags what a human needs to do. On the underwriting side, the same layer reads the submission, structures the risk, and frames it for the underwriter on an exception basis. Workflow orchestration moves decisions to the right people. Smart apps are purpose-built agents for single jobs, like first notice of loss when an accident is reported, or reserving, setting money aside for a claim, so clients can start small, prove value, and scale. The fourth layer is compliance, built for an industry spanning more than 200 countries and territories.

"Every action is recorded: who decided, what basis, what moment, whether it's a person or the agent," Pieroni said. The Claude-powered agents operate inside set authority levels, and humans own the checkpoints on calls with material, legal, or financial weight, and a regulator can reconstruct any decision end to end: "I need to see every step it took, why it said that." Not every decision needs the same model, either: simple triage runs on lighter tiers, while a hundred-page claim gets routed to a frontier model.

"Claude does a better job at flagging uncertainty and asks when there's uncertainty rather than guessing. That type of behavior is what regulated work like insurance demands."
Bill Pieroni
Global AI, Strategy & Growth Executive, DXC

Next

Next

The outcome

Intake backlogs reduced from days to minutes

For the carriers running claims through DXC's platforms, intake backlogs that ran days are now minutes or less. That speed compounds: faster settlement means lower severity, and their adjusters focus judgment where it matters rather than across everything. Thousands of the 14,000 DXC employees in its insurance business use these capabilities today, and its field development engineers build them with Claude Code.

DXC’s clearest example of advancing AI came through a workers' compensation use case centered on a single number: the pre-injury average weekly earnings, which determines what an injured worker receives while recovering, which averages 52 weeks of gross earnings It is what Pieroni calls, "the number the whole claim rides on,” he said. “It drives every weekly payment that follows. It's highly regulated and it's unforgiving." Projects tend to fall months behind getting the calculation right. "We fed Claude the regulations, the legislation, documented rules, our system algorithms, and our own DXC calculators," Pieroni recalled. "We stood a working SmartApp up in eight hours." At DXC, Smart Apps are purpose-built agents for single jobs, like first notice of loss when an accident is reported. 

The workers’ comp Smart App running on Claude was 80% right on the first pass. The remaining 20% of decision-making went to claims experts, whose review further trained the model. The share of the calculation requiring human judgment has already dropped from 70% to 20% and, in Pieroni's words, eventually "gets whittled to nothing." That loop, to Pieroni, is the point: "Every decision and outcome becomes the signal for the next one."

The hours matter because of who's waiting on them. "These are injured people," Pieroni added. "This is making a real difference. These people need this money. They can't wait for it. It's not about compliance. It's about doing the right thing for the insured."

Regulatory change is getting the same treatment. Across the industry, embedding a new rule has historically taken 12 to 18 months. Claude ingests complex legislation in seconds to minutes, and "stuff that took months now is days," Pieroni said. Speed like that is capacity, and in an industry facing a talent crisis, Pieroni argues carriers "should be clamoring to increase capacity and competency of their workers." His yardstick for where this goes is autonomy. "Right now in the insurance industry, about 1% of decisions are autonomous," he said. "I'm talking no one touches, no one thinks about it. My vision is that it goes to 50%." That would be a fifty-fold jump in a business that makes millions of judgment calls per carrier. And in Pieroni's vision, the friction goes away at the source: regulation itself becomes "living code" that updates itself as the rules change.

"This is making a real difference. These people need this money. They can't wait for it. It's not about compliance. It's about doing the right thing for the insured."
Bill Pieroni
Global AI, Strategy & Growth Executive, DXC