
Claude helps healthcare organizations move faster without sacrificing accuracy, safety, or compliance. Less administrative work, more time with the people you serve.
Read moreElation Health is a clinical electronic health record (EHR) and billing platform for primary care, with more than 46,000 clinical users caring for 24 million patients across 50 states. The company delivers AI-native solutions built for independent practices, direct primary care and concierge clinics, and primary-care-led enterprises.
With Claude, Elation Health:
- Reduced median time to first insight by 61% for chart review
- Doubled usage of the product’s Clinical Insights feature after migrating to Claude
- Simplified prompt engineering by removing workarounds needed for other model providers
The problem
Primary care physicians face an administrative burden that cuts into patient time. Before each visit, clinicians must review dense, longitudinal patient charts—stitching together notes, labs, vitals, medications, and problem lists to reconstruct a patient’s health story. For complex patients with multiple conditions managed over years, this chart prep consumed valuable time that could otherwise be spent on patient care.
Elation’s Clinical Insights feature first launched in September 2025 with another model provider, and already helped clinicians search and summarize chart data, but three challenges limited its effectiveness. Speed was the first barrier: the median time to first results was 26 seconds, too slow for tightly scheduled primary care visits. Trust was the second concern—clinicians needed summaries with clear citations back to source chart data so they could verify every statement at a glance. And the third requirement was fit for regulated healthcare workflows, where models must operate within HIPAA-compliant environments and strict governance frameworks.
“Clinical Insights was built to tackle the hardest part of chart review in primary care, pre-visit prep and in-visit review, when clinicians need instant clarity on what’s changed and why it matters,” said Kyna Fong, CEO & Co-Founder of Elation Health.
Choosing Claude through rigorous evaluation
Elation selected Claude after evaluating it against real primary care workflows and concrete performance targets for chart intelligence inside the EHR. The decision came down to latency, reasoning quality, and safety.
“We chose Claude by Anthropic for the strength of its model and its reputation for responsible AI,” said Fong. “That balance of performance plus trust was a decisive factor.”
Claude also performed well at following complex instructions, essential for supporting physician decision-making while analyzing large amounts of clinical data.
“Claude delivers higher accuracy on chart-based evaluation tasks while operating at a fraction of the latency,” Fong shared. “Claude’s long‑context and instruction‑following performance was strong enough that we didn’t need to re‑engineer our pipeline or extensively rewrite prompts.”
Implementation moved quickly. A small engineering group had Claude wired into internal builds in three days, using existing chart-search and Clinical Insights infrastructure. In several places, Claude’s performance actually let the team simplify prompts and remove workaround logic they’d introduced for other model providers. Elation then rolled the Claude-backed version out to 100% of users over roughly two weeks without disrupting clinician workflows.
“Implementing Claude was a positive, high-leverage experience,” the team noted. “In just 3 days of focused work, we significantly improved the speed and usability of an existing feature, then safely rolled the new experience out while staying true to our clinical-first, safety-conscious approach to AI in primary care.”
The outcome: Claude powers chart-aware clinical intelligence
Claude Haiku 4.5 now exclusively powers Clinical Insights, delivering cited, clinician-controlled summaries of a patient’s health story directly within Elation’s EHR. Before a visit, clinicians can click customizable buttons like “Summarize last three visits” or “search for a condition.” Claude synthesizes the most relevant information—recent assessments, treatment changes, lab trends, vitals, and follow-ups—into a concise summary with citations back to the underlying notes, labs, and problem list entries.
When Elation migrated Clinical Insights to Claude, the median time to start seeing insights dropped by 61%. Combined with streaming responses in the UI, clinicians can now begin reading answers as they generate, connecting the workflow more naturally to a live visit.
The results show up in adoption and clinical workflow. Since Elation launched its clinical AI platform in August 2025, overall adoption of AI tools across the platform has more than tripled among active clinicians. Within that portfolio, Claude-powered Clinical Insights has emerged as the fastest-adopted AI feature, with usage doubling since the Claude migration and weekly prescriber usage steadily trending upwards.
Clinicians report that Clinical Insights helps “cut through the overload of EHR data” by quickly summarizing focused condition management, recent visits, abnormal results, and even suspected but undocumented conditions. Many use custom prompts to pull together clinical events, messages, new results, incomplete care plan items, open care gaps, and outside records into a single, explainable view.
Beyond Clinical Insights, Claude’s Opus 4.5 model is also improving how Elation builds and ships products. The company’s engineers use Claude Code as a supported day-to-day coding assistant for refactors, test generation, and cross-repo changes, helping teams iterate faster while keeping existing review and safety practices in place.
Looking ahead, Elation is exploring how Claude can help reconcile external documents and historical data to keep charts complete with less manual effort. The team is also investigating how Claude can help triage and route inbox messages more efficiently, and is working to surface proactive insights across more parts of the EHR so clinicians can see relevant context without initiating a search each time.
“We see our relationship with Anthropic as a long-term, strategic partnership centered on bringing clinician-focused AI to primary care,” said Fong. “Looking ahead, we expect to deepen collaboration around evaluation frameworks, domain-specific prompting patterns, and emerging model capabilities that can further reduce primary care burden.”
“We chose Claude by Anthropic for the strength of its model and its reputation for responsible AI. That balance of performance plus trust was a decisive factor.”

