Q&A | Claude Code

A conversation with Seth Hain about Epic’s internal AI adoption

Industry:
Healthcare
Company size:
Large
Product:
Claude Code
Location:
North America

195 million

patients globally use MyChart

Over half

of Claude Code usage is from non-developers

The Enterprise AI Transformation Guide for Healthcare & Life Sciences
The Enterprise AI Transformation Guide for Healthcare & Life Sciences

Accelerate your enterprise AI transformation with proven strategies from Anthropic's customers.

Read more
Advancing Claude in healthcare and the life sciences
Advancing Claude in healthcare and the life sciences

Transform healthcare from insight to action

Read more

At Anthropic’s “The Briefing: Enterprise Agents”, leaders from some of the world’s largest organizations shared how they’re scaling AI adoption. One of those leaders was Seth Hain, SVP of R&D at Epic—the healthcare technology company behind MyChart, which is used by over 195 million patients around the world to access lab results, schedule appointments, communicate with their doctors, and more.

Seth sat down with Jonathan Dahlberg, head of Anthropic’s applied AI team, to discuss how Epic is deploying AI, what’s surprised them along the way, and what’s ahead for healthcare in 2026. The following conversation has been edited for length and clarity.

Jonathan Dahlberg, Anthropic: How did AI adoption spread across Epic, internally?

Seth Hain, Epic: It was a very natural progression, because we gave everyone at Epic the ability to explore AI. Pockets of learning would develop. It would often start with an individual, and then their teammates and neighbors. We’re famously an in-person company, and a key part of that is the natural interactions in the break room or hallway—quick ideas traded back and forth. The excitement of something you build over the weekend and show to a colleague generates momentum. We ended up creating internal tools to help people see who was using AI and what they were doing with it, so others could adopt it quickly and try more.

And the pace kept picking up. When you’re using AI personally, you end up having moments of surprise—when you realize what the AI is now capable of. Over the last five or six years, those moments started coming faster and faster, building on each other. Both the core models and the agentic tooling—the layer above the models—are improving. Because we gave everyone the ability to explore AI, everyone saw this happen.

Dahlberg: Over half of your Claude Code usage is from non-developers. What surprised you about that?

Hain: The folks on the ground have the best ideas, so it’s really important for them to have the opportunity to openly explore how AI works. Some of the most exciting things I’ve seen are non-developers taking tools like Claude Code and applying it to their own workflows.

Here’s a great example. One of my friends is a pharmacist at Epic, and he came back with a full prototype of some new pieces of functionality he wanted in MyChart. With AI, he was able to show everyone what he wanted in a whole new, interactive way—going beyond slides or written documentation. And now it’s a quick link that folks are exploring and then iterating on together.

Dahlberg: How do you get people across the company to find the time for exploration?

Hain: It starts with leaders spending time with these tools every day. They need to have that familiarity and sense of where things are developing and then use that to extend time to their employees to explore. We have a Friday afternoon meeting with many of our development leads across the company. We took an entire one of those meetings and said, you need to sit down and experience this for yourself. You need to have that aha moment. And it wasn’t just about those four hours, it was about establishing a foundation for our leadership to continue to iterate.

Dahlberg: How do you build trust in AI in a clinical setting?

Hain: There are multiple layers here. First, clinicians and health systems need to trust that you truly understand their needs. We’ve long required our developers to do immersion—they get on-site, in person. They spend time at the elbow with clinicians and staff to develop an understanding of workflows step by step, where the software fits, where human interactions take place.

And because we work in healthcare, we take “do no harm” seriously. That starts with our own development pipelines. Understanding how we can improve the level of quality of the code as it goes out the door, and how to use new capabilities—like skills and MCP servers—to carry out additional checks we could not do before.

Next, organizations need to be able to evaluate AI before taking it into production, and they need to be able to monitor it on an ongoing basis. Some examples:

  • An early capability we released was a summarization of the medical record, and it included links to the parts of the record where clinicians could go verify. That provided a foundation so that as you move to more agentic capabilities, the organization and the users already have confidence.
  • We have a capability for physicians and nurses to quickly respond to messages from patients. If you have an individual that is a hundred percent of the time using those drafts without any edit, that’s incorrect. And if you have an individual that zero percent of the time is using any of them, that’s also incorrect. So you have to be able to monitor that.

And the user experience needs to continue to adapt. The AI we use today needs to help acclimate folks across healthcare to what is continuing to come. And that’s where a number of us spend a lot of time at the company—helping think about how product design evolves through these different stages, as both the models and the agentic capabilities continue to improve, and helping users be able to activate these tools effectively.

Dahlberg: What skills matter most as this technology evolves?

Hain: Openness to adapting. The people who are moving ahead in leaps and bounds are the ones who are exploring and quickly adapting to what the technology makes possible. When you’re thinking about a medical record moving from the ED up to the back office and then to the patient taking care of themselves as they go home with follow-ups, there’s over a hundred handoffs between individuals just in that type of care. The individual that understands that and has spent time immersed in it is going to be able to guide these tools to create the next generation of software and capabilities.

Dahlberg: Something feels like it’s shifted recently. What’s changed?

Hain: One of the things I’ve noticed both internally as well as with health systems, if you go back 12, 24 months, was that AI was productively helping in segments of a person’s day or segments of a person’s workflow. It would save them time—for example, it would save a physician time in regards to completing their notes based on the conversation in the exam room. Or it would save time for folks at Epic in regards to finding information from some knowledge base. But it was narrow. The result of that was that folks still sort of spent the same total amount of time. They couldn’t insert truly new work into that day.

I think in the last eight to 12 weeks, that has started to shift. Those moments where the human had to jump into the middle have become fewer and fewer. And so now you have this contiguous block where the agents are able to do work and produce a result that somebody can engage with and spend time on. And so I think that’s why it feels qualitatively different now.

One example: we have a team working with customers on operationalizing access to care—making sure patients get scheduled with the right specialist right out of the gate. They built a shared Claude project to have conversations about what was happening across each of their customers. Now, whenever I ask for a status update, I get a link to a Claude conversation that answers the question. It’s functioning as part of the team, not just as an assistant.

Dahlberg: What advice would you give enterprise leaders who are just getting started?

Hain: Leaders need to be spending time in it. If they’re not, that needs to change right now, and not just at work but also personally. The second thing is to really look at your governance processes and make sure you don’t have unnecessary roadblocks.

Imagine an organization saying, “We don’t really give Excel out to our employees—we don’t trust that they have enough understanding of math and stats to be able to use it to analyze data, so we don’t provide it to them.” I think everybody would agree that that’s not going to be a recipe for success long-term. The same goes for AI. Start with leadership, and open the door to exploration.

Dahlberg: What’s ahead for healthcare and AI?

Hain: There is an immediate opportunity for agentic AI to help every patient, clinician, and health system operator. From patients getting their medical questions answered in MyChart, to insights for clinicians at the point of care based on the conversation in the exam room, to increased automation in the back office—all on the same integrated platform. This is moving quickly, with 85% of organizations we work with already using AI in production.

Beyond that, we’re building medical event models internally at Epic—AI trained specifically on real-world health records rather than general web text. And we’re seeing scaling laws apply to these models in the same way they apply to natural language models. There’s so much potential here.

‍

“There is an immediate opportunity for agentic AI to help every patient, clinician, and health system operator.”
Seth Hain SVP of R&D, Epic