Q&A | Claude

How the Epilepsy Foundation uses Claude across the organization

Try Claude
Contact sales
Industry:
Beneficial Deployments
Company size:
Medium
Partner:
AWS
Location:
North America
AWS Imagine grant drafted in a day
Weekly analysis of Sage conversations,
at scale, with Claude
Case Study: The Epilepsy Foundation

The Epilepsy Foundation turns years of expert content into a personal epilepsy assistant with Claude

Read more
Case Study: The Epilepsy Foundation
Next

The Epilepsy Foundation turns years of expert content into a personal epilepsy assistant with Claude

Video caption
Next
Case Study: The Epilepsy Foundation

The Epilepsy Foundation turns years of expert content into a personal epilepsy assistant with Claude

Prev
Next

The Epilepsy Foundation is a nonprofit serving people with epilepsy across the United States, with a mission to ensure that no one faces epilepsy alone. Its public assistant, Sage, is a Claude-powered AI epilepsy assistant that answers only from the Foundation's medically reviewed content. In addition to the assistant, the Foundation has built Claude into how its own teams work. David-Alexandre Jost, its Chief Technology and Innovations Officer, spoke with Anthropic about writing grants, understanding what the community needs at scale, and what he thinks AI should and shouldn't do at a mission-driven nonprofit. 

Anthropic: Sage only answers from content your editorial board has vetted, and it tells someone when it doesn't have an answer rather than guessing. That's a deliberate stance on what AI should do. Where does it come from?

David-Alexandre Jost, Epilepsy Foundation: We made a decision early on to have authoritative content from the start. There is a lot of unreliable information out there. People who are scared go looking for a cure or a treatment and end up on forums and sites no one has checked. So on epilepsy.com, nothing gets published until our editorial board and our marketing team have approved it, and that is exactly why we could ground Sage in that knowledge base. That grounding is the difference between Sage and someone just opening any AI chatbot and prompting it. What surprised us is how far that grounding goes. Sage started showing behaviors we never programmed, and when we dug deeper, we noticed they were baked into the content we had ingested. Our lifestyle articles offer real recommendations, such as how to handle a situation at school or how to make the most of a few minutes with your neurologist. Sage learned to offer that kind of guidance on its own. We do not have to prompt everything into the agent. A lot of it is already in the knowledge base we built.

Anthropic: You also use Sage to understand what your community needs. How does that work since every session is anonymous?

Jost: Because sessions are anonymous, we do not follow people from one visit to the next, which means a lot of the usual analytics simply are not available to us. So I use Claude Opus to write a weekly report on the behaviors we are seeing inside Sage. It has been a real eye-opener, because we can finally do this at scale. I have been running it for about six weeks, and the report gets better each time. The system has learned the kind of data I am looking for, partly because I give it feedback every week on which conversations to focus on. Now I get genuinely useful insights: which conversations to share with the team because they are a great story, and which ones point to a problem on the prompt side where we need to tighten a guardrail.

"Without Claude, I would have likely had to spend 4x as much time on this grant."
David-Alexandre Jost,
Chief Technology and Innovations Officer, The Epilepsy Foundation

Anthropic: What has that weekly read shown you about how people actually use Sage?

Jost: What stood out is how many of our power users treat Sage as a diary. They want it to remember. A lot of people in our community live with cognitive challenges, so a conversation from a few days ago can be genuinely hard to recall, and if Sage can hold onto those details, that matters to them. Right now it can't, because every session starts fresh. That one insight is driving the next version. Our next iteration of this product is Sage Next, which adds authentication and long-term memory, so it can carry something a person shared weeks ago into a later conversation, and even flag a medication risk they might have forgotten to raise with their neurologist.

Anthropic: You bring that same grounding instinct to your own work. The clearest example is the grant you wrote for AWS Imagine. Walk us through it.

Jost: I have been using Claude on a daily basis for about six months, so by the time I sat down to write that grant, it already had all the context of how I work around Sage: how I talk about the technical pieces, how I think about the strategy. Drawing on all of that, I put together a compelling submission in a single day. I could not have done that in a day on my own. Without Claude, I would have likely had to spend 4x as much time on this grant. The value was not only speed. It meant the day went into shaping a strong story about Sage rather than staring at a blank page. There were a lot of lessons in it, and I am taking them back to our core and development teams so more of us can work this way.

Anthropic: What else are you trying to build while piloting Claude across the Foundation?

Jost: The internal rollout of Claude is a trial to see how it fits for adoption across the organization. On the IT side we already have the governance to support it. Where I want to take it next is broader AI fluency. We are planning to use the courses available for nonprofits and teach our core and development teams how to build context in Projects, share that context, and work more collaboratively rather than everyone starting from scratch. The goal is a way of working where you can be confident that what you create with AI is accurate and good enough to share with the community. That is the future I see for the organization: everyone building on the same shared context, whether that is a grant, a piece of content, or the next version of Sage.

Anthropic: You're also making this case beyond the Foundation, at conferences. What are you arguing for?

Jost: We just submitted an abstract to the American Epilepsy Society. If it's accepted, we'll be on a panel in December on how empathy is required when you have a conversational chatbot like Sage, and how important it is to ground it in content you own, with a team behind it that can do the editorial process. I'm also hoping to be on a panel at another conference on the technical side: how you audit the iterative process to get a better chatbot out there, with observability.

Beneficial Deployments

Accelerate the work that matters most

Read more
Beneficial Deployments
Next

Accelerate the work that matters most

Video caption
Next
Beneficial Deployments

Accelerate the work that matters most

"AI helps us do more of the work that matters."
David-Alexandre Jost,
Chief Technology and Innovations Officer, The Epilepsy Foundation

Anthropic: All of this runs on sensitive health information. What lets you keep expanding what AI touches?

Jost: It goes back to why we built our foundation on AWS in the first place. We created an environment that can comply with HIPAA and other requirements, where we decide what personal or health information gets shared and what does not, how it is stored, and whether developers or researchers can access it. That is already baked into the system. For us, it comes down to governance: we know how to store this information, and we know how to share it based on the policies we have set.

Anthropic: Across grants, analysis, and everything you're rolling out, what's the principle you keep coming back to?

Jost: Ground it in what you can stand behind, and keep humans in the loop. Everything we have built with Claude, from Sage to the way I write a grant, starts from content and context we trust. Get that right, and the tools compound. The same context that helped me write one grant in a day can help across the organization once people know how to use it. That is what I want for us: an organization where AI helps us do more of the work that matters, and where we stay confident that what we put in front of our community is valuable and accurate.

Nonprofits

Turn limited resources into lasting impact. Generate grant proposals, track program outcomes, and free your team to focus on serving your community.

Nonprofits
Next

Turn limited resources into lasting impact. Generate grant proposals, track program outcomes, and free your team to focus on serving your community.

Video caption
Next
Nonprofits

Turn limited resources into lasting impact. Generate grant proposals, track program outcomes, and free your team to focus on serving your community.

Prev
Next