Case study | Claude Platform

How eSentire runs expert-level threat investigations at scale with Claude

Industry:
Cybersecurity
Company size:
Medium
Product:
Claude Platform
Partner:
AWS
Location:
North America

99.96% ransomware containment before encryption

more than double the industry average of 44%

120,000+ autonomous investigations in 12 months

each averaging 44 tool calls across endpoint, identity, network, and cloud telemetry

Introducing Claude Opus 4.6
Introducing Claude Opus 4.6

We’re upgrading our smartest model. The new Claude Opus 4.6 improves on its predecessor’s coding skills. It plans more carefully, sustains agentic tasks for longer, and features a 1M token context window.

Building agents with the Claude Agent SDK

The Claude Agent SDK is a collection of tools that helps developers build powerful agents on top of Claude Code.

Read more

eSentire is a managed detection and response (MDR) provider that protects millions of endpoints across thousands of customers worldwide. Its Atlas platform uses Claude to run autonomous threat investigations, analyzing signals across endpoint, identity, network, and cloud telemetry to catch and contain attacks in minutes.

With Claude, eSentire achieved:

  • 99.96% ransomware containment before any file encryption, more than double the industry average of 44%
  • Over 120,000 autonomous investigations across its full customer base in 12 months, each averaging 44 tool calls across endpoint, identity, network, and cloud telemetry
  • Above 90% alignment with top SOC experts in continuous production evaluation, matching or exceeding human analyst performance
  • 6-minute average agentic investigation, where the industry median attacker dwell time is 11 days
  • 41% more confirmed attacks detected per customer after deploying agentic investigations, with overall alert volume down 11%

The challenge: Matching attacker speed without sacrificing depth

AI-powered attacks now run at thousands of requests per second, a pace no human SOC team can match. eSentire needed to investigate live threats across thousands of heterogeneous customer environments, correlating signals across endpoint, identity, network, and cloud layers, and reasoning about attacker intent with incomplete information. The challenge was doing this with the same depth a senior analyst would bring to every signal, not just the ones flagged as critical.

“When attackers can run AI agents that move faster than any human SOC, the only viable response is AI that defends at the same speed and depth,” said Dustin Hillard, CPTO of eSentire. “That’s what we built on Claude.”

The solution: Why eSentire chose Claude for security reasoning

Standard cybersecurity benchmarks had become saturated, with leading models scoring near-perfect, but those benchmarks present defined problems with verifiable answers. eSentire’s production work is fundamentally different: the agent receives a detection event and telemetry sources, but no predefined answer, and has to decide what tools to call, how to interpret contradictory evidence, and what verdict to reach.

When eSentire evaluated multiple models across real-world security scenarios, Claude provided the highest performance for complex security reasoning. Its agentic capabilities excelled at orchestrating multi-tool workflows while maintaining investigative coherence, essential for MDR work, and each successive model generation has improved on that.

“Benchmarks measure whether a model can solve a known problem in a controlled environment,” said Hillard. “We needed Claude to solve unknown problems in live customer environments, thousands of times a day, with expert-level depth on every single one. That’s a fundamentally different challenge, and Opus 4.6 is meeting it.”

How eSentire runs agentic investigations with Claude

eSentire’s Atlas platform runs Claude Opus 4.6 on Amazon Bedrock through Agent SDK in a multi-agent architecture that mirrors the workflow of a senior SOC analyst. Each investigation averages 44 autonomous tool calls: querying threat intelligence, correlating signals across SIEM and endpoint telemetry, analyzing identity activity, reconstructing attacker behavior across process and network data, and connecting findings across workflows. Over 12 months, the platform executed more than 5 million tool calls, representing 468,000 hours of equivalent expert effort, with each call averaging roughly 5 minutes of analyst work.

Each case follows a structured analytical workflow that would take a senior analyst hours to replicate manually, with multiple sub-agents collaborating on each case.

Where this shows up most clearly is in ambiguous cases. An identity compromise where the attacker’s activity overlaps with a legitimate user’s normal behavior requires the agent to weigh timing, geography, user agent strings, and email forwarding rules before making a judgment call. Opus 4.6 consistently handles these cases at a level that matches eSentire’s best human investigators. And it has to reason effectively across 3,600+ distinct investigation workflows spanning every major EDR, SIEM, and identity platform.

After deploying agentic analysis, eSentire detected 41% more confirmed attacks per customer while reducing overall alert volume by 11%. More real threats caught, less noise. Senior analysts review and act on every critical finding, providing a trust layer that automation alone doesn’t provide. The AI analyzes at depth on every signal, freeing the human team to focus on the judgment calls that matter most: customer engagement, containment decisions, and remediation strategy.

“Before agentic investigations, we had to choose between depth and speed,” said Hillard. “Now every investigation gets the deep analytical rigor our best experts would apply. That’s what changes outcomes.”

The outcome: Measurable containment at production scale

eSentire measures this rigor through continuous production evaluation: senior SOC experts independently review a sample of the same cases the agent has investigated, and alignment is measured across dimensions like whether compromise occurred, severity classification, and recommended response. Across more than 500 adjudicated outcomes, Claude consistently achieves above 90% alignment with senior experts on the final verdict. When compared against junior analysts using the same methodology, the agent outperforms them.

Across 12 months of production, the results are concrete. Of nearly 10,000 escalated incidents across more than 1,400 customers:

  • 31% were blocked before execution,
  • 18% were attempted attacks that failed,
  • 36% were identity compromises detected and remediated before attackers accessed business data, and
  • 14% were device compromises where the SOC detected activity, isolated the host, and drove remediation.

Across nearly two million protected endpoints, attackers achieved lateral movement to a second device in fewer than 0.5% of incidents. Ransomware encrypted files in less than 0.04%. Every one of those cases was detected. The question was never whether the attack was found, but how fast it could be stopped. For context, the global median attacker dwell time is 11 days, and only 44% of ransomware attacks industry-wide are stopped before encryption.

Looking ahead

The platform is expanding to ingest and respond across any security technology a customer runs, regardless of vendor stack. Each new integration deepens both the investigative context and the response capabilities available to every investigation.

“We’re building a platform where every security signal, regardless of vendor, gets the same depth of analysis and quality of outcome,” Hillard said. As the threat landscape accelerates, eSentire’s bet is that depth and speed aren’t a tradeoff anymore.

‍

“We needed Claude to solve unknown problems in live customer environments, thousands of times a day. That’s a fundamentally different challenge, and Opus 4.6 is meeting it.”
Dustin Hillard CPTO, eSentire