Case Study

etoro rebuilds its apps, agents, and brand with Claude

Industry:
Financial services
Company size:
Large
Product:
Claude Code
Location:
EMEA

Months, not years

for a full rebuild of the etoro mobile app

100%

of etoro Edge’s code written by AI, overseen by engineers

Millions of people across 75 countries use etoro, a multi-asset social trading and investing platform built to open up the global markets. Using one etoro account, customers get access to trading, investing, wealth management, and neo-banking. In 2026, etoro rebuilt its mobile app and built a new desktop platform for active traders largely with Claude, then carried the same way of working into its internal agents and its brand.

With Claude, etoro:

  • Rebuilt its entire mobile app on a modern React Native stack in months instead of years, with most of the new code written with Claude Opus 4.8
  • Launched etoro Edge, a pro-grade desktop platform for active traders, with all of its code written by AI and every change overseen by engineers
  • Put more than 20 of its own agents, built on Claude Code, to work across architecture, IT operations, DevOps, banking, finance, and marketing
  • Launched its “Know better” rebrand in ten weeks versus 6+ months, using Claude for research and strategy and Claude Design to build pages and components in Figma

The challenge

An AI-first roadmap on a conventional build timeline

etoro had ambitious plans for 2026. The company set out to rebuild its mobile app, launch a pro desktop platform for active traders, open an App Store to outside developers, and carry a new brand across the world. Every piece had to work across trading, investing, wealth management, and neo-banking, and hold up to regulators in multiple markets. “The ambition is not to build a trading app with AI added to it,” said Yoni Assia, etoro’s founder and CEO. “It is to build an intelligent financial ecosystem where people can access the tools and capabilities they need in one place.”

On a conventional schedule, that plan would have taken years. etoro’s original app represented roughly 500 years of engineering work, and a rebrand at that scale typically takes well over a year. etoro has built its business on arriving early, as exemplified by their early moves in social investing and crypto, and a multi-year build would have meant arriving late to AI.

The bottleneck showed up early. After Assia began running his own fleet of Claude agents in January, non-developers using the same agents were shipping working prototypes faster than the engineering team could review them. The hard part was now turning those ideas into reviewed, compliant product at the pace the plan required.

The solution

Claude Opus to build, Claude Code at the center of every agent

etoro’s engineers made the first call in January 2026. “We realized that Opus was good enough to do a big part of the initial building process,” said Assia. The team selected Claude Opus 4.6 and Claude Opus 4.8, working through Claude Code, to write most of the new mobile app. What set Claude Opus apart was judgment. “We feel it has the best taste and decision-making capabilities,” Assia added.

The same reasoning shaped how etoro rebuilt its internal agents. Its first fleet ran on an open-source framework, and that experience showed the team where the hard work sits. “Being early taught us the hard truth: the demo is easy, the loop is everything,” the team explained. So etoro put Claude Code at the center of every agent rather than maintaining that loop itself. “The engine is Anthropic’s full-time job, and it improves every week,” Assia noted. That left etoro’s engineers to build what only they could: how agents route work, delegate to each other, judge their own output, and stay safe.

Code merges through human review, automated code review checks each pull request for gaps against the spec, and agent changes run through a gated lane so nothing takes effect without approval. New agents pass the same gate. Each is code in etoro’s repository, so the engineering team signs off through a pull request that must pass CI, and every production deploy also needs agents to test the release. What an agent learns stays more fluid, because its memory changes as it works. The team is direct about what that process catches. Claude is “sometimes confidently wrong about our own conventions,” Assia acknowledged, and tests, code review, and staged rollouts catch those slips before they ship.

A replacement app in months, and a pro platform by July

The mobile rebuild moved etoro’s app onto a modern React Native stack, and a small hybrid team of engineers and Claude shipped the complete replacement on time. Assia called it the best app etoro has built. “Engineers spend their day directing and reviewing instead of typing,” he said, “and we were able to do a full rebuild in months instead of years.”

etoro Edge took the approach further. Edge is a customisable desktop workspace that brings market monitoring, research, trading, and portfolio management together for active traders, and the team let agents start it. “We ran a process where agents built the whole skeleton of the app autonomously for one week,” Assia explained, “before we (aided by our agents) took over and refined it.” Three engineers and Claude then carried Edge through thousands of commits from May to its July launch. According to etoro, AI wrote all of Edge’s code, with engineers overseeing every change, and a platform like Edge would once have taken more than a year to build.

Twenty agents across the company

The platform behind etoro’s internal agents shows the same change in what a small team can build. One engineer, pair-programming with Claude, took it from the first line of code to company-wide production in ten weeks, shipping ten releases in nineteen days at peak. Before Claude, this would have taken years. More than 20 agents now work alongside architects, IT operations, DevOps, banking, finance, and marketing, each with its own identity, memory, and sealed environment. That separation is what lets a regulated company trust them. “The neo-banking agent and the marketing agent can’t touch each other’s world, by architecture, not by promise,” as Assia put it.

Know better, built the same way

etoro applied the same approach to how it looks and sounds. Selling an AI-first product, in etoro’s view, only works if the company uses AI on its own work too. The “Know better” rebrand had to cover more than 22 websites and the localized work beneath them, compliant in every territory. With brand-implementation partner Curious Endeavor, etoro’s teams ran the research and strategy on custom methods built with Claude, then the full implementation through Claude Design.

Compliance became part of how the work gets made instead of a final legal pass. “What would normally take many months went from nothing to a working operation in about ten weeks,” Assia said. “AI didn’t replace anyone. It gave etoro’s marketing team better tools.”

“Claude is changing more than how quickly we write code,”
Yoni Assia CEO, etoro

The outcome

A full rebuild in months instead of years

etoro rebuilt its mobile app in months rather than years, three engineers with Claude took Edge from a one-week, agent-built skeleton to a July launch, and the rebrand launched across more than 22 sites in ten weeks. Edge usage has grown every month since launch.

When etoro’s software architects needed 577 repositories mapped to business domains and owners, their agent did the mapping, built a verification program, and messaged each architect to review the results. When a team asked for a capability that didn’t exist yet, the agent shipped it the same day, and the first automated monitoring sweep flagged 25 hidden issues before a single user noticed them. Before the agents, production issues surfaced through customer reports or manual log checks. Now agents watch the logs and every release, and most of what they find is fixed within hours.

AI now sits at the center of how fixes reach traders. AutoBuilder takes a Jira ticket to a shipped feature, and AutoFix picks up bugs in the new mobile app and resolves them unattended. According to etoro, bug fixing is 19 times faster, 2.5 hours against 48, and the most requested fixes reach users’ phones in one to five days. Traders on Edge report bugs from inside the platform, and most fixes land within a day. When a fix goes live, Edge asks the trader whether it worked, and nearly all say yes. Since February, etoro has delivered more than 450 features and 6,000 major code changes.

Assia’s advice to engineers who think their codebase is too old or too regulated is to start small. “Start with one real bottleneck,” he explained. “Give Claude the relevant context, ask it to map the system, propose changes and write tests, then let engineers review, approve and own the result.”

He sees the rebuild as a beginning. “Claude is changing more than how quickly we write code,” he added. “It is changing how quickly we can learn, build and turn an idea into something real for our users.”

“We feel Claude has the best taste and decision-making capabilities,”
Yoni Assia CEO, etoro