Case study | Claude Platform

Eve Legal helps plaintiff law firms settle cases 60 days faster with Claude

Industry:
Legal
Company size:
Startup
Location:
North America

60 days faster settlement times

for firms on Eve

Cut engineering triage from three hours to minutes

with its internal Claude-powered developer tool

Eve Legal is an AI-native platform for plaintiff-side law firms. Roughly two years after launch, over 1,700 firms run on the platform, 500 of them added this quarter alone. Claude runs the platform's heaviest workflows: analyzing a firm's operations and lawyer performance, dissecting case files that stretch to 70,000 pages, and drafting demand letters in each firm's house style. It also monitors thousands of cases across a firm each night, deploying agents based on the findings.

  • Settle cases up to 60 days faster
  • Increase settlement values by up to 30%
  • Take on up to 30 additional cases per lawyer per year
  • Turn case files of 2,000 to 100,000 pages into legal work output automatically
  • Process 12.5 million documents a month
  • Answer, prioritize, and sign potential clients automatically with voice agents
  • Cut engineering triage from three hours to minutes with Wall-E, its internal Claude-powered developer tool

The challenge

Contingency law runs on hours nobody bills

Most plaintiff firms don't work on retainer. They typically take cases on contingency and get paid only when a case settles, so every hour spent on manual casework is an hour the firm absorbs itself until an outcome. The casework can often be demanding. For example, for personal injury attorneys, a single case file arrives as anywhere from 2,000 to 100,000 pages of unstructured records, which a paralegal previously analyzed line by line to build a medical chronology. It includes the ledger of a client’s injuries, the treatment timeline, what it cost, and what came after, all before any can go out.

That labor puts a hard ceiling on how many cases a firm can take, and clients’ cases that don't justify the hours often go unrepresented. Software previously built for the industry typically focused on tracking the labor as opposed to actually taking on the labor. Eve was started to take on all of the heavy manual labor that the legal profession entails," said Jay Madheswaran, CEO & Co-Founder of Eve.

Claude for Statrtups
Claude for Statrtups

Join the founders building on Claude. Access community and resources to accelerate your growth.

Read more

The solution

A 400-suite benchmark where Claude keeps coming out on top

For Eve, taking on that labor started with a decision about how central AI would be. "We went all-in on AI from the start," Madheswaran said. "It's not, 'How can an attorney work with AI to do this task?' Instead, Eve created a new world where attorneys ask, 'What work do I need to approve that Eve has already done for me?'"

Eve evaluates model candidates against a proprietary benchmark it calls PlaintiffBench: around 420 test suites run against every model the company uses. "We are only willing to move forward on a model when we have confidence in those benchmarks," said Matt Noe, Co-founder and Chief Product Officer.

Claude Opus 4.8 is the production default for the platform's most complex work. Injury cases hinge on timelines, so a model has to reason precisely about when treatments happened and in what order; Noe names Claude's temporal reasoning as the standout. Accuracy across enormous records matters just as much. "Faithfulness and grounding on long documents is another dimension where we measure models, and Claude always stands at the top," Noe noted.

Firms hand Eve their document templates, noting that Eve’s drafts must sound like the firm wrote them. "We found Claude models, in particular Opus, really give us the style adherence of the law firm," Noe said. "It's very personalized to the lawyer's style of writing." Eve routes its hardest scenarios and long, multi-turn tasks to Claude Opus, and uses Claude Sonnet for lighter extraction work.

One custom harness, routing traffic across three clouds

Inside Eve, those models carry a case through its entire lifecycle. When a new document lands, Claude classifies it, triggers the right workflow, extracts its contents, and builds it into the chronology and downstream drafts, all of which lawyers work with conversationally, chatting with their cases directly inside Eve. Claude also works at the top of the funnel: Eve transcribes calls coming into a firm's call center and scores each one, so intake teams know immediately which cases they can genuinely help with. These workflows earned their autonomy about a year ago, when Eve moved the whole system from a retrieval-augmented generation (RAG) architecture to an agentic one.

Eve built the infrastructure around the models itself. The harness reaches Claude through three routes, the native Claude Platform, Amazon Bedrock, and Google Cloud, switching between them automatically so workflows keep running as the company grows. The same engineering care goes to the output itself. "The work product that plaintiff lawyers ship has to have really high quality," Noe noted. "We really take pride in delivering that quality of product work for them that they can put in front of their clients."

Eve turns the same tooling on itself, building Claude Code into every engineering workflow, including Wall-E, its internal developer productivity system. When a support ticket or production incident hits Slack, Wall-E spins up an isolated environment where Claude agent loops debug the issue and open a merge request, cutting triage from three to four hours down to minutes. Even the finance team runs on it: Claude-built dashboards flag when the cost of a workflow, like writing a demand draft, creeps up week over week.

Choosing the right Claude model
Choosing the right Claude model

Learn when to use Haiku, Sonnet, or Opus to get better results and stay inside your rate limit. A practical guide to picking the right Claude model.

"Faithfulness and grounding on long documents is another dimension where we measure models, and Claude always stands at the top."
Matt Noe,Co-founder and Chief Product Officer, Eve

The outcome

Two months faster to settlement

Firms on Eve settle cases up to 60 days faster, case life cycles run 50% faster, and settlement values are up 30% across customers. "Even the best lawyers at a firm are like, 'Oh, wait, I missed this,'" he said. The gains compound overnight. "You're creating agents powered by Claude that are taking on the work while you are sleeping," Madheswaran explained, "so that when you wake up, you're approving legal work that has been done overnight."

The platform processes more than 12.5 million documents a month. The capacity Eve frees up lets lawyers, in Madheswaran’s words, "get back to practicing law." Firms take on up to 30 additional cases per lawyer per year across personal injury, immigration, and labor and employment. At a firm of 100 or 1,000 people, that compounds into thousands more people represented than before. That reclaimed time goes to the clients themselves. "Eve’s taking on those tasks so that they can actually deal with the human element of what is oftentimes the worst thing that's ever happened to a client," Madheswaran said. "It's nice when altruism and a business model work hand in hand."

None of it is left to chance: a dedicated AI outcomes team guides every new firm through its first 90 days, automating 80% of the work the firm previously did manually. Last month, Eve expanded from managing cases to optimizing firms: attorney workloads, case prioritization, and revenue projections. Next on the roadmap are deeper agentic workflows, multi-step drafting, and agents that learn from a firm's feedback on everything from writing style to case strategy. "Personalizing it per case, per lawyer, and per organization," Noe said. "Those are all the areas where we are pushing towards."

"When you wake up, you're approving legal work that has been done overnight."
Jay Madheswaran, CEO & Co-Founder of Eve
Eve Legal Claude Platform (API) case study | Claude by Anthropic