Case study | Claude Platform

Factory is building Droids for software engineering with Claude

Industry:
Software
Company size:
Small
Product:
Claude Platform
Location:
North America

550,000 hours

of development time saved

20% reduction

in development cycle time

Factory uses Claude to power autonomous droids that streamline software development for enterprises, saving customers over 500,000 engineering hours and millions of dollars across each step of the software development lifecycle.

  • 550,000 hours of development time saved across customers
  • Reduced development cycle time 20%
  • 3x reduction in code churn

Automating labor-intensive coding tasks

Factory, founded in 2023, is on a mission to bring autonomy to software engineering. The company builds AI-powered systems called “Droids” that automate labor-intensive tasks throughout the software development lifecycle. These Droids can handle everything from code review and documentation to end-to-end coding tasks like refactors, migrations, and feature requests.

“As software is built and companies grow, organizational structure and engineering practices become inconsistent. It leads to bottlenecks and slowdowns,” explains Eno Reyes, CTO and Co-Founder at Factory. “There really wasn’t any one tool or system that could handle the ambiguity required to navigate the entire software lifecycle, especially one that scaled with the organization.”

Factory’s solution is to create autonomous systems that can understand and navigate the complexities of large-scale software development. Their Droids use AI to analyze codebases, make decisions, and execute tasks with minimal human intervention.

Building agentic AI systems with Claude

To create these autonomous systems, Factory needed AI models capable of complex reasoning, planning, and decision-making. They found their solution in the Claude 3 model family.

“We’re trying to model human cognition,” says Reyes. “We need systems that are agentic in nature. They have to have planning, subgoal decomposition, reflection on failure, refinement of tasks as they act. They need memory, both short-term and long-term. They need to be able to retrieve information and use tools. Anthropic and Claude have consistently delivered what we need to get there.”

Factory uses Claude 3 Opus for tasks requiring heavy reasoning and complex decision-making. For high-volume tasks that still require good reasoning but need to be very fast, they employ Claude 3 Haiku. This combination allows Factory to create AI systems that can handle the ambiguity and complexity inherent in large-scale software development.

The Claude 3 model family is best-in-class for agentic engineering tasks. Claude 3 Opus outperformed comparable models by a fair margin across a variety of our internally-developed benchmarks for software engineering. In addition, Claude 3 Haiku delivered the most impressive combination of performance and speed in its class.

— Eno Reyes, CTO and Co-Founder at Factory

Streamlining development for enterprise customers

Factory’s Droids are already making a significant impact for their enterprise customers. The company typically works with organizations that have hundreds to thousands of engineers.

One of their key products is the Review Droid, which automates the code review process. When deployed, it analyzes pull requests, provides contextualization, leaves inline comments, and helps other reviewers understand the changes. Another product, the Code Droid, can take a ticket from a project management system like Jira or Linear, work on the task, and create a pull request to implement the requested feature or fix.

App screen from the Factory platform

Both of these Droids, which are powered by Claude, dramatically reduce the time engineers spend on routine tasks—enabling engineers to focus on higher-level problem-solving and new opportunities. Factory estimates that across all their customers, they’ve saved approximately 550,000 hours of development time. On average, each organization saves about 2,300 hours, which translates to a 20% reduction in development cycle time.

Pushing the boundaries of AI in software development

Factory’s use of Claude goes beyond simple task automation. They’re developing sophisticated systems that can handle complex, multi-step processes in software development.

This focus allows Factory to create AI systems that can handle the immense complexity and variability of real-world software development tasks. Their systems can plan, break down problems into sub-steps, and make decisions at each stage of the process.

App screen on software development lifecycle

Factory’s commitment to advancing the state of the art in AI-powered software development is evident in their recent technical report, where their Code Droid—which is powered in part by Claude—delivers state of the art performance on software engineering benchmarks.

Looking to the future

Factory continues to grow and refine their AI-powered droids. Their plans include both deepening the skillset for existing droids while also further transforming the software engineering landscape.

With their innovative use of LLMs and their focus on solving real-world problems for enterprise customers, Factory is well-positioned to lead the way in bringing true autonomy to software engineering.