Case study | Claude Platform

Figma transforms ideas into interactive software with Claude

Industry:
Software
Company size:
Large
Product:
Claude Platform
Location:
North America

Working prototypes in minutes

Designers, developers, and product managers create prototypes or apps without writing code

Claude Opus 4.6

generates complex, interactive apps and prototypes in Figma Make

Introducing Claude Opus 4.6
Introducing Claude Opus 4.6

We’re upgrading our smartest model. The new Claude Opus 4.6 improves on its predecessor’s coding skills. It plans more carefully, sustains agentic tasks for longer, and features a 1M token context window.

Claude Code

Anthropic's agentic coding tool. Claude Code understands your codebase, edits files, runs commands, and helps you ship faster.

Read more (opens in new tab)

Figma is the collaborative design and development platform where teams create digital products—from initial concepts to shipped experiences. With Claude powering Figma Make, Figma enables teams to quickly transform ideas and static mockups into fully functional, interactive software, accelerating the journey from imagination to reality.

Key results with Claude

  • Designers, developers, and product managers create working prototypes or apps in minutes—without writing code
  • Teams explore more design and product ideas by automating time consuming tasks
  • Non-designers can now visualize ideas, bringing more people into the design process
  • Claude Sonnet consistently delivered on code quality, design intent, and speed
Holly Li, product manager for Figma Make

The evolution of design

Figma recognized that the role of design is rapidly evolving with AI. As the leading design platform, they saw an opportunity to help designers expand their creative impact—enabling them to bring designs to life—while inviting more people into the design process.

AI unlocks a new way to quickly visualize design ideas and turn static mocks into interactive experiences with a simple prompt. By bringing this capability to Figma, teams can explore many different directions without manually creating prototypes or writing code.

This evolution also aligned with broader industry shifts. Alex Mullans, a product manager at Figma, noted, “The traditional handoff between design and development creates friction. There’s back-and-forth where the developer returns saying ‘here’s what I built,’ and it doesn’t match the original vision.” Figma’s collaborative platform brings design and development closer together to maintain craft and quality throughout the entire process.

Choosing Claude for technical prowess and design sensibility

When evaluating AI models, Figma sought a solution that could generate high-quality code while understanding design intent and aesthetics.

Mullans described their evaluation process, saying, “We regularly evaluate various models. Claude consistently delivers the right combination of speed, accuracy, and understanding user intent.”

Claude’s design sensibility also sets it apart, the team shared. An engineer for Figma Make explained: “Before Anthropic came around, you saw these AI models were intelligent, but they definitely lacked taste, they lacked character. You would ask them to generate a design and the design would come out rather flat. And then Anthropic came around and now we have both intelligent models and models with taste.”

Holly Li, product manager for Figma Make, had firsthand experience with Claude’s capabilities. “I spent 30 hours teaching myself React to build my website. With Claude, I refactored and improved all that code in a single day, adding features I’d always wanted but couldn’t implement myself.”

The team identified Claude Sonnet as their breakthrough moment—the point when code generation became good enough to enable their vision for Figma Make.

Alex Mullans, a product manager at Figma

Interactivity via natural language

Figma integrated Claude into two transformative products that turn ideas into code-backed software. The first allows designers working in Figma Sites to add interactivity to existing website designs by describing what they want—selecting elements and typing natural language prompts like “add a hover effect that tilts when my mouse is over it.” Claude quickly generates high-quality code while preserving the details of the original design.

The second product, Figma Make, creates interactive prototypes or apps from descriptions or existing Figma designs. As Li explained: “Figma Make is a way to go from idea to real software. You can either start from scratch or start with an existing design that you’ve created in Figma.” Users can type a prompt describing what they want, or copy their pixel-perfect mockups from Figma Design, and Claude transforms them into fully functional prototypes with complex logic, animations, and responsive behaviors.

Li articulated their design philosophy, saying, “AI should meet designers where they are. If you’ve already crafted the perfect design, you shouldn’t have to start over. Claude adds the interactivity while respecting every pixel you’ve placed.”

The team saw remarkable improvements with each Claude update. Li shared, “A prompt now generates sophisticated designs with gradients, varied typography, and thoughtful motion. One of our designers even said ‘Claude is so good, I want to cry.’”

New models accelerate the vision

The Figma team stays on the cutting edge, constantly testing the latest Claude models.

“Sonnet 4.5 is a very impressive model,” said Dylan Field, Figma CEO. “We’re very impressed so far with how much it can plan ahead, and also how much it can reason about complex codebases.” Field explained how the model has transformed Figma designs into functional code. He highlighted the improved round-trip workflow between Figma Design and Make—copying designs in, generating working prototypes, then bringing them into the design canvas to iterate further and compare explorations side-by-side. “We had no idea how much better this round trip would get with Sonnet 4.5... it’s been a very happy surprise,” he noted. Field called the experience “a joy to play with,” adding that the model “has already really shown quite a difference” in Figma Make’s capabilities.

Figma also introduced an experimental models setting, giving users access to the latest releases—including the new Claude Opus 4.6—as soon as they’re available in Figma Make. “Claude Opus 4.6 generates complex, interactive apps and prototypes in Figma Make with an impressive creative range,” said Loredana Crisan, Chief Design Officer at Figma. “The model translates detailed designs and multi-layered tasks into code on the first try, making it a powerful starting point for teams to explore and build ideas.” The experimental setting lets teams push the boundaries with new capabilities as Claude continues to evolve.

Every new model release unlocks new possibilities for what teams can create. Field shared, “As AI models get better, Figma gets better.”

Making design and software creation accessible to everyone

By lowering technical barriers, Claude enables all kinds of Figma users to validate ideas faster, explore more creative directions, and bring diverse perspectives into the product development process.

Speed transforms what’s possible. Li illustrated this with her own experience, saying, “I prototyped a new product flow with Figma Make in five minutes. Before, that would have been literally impossible for me to do alone as a product manager without design and engineering support.”

This acceleration enables entirely new workflows. Early users have shared compelling examples: one designer pitched a VC on a startup idea by prototyping it over a weekend using Figma Make, impressing the investor with a fully functional demo. Another user used Make to bring a long-shelved concept to life—turning it interactive finally got the company talking about it again.

Beyond individual productivity, Claude also democratizes who can contribute to product development. Mullans observed, “Product managers who think in spreadsheets and data tables can now create visual prototypes to communicate their ideas. Engineers can quickly mock up interfaces without spending time with CSS. Everyone across the organization can contribute more effectively to the design process.”

The shift goes deeper than tools—it’s changing how teams approach product development. Now, engineers can design, product managers can prototype, and designers can ship software. Figma Make is blurring the boundaries between different roles, helping everyone visualize an idea, participate in the design process, and bring a product to life.

“Claude Opus 4.6 generates complex, interactive apps and prototypes in Figma Make with an impressive creative range.”
Loredana Crisan Chief Design Officer, Figma