Case Study

Firecrawl turns private AI sessions into shared team work with Claude Tag

Industry:
Software
Company size:
Startup
Product:
Claude Tag
Location:
North America

770+

pull requests opened through Claude Tag since late June

80%

of pull requests reviewed and merged

Firecrawl helps more than 1.5 million users pull information from the live web into the AI tools they already work in, and its customers include Replit, Zapier and Retell. Its Alexandria library gives AI agents a single API for official data providers, Firecrawl’s own indexes and the live web. Firecrawl’s own team of about 45 tags Claude into the Slack threads where its work already happens, through Claude Tag, Anthropic’s agent for team channels.

With Claude, Firecrawl:

  • Opened 770+ pull requests through Claude Tag since late June 2026 and merged 620 of them, about 80%
  • Went from a screenshot of a layout bug to a tested pull request in 9 minutes 30 seconds, then reviewed and merged it in under 18 minutes
  • Took a support-tool change from first request to merged pull request in about three hours, with a teammate’s test and an edge-case fix in the same thread

The challenge

AI work stuck in one person’s session

Before Claude Tag, Firecrawl’s engineers worked in Claude Code, teammates ran their own Claude chats, and in January the company built a Claude-powered bot for its support system. Most of that work happened in sessions only one person could see, so the weak point was the handoff. “Someone could investigate a problem with AI, but the rest of the team saw only the answer or the pull request they chose to share,” said Eric Ciarla, cofounder and Chief Growth Officer at Firecrawl. Whoever picked up the work next had to rebuild the background, assumptions and failed attempts still sitting in the first person’s session.

Support felt the cost most, because one customer question can need code knowledge, account context and product history, often pulling several people in. Each time, an engineer had to stop and reconstruct the problem before work on an answer could start, and support’s own requests for better internal tools added one more handoff before a customer got an answer.

The solution

Claude where the team already talks

In late June, Firecrawl began moving work from its own bot to Claude Tag one workflow at a time. Claude Tag reads the whole Slack thread and posts its work back into it, where the team can see and steer it, which Firecrawl’s bot couldn’t do. Firecrawl also doesn’t have to maintain the sandboxes Claude Tag runs in, and it now keeps its own bot only for jobs wired into its support system. Firecrawl moved Claude Tag from Claude Opus 5 to Claude Opus 5.5, with its 1M-token context window, within two days of its September release, because it is faster, does better work and costs less to run.

The rollout began in the support and engineering channels and in the channel for Firebrain, Firecrawl’s internal collection of company knowledge, skills and tools. The team then connected GitHub and read-only BigQuery analytics. Each channel carries its own shared instructions and tool access, so a new teammate can tag Claude with no local setup.

“Claude posts its investigations and progress as an agent in the thread, which helps people see what it did and what still needs review,” Ciarla explained.

One thread from screenshot to merge

On September 15, Ciarla posted a screenshot in #ai-engineers showing divider lines spilling into Firecrawl’s navigation and tagged @Claude. Claude traced the problem to four settings cards and had a pull request up 9 minutes 30 seconds later with 127 unit tests passing. Because the live page sat behind a login, it reported that it had checked the layout on an isolated copy, so Ciarla knew what was still unverified. He reviewed and merged the fix less than 18 minutes after posting the screenshot.

The thread works for requests from outside engineering too. Micah Stairs, Head of Support Engineering, asked Claude for a way to look up teams by their slug, a short text identifier, in his team’s admin panel, and Gaurav Chadha, a Developer Support Engineer, tested the pull request. Chadha found that generated default slugs needed to work too, and Claude updated the same pull request. The change merged about three hours after the first request, all in one conversation.

The thread also keeps wrong turns visible. In Firecrawl’s agent product, a follow-up question was showing the previous answer’s results table. Claude first blamed how the frontend polled for results, while flagging the server as a possibility. When Claude tested its own fix, the bug was still there, so it kept looking and found the real cause in the agent’s backend sandbox, which saved files one folder too deep. Its nine-line fix passed all four production QA checks, and the team closed the frontend pull request instead of shipping a fix that wouldn’t have worked.

“A teammate can start an investigation in Slack and leave the working context visible for someone else to steer. The AI session can become part of a team handoff.”
Eric Ciarla Cofounder and Chief Growth Officer, Firecrawl

The outcome

Investigations the whole team can steer

Since late June, Claude has opened 773 pull requests through Claude Tag, and as of November 5 the team had reviewed and merged 620 of them. For a company of about 40 people, that averages more than 30 merged changes a week, and the pace is growing: in October alone, Claude opened 310 pull requests through Claude Tag and the team merged 252.

Work also moves between people differently: support engineers now take their own tool requests to a merged fix in a single thread. “A teammate can start an investigation in Slack and leave the working context visible for someone else to steer,” Ciarla said. “The AI session can become part of a team handoff.”

Next, the team is building more systematic pull request testing. “I would like to extend the workflows that help across the company, from gathering research to preparing launch material and answering questions about our data,” he noted.

“One person can request a change, another can identify an edge case and Claude can update the same pull request in the same conversation.”
Eric Ciarla Cofounder and Chief Growth Officer, Firecrawl