Case study | Claude Platform

Fountain accelerates frontline workforce hiring and management with Claude

Industry:
Recruiting
Company size:
Small
Product:
Claude Platform
Location:
North America

50% reduction

in manual screening effort

72 hours

to fully staff new fulfillment center

Fountain, a frontline workforce management platform, has partnered with Anthropic to co-create an industry first, AI-native Frontline Operating System. This collaboration enables customers like Clear, Sweetgreen, and others to leverage Claude’s AI capabilities for automating high-volume hiring, streamlining onboarding, and improving retention for their frontline workers.

With Claude, Fountain:

  • 50% reduction in manual screening effort
  • 30–40% time savings on onboarding workflows
  • 2x increase in candidate conversion rates with AI-enabled workflows
  • A decrease in HR support tickets by 30% for customers
  • Helped one major logistics customer fully staff a new fulfillment center in under 72 hours

Solving the frontline workforce challenge

Companies across retail, logistics, hospitality, and healthcare face unprecedented challenges managing their frontline workforce. Traditional hiring processes struggle with the volume and speed required to staff these operations, while manual screening, onboarding and support tasks consume massive HR resources.

ā€œFountain set out to reduce the manual effort required to screen, onboard, and support high volumes of frontline workers,ā€ explained Salim Jernite, Chief Product Officer at Fountain.

ā€œOur goal was to automate tedious tasks that were too nuanced for rules-based systems, such as evaluating candidate fit, interpreting worker feedback, and resolving support issues, all while ensuring compliance and accuracy.ā€

Choosing Claude for reliable reasoning and trust

After evaluating multiple AI models, Fountain selected Claude as the foundation for their AI-native strategy.

ā€œClaude models stood out to us because they align with how we think about trustworthy AI in frontline work,ā€ said Will Jensen, Senior Director of Strategic Projects. The team was particularly impressed by Claude’s reliable reasoning and low hallucination rates, naturally helpful tone, and high context capacity for processing long hiring histories.

Equally important was the alignment on responsible AI deployment. ā€œAnthropic’s values around alignment and trust also closely match our own—to provide human-centered AI, with built-in safeguards to protect against discriminatory hiring practices and ensure compliance,ā€ noted Jernite.

ā€œClaude’s reasoning ability and accuracy gave us confidence to go deeper into what was possible within the frontline and HR space,ā€ explained Jensen. This confidence enabled Fountain to evolve from their proven platform to create a breakthrough full agentic AI architecture.

How Claude transforms frontline operations

Claude powers Fountain’s AI-native platform through three key capabilities: Fountain Copilot, AI Recruiter, and Agent Studio - the ability for customers to build and test their own bespoke agents using any Claude model.

Fountain Copilot serves as the orchestration agent, allowing users to set up, operate, optimize and support their frontline operations through natural language, while Claude coordinates actions across specialized agents. Claude also powers automated candidate screening that reviews applications, matches criteria, and routes candidates based on fit. Finally, Claude models are used within customer-generated agents in the Fountain Agent Studio, allowing users to build additional agentic capabilities with Sonnet and Opus.

ā€œImplementation was fast and straightforward. We were able to get a working prototype live within a couple weeks and quickly expand to production use shortly after,ā€ noted Jensen. ā€œClaude’s performance reduced the need for complex prompt engineering or fallback systems.ā€

Delivering measurable impact for customers and workers

The collaboration between Fountain and Anthropic have yielded significant results across Fountain’s customer base.

ā€œClaude enables real-time candidate screening, automated document generation, and sentiment analysis at a scale that wasn’t possible before,ā€ explained Jernite. One logistics customer used Fountain’s Claude-powered agents to fully staff a new fulfillment center in under 72 hours, something that previously took over a week. Another customer reported a 30% drop in HR support tickets after enabling the AI assistant.

The benefits extend beyond operational metrics to worker preference.

ā€œOur reports show that frontline applicants and workers prefer our AI tooling as well, with the majority of applicants opting to speak with our AI Recruiter instead of a human,ā€ shared Jensen. The AI interface works at any hour with no time constraints, allowing applicants to complete the screening process at their own convenience.

Internally, development velocity has accelerated dramatically.

ā€œOur team, partnering with Anthropic, is using AI tools like Claude Code to develop products and features at a much faster pace, to the extent that we’re able to launch production-ready features in days instead of weeks,ā€ said Jernite.

Building the future of autonomous frontline operations

Fountain envisions a future where AI operates autonomously to handle complete workflows. They’re developing fully autonomous hiring agents that can reason across systems and take action on behalf of HR teams, along with an Agent Studio that gives customers the ability to create and deploy their own task-specific agents built on top of Claude.

ā€œWe see Anthropic as a core partner in co-developing the next generation of our platform,ā€ noted Jernite. ā€œAs we continue building the agentic Frontline OS and Copilot, Claude models will power the intelligence layer behind every agent, workflow, and insight.ā€ Together, they aim to move from assistance to autonomy, proving that agentic AI can unlock real-world outcomes for the world’s 2.7 billion frontline workers.