Case study | Claude Platform

Freedom Forever automates permit workflows with Claude

Industry:
Energy
Company size:
Large
Product:
Claude Platform
Location:
North America

97.5% benchmark success

on complex web automation tests (39 of 40 runs passed), compared to 20–60% for alternative frameworks

~19,000 permit emails processed

in the first month of production

Claude Code

Anthropic's agentic coding tool. Claude Code understands your codebase, edits files, runs commands, and helps you ship faster.

Read more (opens in new tab)

Freedom Forever, the largest residential solar installer in the United States, handles the full lifecycle of solar installation—from sales and permitting through design, installation, and ongoing monitoring. The company has 3,000 employees, primarily field operations and installation crews, and a 50-person software and product team.

With Claude, Freedom Forever:

  • Achieved 97.5% success rate on complex web automation benchmarks where alternative frameworks hit 20–60%
  • Processed approximately 19,000 permit emails in the first month of production, handling communications from hundreds of utility companies
  • Built a unified agent framework connecting web automation, CRM workflows, file validation, and sales support
  • Reduced agent execution costs to $0.20–$0.35 per run while completing most tasks in about two minutes

The problem

Between a signed contract and solar panels on a roof lies a maze of permits. Every residential solar installation requires submissions to utilities and municipalities—each with their own third-party websites, forms, and approval processes. Freedom Forever processes about 5,000 individual permits per month, but each permit involves multiple touchpoints: inspection communications, receipt confirmations, payment requirements, correction requests, and approval notifications.

The permit team was drowning in email. Hundreds of utility companies send updates throughout the day, and processing this volume manually meant backlogs kept growing. Some emails sat unprocessed for weeks while customers waited in limbo, their projects stalled for reasons they couldn’t see. “Installation timelines are our most important metric,” said Rob Richardson, VP of Product at Freedom Forever. “We’ve strengthened our systems and processes so every customer gets consistent updates and support throughout the process.”

The company had experimented with AI coding assistants for a small group of developers, part of a broader push to build faster. But for complex agentic workflows—particularly web automation on third-party permit sites with cookie consent pop-ups, iframes, shadow DOM elements, and multi-step forms—they needed something more robust than existing frameworks could provide.

Choosing Claude through rigorous benchmarking

Freedom Forever built a formal benchmark around their hardest problem: automating permit submissions on third-party websites. The team created eight internal mock sites replicating real-world challenges—simple single-page forms, multi-step workflows, blocking interfaces like cookie consent and pop-ups, iframes, and shadow DOM elements. They ran five iterations per site, comparing what each framework submitted against expected results, with video recordings to verify accuracy.

“Claude Agent SDK scored 97.5% on our benchmark—we couldn’t break it,” said Richardson. “The single failure was a rate limit issue from running dozens of parallel agents, not the agent itself. Other frameworks hit 20–60% at higher cost.”

The team had explored alternatives, including building applications using other agent frameworks. Each showed promise in limited contexts, but Claude Agent SDK handled the full complexity of their web automation workflows. Beyond performance, the SDK proved to be the easiest to build on—the benchmark development and testing took about three weeks, and they launched their first production agents two weeks later.

Building the permit automation system

Claude Agent SDK now serves as Freedom Forever’s primary agent framework for production workflows. The system handles permit submissions on third-party utility and municipality websites, processes incoming permit emails in real time, and connects to their custom CRM for scheduling, task completion, file analysis, and human handoffs. A single, unified framework powers automation across the business.

The SDK was straightforward to build on—the core agent loop required little custom work, and it handled most underlying complexity out of the box. Freedom Forever built an internal “agent console” on top of it to manage workflows, but the foundation came together quickly. And as the SDK improves, they benefit automatically. “When structured outputs rolled out, we stripped out our custom workarounds and just turned it on,” said Richardson. “That kind of speed matters.” In addition, much of the internal tooling, benchmarks, and reporting infrastructure was itself built using Claude Code, Anthropic’s command-line tool for agentic coding.

The outcome

The permit email processing agent—their highest-volume deployment—processed approximately 19,000 emails in its first month of production, handling communications from hundreds of utility companies. The system categorizes incoming messages (inspection communications, receipt confirmations, payment requirements, correction requests, and more), extracts relevant data, and takes appropriate action. About 71% of emails are fully processed without human intervention; even cases requiring handoff have the human work dramatically reduced. Each execution costs $0.20–$0.35 and completes in about two minutes—two to five times less than the human equivalent.

But the real discovery came when they ran a backfill. The agent found emails that had been sitting unprocessed for an average of three weeks—a couple dozen customers stuck in limbo, waiting for action on permits that would let their installations proceed. The agent identified these cases and moved the projects forward, clearing a backlog the team hadn’t fully grasped. “Installation timelines are our most important metric, and we’ve never had faster timelines and better quality,” said Richardson. “I know Claude and our agent system is affecting that.”

“The main limitation now is just opening up more workflows and going deep enough on each to remove substantial load from teams,” said Richardson. “The limitations are on us building more tools and capabilities, not the agent’s ability to orchestrate and make decisions.”

Expanding across the organization

Freedom Forever continues expanding Claude’s role. They recently deployed a file validation agent that processes about 1,500 documents, validating utility bills against internal system requirements. These documents often include meter numbers and past usage data displayed in charts rather than text—information that traditional OCR struggles with. Many uploads are photos of someone holding the document in their hand; Claude handles these without issue.

“We even found cases where our validation rules had gaps,” said Richardson. “By enabling web search, the agent was able to fill in missing information for deeper validation—and then commit those learnings to a knowledge base so future runs are even more capable.”

The company also recently migrated their sales support agent from another framework to Claude Agent SDK. This system serves as an inbound support line where over 10,000 sales representatives can call or text to understand their pipeline, navigate company processes, and interact with internal systems.

The internal agent console they built on top of the SDK now serves as a platform for the entire team, with only a handful of developers working directly in the SDK layer while many more use the UI to configure skills and workflows. “We’re going headfirst with Claude and the Agent SDK,” said Richardson. “We see it as the future for a lot of our work and want to be deeply embedded.”

“Claude Agent SDK scored 97.5% on our benchmark—we couldn’t break it.”
Rob Richardson VP of Product, Freedom Forever