Case study | Claude Platform

Gambit Robotics builds a real-time sous-chef with Claude

Industry:
Software
Company size:
Small
Product:
Claude Platform
Location:
North America

97%

Successful recipe parses across their pipeline

90% of code

Written with Claude Code

Claude Code

Anthropic's agentic coding tool. Claude Code understands your codebase, edits files, runs commands, and helps you ship faster.

Read more (opens in new tab)

Gambit Robotics uses Claude to power an AI kitchen device that guides home cooks through any recipe in real time, combining camera, thermal sensors, and voice to deliver step-by-step coaching while people cook.

With Claude, Gambit:

  • Achieves ~97%+ successful recipe parses across their pipeline
  • Writes 90% of their code with Claude Code
  • Built a working prototype within days of first integrating Claude

Better food. Less time. Less stress.

‍Cooking is one of those daily tasks that’s easy to underestimate. Recipes are hard to follow with busy hands, timing multiple dishes takes real coordination, and the consequences of getting distracted range from a burned dinner to a safety hazard like leaving a burner on.

Nicole Maffeo and Eliot Horowitz founded Gambit Robotics in January of 2025 to tackle exactly this. Maffeo’s background spans finance, computer vision, and ML infrastructure at Google AI research, and Horowitz is the founder and former CTO of MongoDB ($MDB) and the CEO of Viam. The co-founders picked the kitchen because it cuts across demographics, cultures, and income levels — making it both a good environment to train models and a problem worth solving for nearly everyone.

Long term, they believe the future of the home is specialized, distributed robotics—including robotic arms capable of end-to-end cooking. But while full automation is the long-term vision, they believe there is massive near-term opportunity in augmentation and assistance. “People primarily want assistance to make cooking easier, quicker, and to get better results, not end-to-end automation,” said Maffeo, Co-founder of Gambit Robotics. For Gambit, success means better food in less time.

Why Gambit chose Claude

Gambit evaluated several AI models before choosing Claude for their core product. The deciding factors were reasoning, context, and tone.

Cooking involves partial camera views, occlusions, heat changes, and users talking mid-action. Gambit needed a model that could reason through that ambiguity without hallucinating or over-correcting, while holding an entire cooking session in memory. “OCR matters, but reasoning and extended context matter more,” said Maffeo. Claude uses optical character recognition to read recipe text from photos, including handwritten ones, but where it really stands apart is in what happens next. “Claude’s real differentiator is its ability to reason through complex, real-world situations while maintaining long-running context and natural conversation.”

Claude also follows 10–15% more prompt rules than other models Gambit tested, while keeping response times fast. That means fewer hallucinated steps, more consistent output, and less manual correction. And the tone matters too. “Claude’s responses feel like a calm, competent sous-chef next to you, not a robotic checklist or a verbose explainer,” said Maffeo. “That trust and clarity are critical when AI is guiding people in a physical environment.”

How Claude powers real-time cooking guidance

Gambit’s device combines a custom hardware platform with an RGB camera, a thermal camera, and a microphone and speaker. Claude processes all of this to guide users through any recipe, from any source, in real time.

Here’s what happens during a typical session:

  • Claude reads a recipe from a photo, a URL, or voice input, pulling out ingredients, steps, times, and temperatures
  • It structures the recipe into prep steps, cooking steps, and components like protein, sauce, and sides
  • It builds a live timeline of actions (add, stir, flip, reduce heat, remove), sequenced across burners
  • It keeps the full session in context throughout: the recipe, prior steps, elapsed time, user preferences, and what just happened
  • It watches the stove using vision and thermal data and adjusts guidance based on what’s actually happening
  • When something is unclear, Claude pauses or asks instead of guessing
  • When users swap ingredients, change doneness preferences, or go out of order, Claude updates the plan without restarting

Users can also show prep work to the device, like chopped vegetables, and Claude evaluates whether they’re ready for the next step. Over time, the system personalizes recipes to how a user actually cooks.

How Claude Code accelerates Gambit’s development

Claude Code writes 90% of Gambit’s codebase. Most of their engineering work involves complex, stateful logic, and keeping context straight across workstreams is the hardest part. The team runs multiple context windows for different tickets in parallel, and Claude keeps each thread coherent while they review output with custom checks and tooling.

“Claude Code has turbo-boosted our development velocity,” said Maffeo. Plan mode has been especially useful, helping re-establish context when returning to a task, cutting ramp-up time and making it easier to ship features and fix bugs.

The speed showed up early. Gambit had a working prototype within days of integrating Claude. “Claude made it possible to go from idea to working behavior remarkably fast,” said Maffeo. “That speed of iteration let us test, adjust, and validate assumptions almost immediately, which is critical when building an embodied, real-time system.”

What users and testers are seeing

After six months of testing across multiple prototypes, the most consistent user feedback is that Gambit’s real-time, recipe-specific guidance is what sets it apart. The system adapts naturally as people cook, whether they move faster, slower, or out of order. When personalization is combined with long-running context, it becomes a powerful engine for adaptive cooking guidance.

What’s ahead for Gambit

Gambit already goes beyond simple step-by-step instructions, handling timing, heat, and coordination in the background while engaging with the user naturally. As Claude’s vision, context windows, and speed continue to improve, that background orchestration becomes increasingly seamless — allowing Gambit to anticipate needs, adapt to changing conditions, and stay in sync with how people actually cook.

“Better vision and longer context windows let us understand not just what’s happening in the moment, but how a user cooks over time,” said Maffeo. “Improvements in speed make interactions feel more natural, so Gambit can stay in sync with the user while they cook.”

Gambit sees hardware as the next big wave for AI. As models get cheaper and more capable, the physical devices around them matter more. “If you’re building hardware that operates in the real world, you need a model that can reason under uncertainty, maintain long-running context, and communicate clearly with humans,” said Maffeo. “That’s where Claude stands out.”

‍

‍

“If you’re building hardware that operates in the real world, you need a model that can reason under uncertainty. That’s where Claude stands out.”
Nicole Maffeo Co-founder, Gambit Robotics