Gamma, an AI-powered presentation platform, went viral after launching in March 2023—but the team was concerned about quality and costs as they scaled. Claude helped Gamma lower costs while increasing user satisfaction by 30% and free-to-paid conversions by 20%.
A viral launch powered by generative AI
Gamma was founded in 2020 to help invent a new way for people to share ideas. Initially, co-founders Jon Noronha, Grant Lee, and James Fox focused on improving the traditional presentation format, which hadn’t changed much since PowerPoint introduced the concept of 16x9 slides in the 1980s. Early explorations were fruitful, but didn’t feel compelling enough.
Fast forward to 2022, and the widespread availability of image generators and large language models put the team on a new path. “We were in between product-market fit,” Jon explains. “People liked our product, there was clearly promise, but it was missing that really strong hook that gave people a reason to abandon something they were really familiar with to use it.”
Generative AI became that hook. Gamma launched their app with a video that quickly went viral. “Ever since then, it’s been a runaway train,” Jon says. Users immediately loved Gamma for two main use cases: generating presentations from scratch and iterating on slide content and design.

As it became clear that the AI generation flow was a primary driver of Gamma’s business growth, the team started to dig into the data to understand just how well their initial LLM choices were performing.
They discovered that while the LLMs performed well on simple tasks, such as one-line prompts in English, they struggled with more advanced concepts, such as turning a long document into a presentation. User feedback on more advanced use cases was about 50% positive and 50% negative. “That’s an F,” says Jon. “So we were on the lookout for ways to improve.”
Lower costs, improved performance
The team was initially drawn to Claude for its state of the art performance and cost-effective price point, which had become a concern as the company’s viral growth continued to scale. As a result, they decided to A/B test Claude 3 Haiku against their existing solution.
After a quick implementation, the team had Claude up and running—and the results surprised them. “In our evaluations, Claude 3 Haiku exceeded our previous LLM on output quality, in spite of being significantly more cost-effective for our business.” Jon says. “I had expected similar quality for lower cost, but Claude 3 Haiku exceeded our expectations.”
In fact, positive feedback for advanced use cases increased 30%. Gamma users responded particularly well to Claude’s voice and tone. “People had been frustrated that the tone of all of these presentations sounded the same,” Jon says, adding that the previous LLM’s tone was “very salesy.” Users appreciated Claude’s more neutral tone and ability to adapt to different audiences.
Taking on the next phase of growth
Based on the positive outcome of the A/B test, Gamma quickly shipped the new version of their app to production—and that initial 30% improvement in user satisfaction has driven a 20% increase in conversions from free to paid.

Today, Claude powers well over half of Gamma’s AI features. Though they consider themselves an AI-native company, they no longer feel sharp pressure to aggressively hire AI specialists onto their 16-person team, which supports 17 million users. “One benefit of models like Claude being so good is that we haven’t had to build a huge team around AI,” Jon says. “We’ve been able to focus more on productizing the experience versus training our own models or even fine-tuning them, because there’s already so much we can do.”
For their next act, Gamma is taking on websites. The team recently released a feature— powered by Claude—that lets people use AI to create and publish a website on their chosen domain. With a strong user base, a compelling vision, and a recent Series A led by Accel Partners, they’re well-positioned to succeed.
Implementing Claude took a couple days and about ten lines of code. Claude has driven 30% improvement in user satisfaction, which has translated into a 20% improvement in our free-to-pay conversion rate.
— Jon Noronha, Co-Founder at Gamma
