Claude Science beta
Next
Introducing the Claude Science app, your research partner for rigorous science.
Learn more
Q&A | Claude

How the Garvan Institute is changing the way it does science with Claude

Try Claude
Contact sales
Industry:
Beneficial Deployments
Life sciences
Company size:
Large
Product:
Location:
Asia Pacific
20+ software engineers and data scientists
actively using agentic development tools
Institute-wide adoption of Claude
across research, operations, and administration
Life sciences

Accelerate science, from discovery through translation. Move faster with Claude while maintaining the accuracy your work demands.

Read more
Life sciences
Next

Accelerate science, from discovery through translation. Move faster with Claude while maintaining the accuracy your work demands.

Video caption
Next
Life sciences

Accelerate science, from discovery through translation. Move faster with Claude while maintaining the accuracy your work demands.

Prev
Next

The Garvan Institute of Medical Research is one of Australia's leading biomedical research institutes, with deep expertise in genomics, immunology, and cancer. In March 2026, Anthropic announced a collaboration with Garvan, providing a significant investment in Claude credits to support the institute's genomics research. The institute has adopted Claude across its research and operations, and two of its senior researchers are recipients of support through Anthropic's AI for Science program: Professor Joseph Powell and Professor Daniel MacArthur (jointly based at Garvan and the Murdoch Children’s Research Institute). We spoke with Garvan's Chief Scientific Officer Professor Sarah Kummerfeld, along with Powell and MacArthur, about upcoming research breakthroughs in drug discovery and rare disease diagnosis, and how adopting Claude across the institute is changing the way their teams approach science and discovery. 

Anthropic: Joseph, your team has been building one of the largest genomic data resources in the world. What are you working toward?

Joseph Powell, Garvan Institute: Our research seeks to address one key challenge: how the genetic differences between people functionally act to cause disease. Once we learn that, we can use it to guide the right therapies to patients and, most importantly, accelerate how we identify new targets for drug development.

We have enormous data resources where we've generated genomic information on individual cells from tens of thousands of people. It's hundreds of terabytes of data. We're using AI tools to accelerate the way we analyse that data to answer those questions. We have a series of major work coming out soon, and we're at an extremely exciting inflection point. Through the analysis of our data, we've been able to identify the specific mechanisms by which about 40% of all disease genetic factors act at the level of individual cells. In some cases, there are already treatments on the market that address some of those mechanisms. But in the vast majority of cases, there are not.

That's a striking claim. 40% of disease risk traced to specific cellular mechanisms. What role is Claude playing there, and what does it mean for patients?

Powell: We're using Claude to accelerate the way we can take those findings, identify and inform experiments, and design new treatments for the targets we've discovered. It's a dramatic speed-up in the time it takes to go from a genetic signal to a potential therapy. The acceleration we've had through the intersection of genomics and AI has gotten us to the point where I am confident that by the time that my son—who's currently in primary school—is an adult, we will have effective treatments available for the vast majority of diseases that affect society today.

"We're using Claude to accelerate the way we can take those findings and design new treatments. It's a dramatic speed-up in the time it takes to go from a genetic signal to a potential therapy."
Joseph Powell
Professor, Garvan Institute

Daniel, your work focuses on getting a diagnosis to families affected by rare genetic conditions. How big is the gap right now?

Daniel MacArthur, Centre for Population Genomics (a joint initiative of the Garvan Institute and Murdoch Children’s Research Institute): Our Centre focuses on ways genomics can improve medicine, and in particular how these technologies can be implemented in a way that's equitable across different populations. Our projects include a partnership with underrepresented communities across Australia to make sure they are represented in future genomic resources. We also have a really strong focus on improving the diagnosis of genetic disorders, which are individually rare but collectively affect about one in every 17 Australians.

These are diseases like muscular dystrophy or cystic fibrosis, each of them caused by just one or two genetic changes somewhere in an individual’s genome. The process of genetic diagnosis means finding those one or two changes out of the millions of DNA differences present in every person’s genome. Genomic technologies make that process possible, but right now, we are unable to give over half of all the families affected a clear answer as to exactly what DNA change is responsible. That has real implications: it means they are less likely to get access to family counselling, less likely to understand what the future looks like for their child, and much less likely to get access to targeted therapies or clinical trials.

What's standing between those families and a diagnosis?

MacArthur: It's not sequencing. It's now straightforward to generate a sequence of all 3 billion letters of DNA. The bottleneck is that the standard process for interpretation of genetic variants identified in DNA sequence information is dependent on many, many hours of expert human labor by a small group of experts: pulling together information from databases, clinical registries, published literature, and computational predictions. That can take many hours per variant, and multiple variants may be identified for each patient. It just doesn't scale.

And there's a compounding problem. If your first test doesn't give an answer, you may wait many years before it's analyzed again, even though new disease genes are being published every week. The answer to your child's condition might have been sitting there for the last couple of years, but no one has had the time or capacity to look. We're building AI tools to change that, so we can give answers back to families not in years or even weeks, but ideally in hours.

How are you using Claude specifically to tackle that?

MacArthur: Our team is working with Anthropic, as well as researchers and engineers at the Murdoch Children’s Research Institute and the Victorian Clinical Genetics Service, on building a multi-agent approach to make this process much faster. These are teams of AI agents, each specialised to search for a particular type of information relevant to a patient's diagnosis. One might check population databases. Another searches clinical registries. Another monitors the published literature. What we’re building towards is teams of agents that work together 24 hours a day, constantly looking at the latest information and updating human curators any time there's something that could be relevant to a particular child's case.

The power of tools like Claude is that they allow us to take all of these different complex types of information and weave them together in ways that human experts can instantly make use of, and that provide easy approaches to validate against the evidence. The goal here isn’t to replace expert human labor, but to allow clinical curators to make more sense of more data at the right time. We think the model of AI tools empowering human expertise is the only way to make this work at scale.

Sarah, you're overseeing the institute's broader adoption of Claude. How is it changing the way research gets done?

Sarah Kummerfeld, Garvan Institute: Claude is really changing the way we think about the work that we do. From the most basic tasks to large-scale analyses that people previously wouldn't have been able to do themselves. And people who are already technical are so much more efficient, so they can think about problems at a higher level rather than getting down in the weeds.

You've described your PhD students as "becoming managers." What do you mean by that?

Kummerfeld: Typically as a PhD student, you're doing all the work, and writing every line of code, and it takes a long time. With Claude, even our PhD students are essentially becoming managers. They're managing a team of agents, which means they can be a lot more productive, think at a high level, get into the science, and come up with hypotheses in a way that wasn't possible before.

It's also making research more interdisciplinary. Research becomes very focused very quickly. People are working on a single gene, trying to come up with a way of solving a disease that impacts that one gene. Claude lets us have an individual person interrogate knowledge from all of those different fields, including areas well out of the researcher’s wheelhouse. That wasn't possible when you had to find a human expert in every single one of those fields.

What does this mean for drug development specifically?

Kummerfeld: If you look at developing a new drug, the percentage of drugs that get through every stage and actually get to market is tiny compared to the number in research and development. AI means you can do a better job of screening your hypotheses and make sure you're not spending a huge amount of time in the lab on things that are not going anywhere. You can integrate so many different data sets and bring them together in ways that weren’t possible before.

We've been using machine learning in this space for a long time. Twenty-five years ago, when I was working on protein structure prediction, we were using machine learning and thought we were doing pretty well, getting about 60% accuracy. Now, the models are so much better that you can actually predict protein structure using machine learning without doing an experiment. When you're thinking about designing a new drug, that whole concept of rational drug design is actually becoming a reality. Large language models can help you identify a target and then protein structure prediction tools allow researchers to design new antibodies. Where we had to do a lot of trial and error in the lab, we can now come in with a very specific hypothesis.

Advancing Claude in healthcare and the life sciences

Transform healthcare from insight to action

Read more
Advancing Claude in healthcare and the life sciences
Next

Transform healthcare from insight to action

Video caption
Next
Advancing Claude in healthcare and the life sciences

Transform healthcare from insight to action

"Claude Code has completely transformed the way that I work as a scientist and as a leader."
Daniel MacArthur
Professor, Garvan Institute

There's a common concern that AI will shrink research teams. What are you seeing?

Kummerfeld: I don't see our workforce shrinking. I think the nature of the work will change. Menial tasks can be handled by the agents, and those roles will shift into much more high-level thinking roles. 

Daniel, what would you tell other research organizations thinking about adopting AI?

MacArthur: Claude Code has completely transformed the way that I work as a scientist and as a leader. I’ve used it to build new data visualization portals, to make sense of complex data sets, and to help me learn new topics and bring together information to make better decisions. 

I've spoken to a lot of other research leaders who say they're just too busy to try it out, but they’re excited about their postdocs using it. My response is that research leaders are actually the people who can benefit the most from these technologies: they already have deep experience in carefully designing research questions and interpreting complex results, exactly what’s needed when working with agent-based approaches. It’s hard to imagine a higher-leverage activity right now for a lab head than spending a few afternoons getting up to speed with a system like Claude Code. 

For organizations, it’s easy to express excitement and support for AI, but the big test is how fast you can go from having a postdoc who is excited about using agentic coding tools, to the point where they're actually using those tools to write real software. It’s not just about setting up an enterprise agreement. It's about figuring out how you can support your teams, build the right guardrails, and get everything cleared out of their way so they can start executing as quickly as possible.

It’s worth noting that this isn’t easy, and may require substantial changes to things like IT governance. But I expect we will see a massive difference over the next couple of years in the output from research organizations that successfully empower their teams to use agentic tools.

Next

Video caption
Next

Prev
Next