Case study | Claude Platform

GC AI powers legal workflows for 1,500 companies, saving lawyers 14 hours a week with Claude

Industry:
Legal
Company size:
Startup
Product:
Claude Platform
Location:
North America

14 hours saved per week

average time saved by in-house legal teams using GC AI

Saved 14% on outside counsel spend,

as reported by surveyed GC AI customers

GC AI is a platform for in-house legal teams to research legal questions, review contracts, draft documents, and communicate legal guidance. More than 1,500 companies, including Zscaler, News Corp, and Nextdoor, use the platform. Claude powers the intelligence layer within GC AI’s proprietary legal workflows, which combine company-specific playbooks, institutional knowledge, and a privileged setup made for in-house teams to generate research, contract summaries, issue spotting, and draft responses to internal legal questions.

With Claude, GC AI achieved:

  • 14 hours saved per week on average for in-house legal teams using the platform, based on a survey of more than 100 active customers
  • 14% reduction in outside counsel spend, allowing teams to handle more work internally
  • 21% greater accuracy on legal tasks compared to general-purpose AI tools without legal workflow structuring
  • Verifiable outputs through GC AI’s Exact Quote feature, which links conclusions directly to source text
  • Complete legal citations surfaced through integrated search, connecting analysis to specific statutes, regulations, and official guidance
  • Integration into existing workflows through a Microsoft Word plug-in and Google Drive connectivity
  • Team-level consistency through shared playbooks and company-specific review criteria, allowing legal teams to use GC AI and supply standards across the legal function and for the company.

The challenge

A single lawyer supports dozens of stakeholders

In-house legal teams at midsize and enterprise companies face a persistent ratio problem: each lawyer supports dozens of internal stakeholders, all with competing deadlines. Even straightforward questions can require hours of research and writing before the lawyer can provide a useful answer. At one company, a solo lawyer using GC AI supports $8 billion in revenue.

“Before using stronger models, legal AI systems required more manual prompting and editing to reach a useful result,” said Cecilia Ziniti, Co-founder and CEO of GC AI. “The technology could assist with drafting and research, but the outputs often required significant cleanup before they were ready for use, which limited the practical value for busy legal teams. Combine that with the need to verify sources, and early AI models alone didn’t save time or yield more excellent results for most lawyers.”

GC AI set out to close that gap. “We needed models that could produce clear, structured outputs that lawyers could review quickly and integrate into their work,” Ziniti explained. “This is built on trust: trust in the process and sources, as well as minimizing hallucination and enabling the lawyers and legal teams in the loop to verify and work at their speed.”

Selecting Claude for structured reasoning

GC AI continuously evaluates leading models using real legal tasks across research questions, contract analysis, legal drafting, and structured explanations. The key measure is whether a lawyer can take the output and turn it into a final answer quickly.

GC AI uses Claude Sonnet as its primary model for customer-facing workflows for the model’s balance of performance, speed, and cost. Opus is reserved for more complex reasoning tasks. “Sonnet performed well on tasks that required clear explanations and structured reasoning,” Ziniti said. “That made it easier to integrate into legal workflows where lawyers review the output, verify the reasoning, and refine the answer before sharing or actioning it internally.”

The team found the strongest differences in contract analysis and clause interpretation. “When identifying nuanced obligations or deviations from standard terms in agreements, Claude was more consistent in both spotting the issue and clearly explaining the reasoning behind it,” Ziniti said.

Introducing Claude Opus 4.6
Introducing Claude Opus 4.6

We’re upgrading our smartest model. The new Claude Opus 4.6 improves on its predecessor’s coding skills. It plans more carefully, sustains agentic tasks for longer, and features a 1M token context window.

The solution

Inside GC AI, lawyers typically start by bringing a legal question, issue, contract, or document into the platform. The system routes that input through governed workflows designed for common in-house tasks: contract review, regulatory research, and internal legal guidance. While GC AI is built on an agentic infrastructure, the focus is on reliable, operational outputs rather than open-ended model interaction. Unlike general-purpose AI tools, GC AI is able to embed a legal department’s institutional knowledge on approved positions, risk tolerance, preferred language, and internal guidance into the workflows the team already uses, ensuring consistency whether they’re reviewing a contract, drafting a document, or researching an issue.

A central design principle is verifiability. GC AI’s Exact Quote feature links conclusions directly to source text, so lawyers can trace each finding to its origin. The platform also uses integrated search to surface primary and secondary legal materials, producing complete citations to specific statutes, regulations, and official guidance.

“Many of our users are working with dozens of documents exceeding 100,000 tokens each, quickly filling available context windows,” Ziniti noted. To handle this, GC AI built a proprietary knowledge management system that ensures relevant documents, sections, and metadata are available at the right time for each attorney’s workflow. This system manages the complexity of large document sets across matters, something that requires purpose-built infrastructure beyond what a general-purpose model can provide out of the box.

In addition to the web interface, GC AI integrates into the tools lawyers already use, including Microsoft Word and Google Drive, with a consistent intelligence layer that carries the lawyer’s company-specific context, playbooks, and prior work product across every surface. Lawyers review the output, check the reasoning, and confirm the relevant legal sources before finalizing advice or documents.

“We can deliver legal AI workflows that lawyers actually use every day,” Ziniti said. “Instead of treating AI as a separate experiment, GC AI embeds it directly into the way in-house lawyers complete their work.”

“When identifying deviations from standard terms, Claude was more consistent in both spotting the issue and clearly explaining the reasoning.”
Cecilia Ziniti Co-founder and CEO

The outcome

Faster and higher-quality, cited first drafts, more time for judgment

In a structured survey of more than 100 active GC AI customers, in-house legal teams reported saving an average of 14 hours per week. That recovered time shifts how lawyers spend their days. “GC AI becomes their first stop when they encounter a legal question,” Ziniti said. “Instead of starting with open-ended research or outside counsel calls, they begin by analyzing the issue in GC AI and then decide how to proceed.”

The same survey found a 14% reduction in outside counsel spend and 21% greater accuracy compared to general-purpose AI tools without legal workflow structuring.

“Our legal team supports a global sales organization closing deals across dozens of countries,” Ziniti said. “Before GC AI, a single NDA redline cycle could take half a day between research, markup, and internal review. Now our attorneys run contracts through GC AI with our playbook loaded, and they get a first-pass redline with cited reasoning in minutes. We’ve been able to absorb a 30% increase in deal volume without adding costs to the legal team.”

Looking ahead

GC AI’s architecture now supports coordinated multi-agent workflows, with specialized agents handling different parts of a task: retrieving relevant statutes, analyzing documents, and synthesizing findings into structured legal analysis.

As Claude’s capabilities continue to advance, GC AI continues to leverage those improvements into deeper, more specialized legal workflows that a horizontal AI tool cannot replicate. “Our roadmap is focused on making the legal function operate at the speed of the business and driving more agency across all a company’s legal needs,” Ziniti said. “That means proactive legal operations and more strategic impact.”

“We needed models that could produce clear, structured outputs that lawyers could review quickly and integrate.”
Cecilia Ziniti Co-founder and CEO