Genspark is an AI workspace where one prompt produces slides, spreadsheets, documents, design posters, or websites for non-technical knowledge workers. The product is built around the Super Agent, which uses Claude to coordinate more than 150 specialized tools in response to whatever a user asks for.
With Claude, Genspark:
- Surpassed $250 million in annual recurring revenue after pivoting to the Super Agent in early 2025
- Orchestrates 150+ specialized tools end-to-end with its Super Agent architecture
- Creates AI slides, spreadsheets, and documents driven by Claude’s coding capability
- Built an internal engineering culture where 100% of code is written by AI
The challenge

A rigid workflow that couldn’t keep up
Genspark launched out of stealth in mid-2024 as an AI search product, then steadily expanded into parallel search and asynchronous deep research that would email users a finished analysis after running for several minutes. “If we positioned the product as search, it needed to return to the user in one second, or at most ten seconds,” said Kay Zhu, co-founder and CTO at Genspark. “Ten seconds was too short for the system to do meaningful work.”
The team kept expanding the runtime—first to parallel queries, then to background workflows running for minutes—because each expansion let them tackle harder problems for users. One paying user spent a week using a traditional search engine to compare credit cards against a long list of personal criteria, then handed the same question to Genspark’s asynchronous agent and got the same conclusion in 15 minutes.
The architecture underneath, though, was a directed graph of predefined workflow nodes, and that design was hitting a ceiling. “It was too rigid,” Zhu said. “It often broke on edge cases.” Search satisfaction in the field has hovered around 80% for a decade, Zhu noted, no matter how much better the underlying systems get. Users adapt: as the system handles more, they ask harder questions, and the satisfaction rate stays flat. Genspark was seeing the same pattern. Simple questions ran through too many steps. Hard questions hit walls the workflow didn’t know how to route around. The system that had taken Genspark to millions of users could no longer go where users wanted to go.

The most driven founders are problem solvers. Watch their unscripted conversations with the Anthropic engineers.
Read moreThe solution
An agent loop that finally worked
The ReAct-style agentic loop, in which a model decides each next step rather than following a fixed plan, had been on Zhu’s mind since 2023. “The idea is very elegant,” he said. “If the model is powerful enough, it should be able to know when to call which tool and when to stop.” He tested it against every new frontier model that came out, roughly every three months, for two years. The failures were always the same: the model fell into infinite loops, hit the same error repeatedly, or failed to recognize when it had enough information to stop.
In early 2025, Zhu tried again at home with Claude Sonnet 3.7, the newest Claude release at the time. “To my surprise, it was very intelligent,” he explained. “It knew when to stop and knew which tools to call. When some tool returned an error message, it would know what alternative way to try.” That recovery behavior was the missing piece. Genspark rewrote the product around it.
The Super Agent that launched in early 2025 is model-agnostic by design, with different frontier models doing different jobs. Claude plays two central roles. The first is the agent loop itself: at each step in a task, Claude decides which of the 150+ available tools to call next, when to gather more information, when to backtrack, and when to summarize and return a result. For the most demanding planning problems, Genspark fans out to multiple frontier models in parallel and uses Claude to reconcile their plans into one. The second is code generation. Behind the AI slides, AI spreadsheets, and AI documents that users see, Claude generates the code that produces the final artifact.
“The old way was running on a rail,” Zhu said of the original architecture. “If everything goes well, the train runs very fast. But if something goes wrong, the train gets flipped. The Super Agent is more like an experienced driver with a GPS and a goal in mind. It will try every means to reach the goal, and if there are detours or obstacles in between, it will find a way out.”
That shift, from architecture as constraint to architecture as adaptive runtime, changes what a startup competes on. “Nobody really has a moat anymore,” Zhu said. “The moat is execution speed.” That belief shapes how Genspark operates internally. Roughly 50 engineers produce all of the company’s code through AI tools. Some have built what they call a “lights-out factory” where issue creation, pull request composition, code review, merging, and testing all run automatically. Zhu personally writes code in Claude Code’s plan mode. “It’s like talking to a very experienced software engineer, someone who’s super intelligent and knows the codebase really well,” he said.
Anthropic's agentic coding tool. Claude Code understands your codebase, edits files, runs commands, and helps you ship faster.
Read more“Claude knew when to stop and knew which tools to call. When some tool returned an error message, it would know what alternative way to try.”
The outcome

From experiment to $250M ARR
The Super Agent helped Genspark grow past $200 million in annualized revenue. The feedback the team hears most from users, Zhu said, is from people who realize “other AI tools just chat. Genspark actually works.” With a team of roughly 50 engineers, the company has been shipping major versions of AI Workspace on a roughly two-month cadence, with 3.0 the most recent release, and 4.0 already in planning.
Users invented use cases nobody at Genspark had planned for. A New York real estate analyst now produces investor pitch decks in hours, work that used to take weeks of multi-person research, and has started winning contracts away from larger firms. Japanese seafood industry CEOs use Genspark to analyze domestic demand and source new leads. One customer used Genspark’s agent to resign from a job he found too uncomfortable to quit in person.
Where Zhu sees model capability heading in 2026 shapes what Genspark is building next: effectively infinite context built through scaffolding around the model, long-horizon agents that can run for hours or days on complex tasks instead of minutes, and orchestration models capable of driving fleets of sub-agents in parallel. Genspark has internal experiments running against each.
Genspark spells out the bet on a billboard along US-101 in San Francisco: a three-day work week. The premise is that AI can handle the busywork, aligning slide bullets, building pivot tables, formatting documents, so people can spend their time on what they actually value. “We want to bring the Claude Code experience that software engineers have to all white-collar workers,” Zhu said. “The model is so intelligent right now. The distribution is super uneven. Some people experience the latest capability and their lives change totally. A lot of people haven’t experienced that yet. We want to accelerate that transition.”
“It’s like talking to a very experienced software engineer, someone who’s super intelligent and knows the codebase really well.”
