GitLab, the most comprehensive DevSecOps platform, uses Claude to drive AI-powered features across their software development, deployment and security platform. By leveraging Claude’s capabilities, GitLab delivers innovative AI solutions while maintaining the stability and security its customers demand.
- Several Claude-powered features are implemented across the platform
- Claude delivers high-context and accurate code generation for users
- Accelerates development and deployment of AI features for Gitlab engineering team
Balancing innovation with stability in DevSecOps
GitLab’s AI-powered platform helps companies manage the entire software development lifecycle. With security and speed at the core of its value proposition, GitLab needed to balance AI’s potential with taking a privacy-first approach to embedding AI capabilities across the platform.
“Our mission is to enable everyone to contribute to and co-create the software that powers our world,” says Taylor McCaslin, Group Manager of Product, Data Science AI/ML at GitLab. “That’s a major undertaking we do not take lightly.”
As GitLab embarked on its journey to integrate generative AI, they recognized that collaborating with an AI company like Anthropic would be the most effective way to integrate the technology into their platform. GitLab Principal Engineer Jessie Young explains, “As a company that specializes in APIs, we wanted to weave AI into various features without reinventing the wheel. Partnering with Anthropic allowed us to access powerful and easy-to-use AI models that could seamlessly integrate with our platform.”
Implementing a multi-model approach with Claude
GitLab hit its stride when more advanced AI models became available. The company has now integrated AI throughout its platform, with features for generative coding, interactive chat, planning summarization, and explaining and remediating software vulnerabilities. To ensure they’re using the best tool for each task, GitLab created a model evaluation team that assesses new vendors and new versions of models.
“Since we have AI-powered use cases across the entire software development lifecycle, we need an approach that enables us to choose the right model for the right use case. This makes the Claude model family approach a huge advantage for our team,” says McCaslin.
GitLab chose Claude 3 models to power their AI-powered Duo features due to their performance and the fully featured developer experience. “We see consistently strong performance from Claude 3 models for thoughtful, holistic, and contextualized code generation and other software development-related tasks,” McCaslin notes, attributing this partly to Claude’s long context window.

Empowering engineers and ensuring reliability
For GitLab, Anthropic’s intuitive developer tools have enabled their team to build AI-powered features efficiently.
“The tooling Anthropic provides us is approachable for somebody who doesn’t have a machine learning background,” says Young. “Anthropic’s developer tools and docs enable us to have dozens of people with more traditional software engineering backgrounds work on AI features.”
GitLab values Anthropic’s commitment to transparency and privacy in this rapidly evolving AI landscape. This reliability is essential for GitLab as they work to deliver stable, secure software development tools to their customers.
Anthropic shares our values of privacy and transparency and are straightforward to work with. That’s especially important for us as an enterprise organization that builds reliable software.
— Taylor McCaslin, Group Manager of Product, Data Science AI/ML
Looking to an AI-powered future
As GitLab continues to evolve their platform, the company is well-positioned to lead in AI-driven DevSecOps. With Claude powering key Duo features and providing a foundation for exploring future use cases, GitLab can focus on delivering cutting-edge capabilities that their customers can rely on.
By choosing Claude, GitLab has found foundation models that provide powerful AI capabilities and align with their commitment to stability and security in software development.
