Case study | Claude Enterprise

GitLab enhances productivity with Claude

Industry:
Software
Company size:
Medium
Product:
Claude Enterprise
Location:
North America

98% satisfaction

reported by GitLab team members

25-50%

productivity gains across teams

GitLab, the leading AI-powered DevSecOps platform, adopted Claude for Work to empower teams to create high-quality content, gain deeper data insights, and accelerate sales cycles. During an initial pilot program, GitLab saw the following gains from incorporating Claude into key workflows:

  • 98% of GitLab team members surveyed reported to be satisfied or very satisfied with Claude for Work
  • 25 - 50% productivity gains
  • Significant time savings in RFP responses and content generation
  • Improved collaboration and skill sharing across teams
  • Team members more likely to take on complex tasks

Empowering teams across GitLab with Claude

GitLab saw AI's potential to transform their product offerings through the Anthropic API and their internal processes with the Claude Enterprise plan.

Taylor McCaslin, product lead for AI and ML tech at GitLab, is focused on putting Claude’s AI capabilities in the hands of team members across departments, from engineering to marketing. McCaslin says, "By using the same Claude models internally that we offer externally, we're better able to build AI solutions that we trust and use ourselves."

Choosing Claude

GitLab was impressed with Anthropic's commitment to data privacy and user protections. "We agree with Anthropic's focus on alignment, trust, and safety, that all felt incredibly aligned and ready for business at scale," McCaslin notes.

After initially integrating Anthropic’s API to add Claude to their product offerings, GitLab has steadily expanded its use across the organization. The company recently adopted Claude for Work, bringing AI capabilities to internal GitLab team members across a variety of functions. Features like SSO have greatly streamlined this process, making it easier and more secure to control team member access to Claude.

Claude's advanced capabilities and human-like communication style influenced GitLab's decision to adopt the Claude Enterprise plan. One of Claude's key advantages is its expanded context window, which allows for more natural and context-aware conversations. McCaslin emphasizes, "It's a game-changer. I can have extensive conversations with Claude while maintaining the context of the entire chat."

Streamlining workflows across departments

GitLab has discovered a wide range of use cases for Claude across various departments, improving how teams collaborate and work. As McCaslin shares, "We are finding endless use cases for Claude. It's the most utilized new tool I've seen."

GitLab team members reported using Claude for Work across use cases, including writing, brainstorming, research, and problem-solving. These use cases support more specific workflows across the organization:

  • RFP responses: The sales team uses Claude to quickly generate and customize responses to RFPs, saving significant time on repetitive tasks.
  • Content creation and translation: The marketing team uses Claude to efficiently generate and translate content.
  • Documentation: Technical writers use Claude to rewrite and improve documentation, ensuring consistency and clarity.
  • Internal tool development: Developers use Claude to create small applications and scripts, introducing new automation into their workflows.
  • Data analysis: Teams upload reports and use Claude to ask questions and gain insights from the data.

Transformative impact and productivity gains

The impact of Claude extends beyond individual use cases, fostering a culture of efficiency, empowerment, and collaboration. "Everyone who uses Claude emphasizes that it enhances productivity. That is consistent across the board,” says McCaslin.

GitLab team members are taking on more complex tasks, using Claude as an extension of their capabilities. McCaslin shares, “Claude offers our team members a tool that feels like an extension of their work and expertise, allowing us to take on more complex tasks and deliver greater impact while ensuring GitLab’s IP remains private and protected.”

The ability to share specific chats has also fostered a collaborative environment around AI use. Team members are eager to share their experiences and discoveries with their colleagues. "There's a variety of people sharing links to chats to show the cool things they've done. The collaboration aspect is very powerful," McCaslin notes.

Looking to the future

GitLab is eager to integrate Claude into its products further through the Anthropic API and drive adoption of Claude AI internally, spurring innovation and adding value for customers and team members alike.

McCaslin sees the partnership between GitLab and Anthropic as a key driver of this future. "We continue to be impressed," McCaslin says. "Anthropic is a leader on the model development front, particularly at the speed of releasing models. The models are constantly getting better, faster, and cheaper. Together, we're not just adapting to the AI revolution - we're leading it."

GitLab Claude Enterprise case study | Claude by Anthropic