Case study | Claude Platform

Grab scales personalized merchant support across Southeast Asia with Claude

Industry:
Ecommerce
Company size:
Medium
Product:
Claude Platform
Location:
Asia Pacific

5.7pp increase

in merchant issue resolution rate

25% reduction

in negative merchant sentiment

Grab, Southeast Asia’s leading super-app, uses Claude to democratize business consulting for millions of merchant partners. With their Merchant AI Assistant, Grab gives businesses and everyday entrepreneurs access to the kind of expert guidance traditionally available only to large enterprises.

Key results with Claude:

  • 5.7 percentage point increase in resolution rate
  • 8% growth in inbound merchant conversations
  • 25% reduction in negative sentiment

The challenge of scaling personalized merchant support

Grab serves over 44 million monthly transacting users across mobility, deliveries, and financial services. Their merchant network ranges from small merchants to large retail chains across multiple countries, each with unique needs.

“One of our challenges stems from our rapid growth and extensive merchant network across Southeast Asia. We identified a crucial need: providing consistent, high-quality support to our merchant partners at scale,” said Chris Collard, Product Manager at Grab.

Traditional support models couldn’t efficiently serve this diverse merchant base while maintaining the personalized advice that drives success. Small merchants needed different support than more established ones, yet both deserved the same level of quality assistance. Grab faced the challenge of democratizing enterprise-level account management—making high-quality business recommendations available to every merchant partner, regardless of size, at any time of day across the region’s diverse markets and languages.

Choosing Claude for performance and partnership

Grab evaluated multiple AI models through rigorous testing of technical capabilities and real-world business impact. The team tracked model performance on merchant engagement and retention while interviewing merchant partners to understand their experiences.

“We ran evaluations focused on our GrabMerchant AI Assistant use case, and Claude models demonstrated the best performance for our requirements,” Collard explained. Claude’s ability to maintain an authentic and empathetic human tone when engaging with their wide range of users was especially important.

Beyond performance, Grab valued Anthropic’s approach to problem-solving, with collaboration that extended beyond simply licensing technology to include architectural support and shared evaluation frameworks. Collard adds, “Anthropic works alongside our teams to solve business challenges, making them a true strategic collaborator in our AI journey.”

How Claude creates a 24/7 business advisor

Claude powers the conversational heart of Grab’s Merchant AI Assistant. It processes merchant-specific data to deliver personalized recommendations tailored to each business. The Assistant operates across Grab’s 8 regional markets, seamlessly handling multiple regional languages while maintaining consistent quality.

The AI Assistant functions like a dedicated business consultant available around the clock, providing:

  • Practical guidance: Detects missing menu photos and guides merchants to add them step-by-step
  • Strategic recommendations: Suggests new menu items based on local trends and competitor analysis
  • Marketing insights: Offers advice on effective promotional campaigns when competitors boost sales through promos
  • Business analysis: Helps merchants analyze performance data and identify growth opportunities
  • Operational support: Provides guidance on navigating the GrabMerchant app and platform features

This approach transforms the Assistant from a simple help desk into a true business advisor that understands each merchant’s unique context and goals.

Grab product screen

Driving business growth across the region

Grab’s AI Merchant Assistant has transformed how merchants operate their businesses. It has become a trusted advisor they turn to throughout their entrepreneurial journey. Rather than just answering basic questions, Merchant Assistant engages in strategic conversations about growth opportunities and performance optimization.

This merchant success has created a ripple effect throughout Grab’s ecosystem. When merchants implement the assistant’s recommendations—like adding menu photos, launching targeted promotions, or optimizing their listings—consumers can find a more vibrant platform filled with engaging offers and diverse options. Better-performing merchants lead to satisfied customers, creating a virtuous cycle that strengthens the platform.

The Assistant’s deployment across diverse regional markets showcases Claude’s multilingual capabilities, ensuring a small vendor in Bangkok receives the same quality advice as a large restaurant chain in Jakarta, both in their preferred language.

Expanding AI’s role in regional commerce

Grab sees Claude as the long-term foundation for their merchant support ecosystem. The company plans to expand the Assistant’s capabilities and streamline development through standardized infrastructure for multiple engineering teams to contribute innovations more efficiently. The company is exploring MCPs for their backend infrastructure to accelerate new feature implementation across teams.

The company’s mission extends beyond technology to economic empowerment, ensuring that small and medium-sized businesses across the region as well as everyday entrepreneurs have access to the same quality recommendations and insights that drive success in the digital economy.