Case study | Claude Platform

Gradient Labs transforms financial services customer support with Claude

Industry:
Financial services
Company size:
Small
Product:
Claude Platform
Location:
Europe

80-90% resolution

rates for automated support

98% satisfaction

outcomes with AI automation

Gradient Labs is transforming customer support for financial institutions by building an AI-powered platform that follows standard operating procedures with the precision and reliability required in highly regulated environments.

With Claude, Gradient Labs achieves:

  • 80-90% resolution rates for customer support automation, with customer satisfaction outcomes that are as high as 98%
  • The flexibility to automate almost 80% of tasks within customer support and operations functions
  • Profitable outcome-based pricing that enables teams to automate complex resolutions
  • An AI Agent platform safe and compliant to work in regulated banks

AI for the most demanding regulatory environments

Dimitri Masin, along with Neal Lathia and Danai Antoniou, recognized an emerging pattern across customer support automation while at Monzo. Companies reported 40-50% automation rates, but were only automating simple queries that required minimal time anyway.

This insight revealed the real opportunity: automating complex, time-consuming queries that create meaningful operational impact. Rather than building a generic solution, Gradient Labs focused specifically on financial services, where their deep understanding of regulatory requirements, like detecting vulnerable customers and preventing unauthorized financial advice, allowed them to build appropriate guardrails from the start.

Selecting Claude for human-like responses and superior reasoning

After evaluating multiple AI models, Gradient Labs chose Claude to power the majority of its platform. ā€œClaude’s ability to generate more natural, human-like, and authentic responses compared to other models,ā€ said Masin, made it their primary choice for response formulation, intent classification, and reasoning over their knowledge graph.

Claude handles the most critical functions for Gradient Labs’ platform: understanding customer queries within context and executing standard operating procedures (SOPs) by determining appropriate next steps. ā€œClaude’s proficiency in understanding customer queries within the context of their knowledge graph to provide accurate responses and its effectiveness in executing SOPs by determining the next appropriate steps and utilizing relevant tools,ā€ said Masin.

Delivering results through intelligent automation

Gradient Labs leverages Claude across several key capabilities:

  • Intent classification and reasoning: Claude analyzes customer queries and determines the appropriate response path using Gradient Labs’ knowledge graph
  • Standard operating procedure execution: Claude follows complex multi-step processes required in financial services, determining next steps and utilizing relevant tools
  • Response generation: Claude creates natural, human-like responses that maintain the quality and tone required for regulated financial institutions
  • Knowledge graph integration: Claude understands customer queries within the context of Gradient Labs’ comprehensive knowledge base to provide accurate, contextual responses

Transforming customer support quality and efficiency

The impact on Gradient Labs’ clients has been substantial. Rather than focusing solely on automation percentages, the company prioritizes resolution rates for end-to-end query handling without human intervention. ā€œWe focus on achieving 80-90% resolution rates, which leads to real operational savings,ā€ said Masin.

This approach delivers meaningful value—while competitors might automate simple queries with minimal impact, Gradient Labs’ high resolution rates translate to substantial time savings for financial institutions. Their outcome-based pricing model, which includes tiered pricing for more complex resolutions, aligns their incentives with customers’ goals of achieving higher automation rates.

For customers, the experience feels seamless and professional. The AI handles complex queries with the precision and compliance awareness that regulated institutions require, while maintaining the conversational quality that customers expect from premium financial services.

Building the future of intelligent customer support

Gradient Labs envisions AI transforming customer support by handling repetitive tasks while enabling human agents to focus on complex, relationship-building work. ā€œAI handles the repetitive and often tedious aspects of customer support, freeing human agents to focus on more complex issues and providing exceptional, above-and-beyond service, similar to the early days of Monzo,ā€ said Masin.

Gradient Labs continues refining its platform to handle complex scenarios while maintaining the regulatory compliance and quality standards that financial services demand. With Claude as their core AI foundation, they can tackle advanced customer operations use cases, such as money laundering and fraud investigations, transforming how financial services deliver customer support.