Case study | Claude Platform

Graphite speeds up code review by 40x with Claude

Industry:
Software
Company size:
Small
Product:
Claude Platform
Location:
North America

800x faster

35 minutes vs 3 weeks for analysis

Human-level

performance on biomedical benchmarks

Graphite, a modern end-to-end developer platform, uses Claude to power their AI code reviewer that catches bugs and suggests fixes, transforming how engineering teams at companies like Snowflake, Asana, and Ramp approach software development.

With Claude, Graphite achieves:

  • 40x faster pull request feedback loop, from 1 hour to 90 seconds
  • 96% positive feedback rate on AI-generated comments
  • 67% implementation rate of suggested changes
  • Support for hundreds of thousands of pull requests across their customer base

The challenge of scaling modern code review

Code review is a critical bottleneck in modern software development. While big tech companies like Google and Facebook have sophisticated internal tools to manage this process, most engineering teams struggle with basic GitHub workflows. “The open secret in dev tools is that almost every company builds tooling on top of GitHub to improve it for teams,” said Tomas Reimers, Co-founder at Graphite.

Without proper tools, developers face mounting delays. They wait hours or days for feedback, then start another time-consuming cycle of fixes and re-reviews. In early 2023, Graphite explored AI-powered code review after receiving repeated requests from forward-thinking development teams. However, early experiments proved disappointing. “The models would hallucinate and confidently claim problems in pull requests that didn’t exist,” said Reimers. “When the bot generated incorrect but specific statements, people were frustrated.” The team needed something that could match human-level understanding of code while maintaining high accuracy.

Choosing Claude for superior code comprehension

After testing leading AI models, Graphite found that only Claude met their standards for code review. The team’s rigorous evaluation framework tested models against 500 pull requests, including synthetic and real-world examples with known bugs that even experienced engineers struggled to spot. “Claude was especially good at code understanding, which for code review is incredibly important,” said Alyssa Baum, Lead AI Engineer at Graphite.

The release of Claude 3.5 Sonnet marked a decisive breakthrough. Baum said, “Not only did our eval performance skyrocket, but it identified bugs in our test dataset that we hadn’t even realized were bugs.” Through A/B testing, the team confirmed Claude’s superior performance. “When Claude 3.5 came out, we plugged it into our system and the performance for our users was incredible.”

The partnership with Anthropic amplified these technical advantages. Anthropic’s team provided crucial guidance on evaluation frameworks and implementation strategies through a dedicated Slack channel. When Graphite’s October 2024 launch faced unexpected demand, Anthropic quickly helped scale their rate limits to meet customer needs. “We’ve had great support from the Anthropic team,” said Reimers. “We found it to be incredibly helpful just for getting advice on how we should structure our evals and our code in general.”

Transforming code review through advanced AI architecture

Graphite’s implementation combines Claude’s sophisticated reasoning capabilities with deep expertise in effective code review. Their architecture breaks complex code analysis into discrete steps, allowing Claude to excel at each specific task. The system employs multiple validation layers including voting, chain of reasoning, and self-critique to ensure only high-quality comments reach developers.

The platform focuses on objective bugs, not subjective suggestions. It addresses issues like:

  • Function parameter ordering errors
  • Copy-paste mistakes
  • Security vulnerabilities
  • Logic inconsistencies
  • Best practice violations

When issues are identified, the system automatically generates fix suggestions for developers to implement with a single click, reducing the traditional fix-and-review cycle time.

Graphite product screen
Graphite product screen

Delivering measurable impact for development teams

Graphite’s AI-powered approach has transformed the development workflow for their customers. Brian Michel from The Browser Company said, “Graphite Reviewer strikes a good balance between showing problems and not being annoying. It’s different from other AI tools because it actually works. I’m able to iterate faster and produce something that is workable faster. This helps as a single developer because you’re really not alone anymore.”

The impact extends beyond individual developers to entire engineering organizations. “Graphite has been a game-changer for the team at Ramp,” said Nik Koblov, Head of Engineering at Ramp. “The AI reviewer’s automatic comments catch subtle errors before they become bugs, helping us maintain quality without slowing down. Overall, Graphite has made our workflow smoother and more productive.”

This quality-at-speed advantage resonates across Graphite’s customer base. “Graphite Reviewer is impressively high-signal: it has already caught several real bugs before they make it to customers, which is a valuable addition to our developer workflow,” said Ben Kraft from Notion.

The system currently provides actionable feedback on one in five pull requests, nearing the industry standard of one in three receiving human comments. With 67% of AI suggestions leading to code changes and a 96% positive feedback rate, Graphite shows that AI can match human-level code review quality while operating at machine speed.

Looking ahead to AI-augmented development

Graphite envisions a fundamental transformation in software development over the next decade. Reimers said, “Our belief here at Graphite is 10 years from now, individuals aren’t going to write software. LLMs will write the majority of the code, and they’ll be guided by or collaborate with humans who connect their product to the outside world.”

Through their partnership with Anthropic, Graphite is leading this transformation. By automating time-consuming reviews, catching subtle bugs, and enabling one-click fixes, they’re freeing developers to focus on what humans do best – making high-level architectural decisions that shape the future of software. Together, Graphite and Claude are transforming code review from a bottleneck into an accelerator of human creativity and engineering excellence.