Case study | Claude Agent SDK

Greptile builds truly agentic code review with Claude Agent SDK

Industry:
Software
Company size:
Small
Product:
Claude Agent SDKClaude Code
Location:
North America

~90% cache hit rates

Prompt caching through the Agent SDK dramatically reduces costs and increases compute efficiency

1 million

Issues caught per month

Greptile builds AI agents that review pull requests with full codebase context. The company serves more than 2,000 organizations, from startups to enterprises like NVIDIA, Brex, and Coinbase, helping engineering teams catch bugs and anti-patterns before they ship to production.

With Claude Agent SDK, Greptile:

  • Achieves ~90% cache hit rates, dramatically reducing costs for both Greptile and self-hosting customers
  • Enables multi-hop code investigation that follows leads across git history, similar functions, and pull request context
  • Ships new capabilities faster by focusing engineering time on specialized tooling rather than harness infrastructure
  • Powers autonomous code review that iteratively investigates issues rather than following rigid workflows
  • Provides enterprise customers with cost-effective self-hosting options through efficient compute usage

The problem

In the AI code review space, most tools follow predetermined paths. They scan a pull request, run through a fixed checklist, and surface findings in a predictable sequence. But Greptile sees code review as an investigation, not a checklist. When a skilled engineer spots something unusual, they don’t follow a script. They dig deeper, examine context, trace history, and connect dots across the codebase.

Greptile’s team recognized this gap. They had built specialized tools for the investigative work: utilities for grabbing codebase context, finding semantically similar functions, retrieving git history, and more. But their orchestration layer forced these tools into a rigid flowchart. Each step revealed new information, but the system couldn’t act on those discoveries because it was locked into a predetermined sequence.

“We wanted to build a system where Greptile could be truly multi-hop and autonomous—where every step reveals new information, and the next step can be based on that information instead of following a rigid flowchart,” says Daksh Gupta, Co-founder and CEO, at Greptile.

The team needed an orchestration layer as intelligent as their tooling—one that would let their code review agent think like a skilled engineer.

Building an agentic code review system with the Agent SDK

The Greptile team considered building their own agent harness but quickly realized where their time would be better spent. “It became clear to us that the value was to spend all of our time building better tools for code review,” Gupta says. For a team of 10 engineers, that focus matters.

The Claude Agent SDK offered a powerful orchestration layer that would let them focus on their domain expertise rather than infrastructure. The decision also reflected a technical intuition: agent harnesses and models are tightly coupled. “It was clear to us that models and harnesses would be coupled, and the models were the best,” Gupta explains. “That was a really big advantage for the Anthropic SDK.”

Greptile uses Claude for multi-hop code investigation

Claude now powers Greptile’s investigative approach to code review. When the agent spots a calculation that looks unusual or a function that differs from similar ones across the codebase, it can autonomously decide what to investigate next. It might examine git history to understand why something changed, trace a commit back to its original pull request to read the context, or compare the code against patterns elsewhere in the repository. “It’s acting like an investigative reporter or detective,” Gupta explains. “We have all the tooling for the detective, and what we wanted was a really powerful orchestrator for it.”

Greptile runs on Opus 4.5. “We believe it to be the best coding model for everything we’re trying to achieve with detecting bugs and anti-patterns in code,” Gupta said. “The prompt caching works well for our use case, and the integration with MCP has been valuable.”

Greptile also makes heavy use of the SDK’s sub-agent capabilities. One sub-agent handles memory retrieval, pulling from a bank of information that includes coding standards the team has expressed, idiosyncrasies Greptile has learned about the codebase, and context from documentation, claude.md files, and cursor rules. This accumulated knowledge informs every review.

The team also uses hooks to inject determinism where it matters. For code review, this means ensuring that every file in a pull request gets examined—a guarantee that’s essential for enterprise customers who need thorough, consistent coverage.

The outcome

Greptile catches a precision calculation bug in NVIDIA’s PhysicsNeMo, then backs it up with evidence when the author pushes back.

‍

The shift to the Agent SDK delivered immediate efficiency gains. Greptile now achieves cache hit rates close to 90%, which translates to meaningful cost savings across their operation. For customers who self-host Greptile using their own Anthropic instances, this efficiency means they can roll out AI code review at larger scale without proportional cost increases. “Now with the Agent SDK, we have true autonomy—every step creates new information, and the next step can be based on that information,” Gupta says. “This has fundamentally changed how our code review agent operates.”

The deeper impact is in what Greptile can now build. “The Agent SDK has allowed us to ship faster with far more cost effectiveness and allows us to focus deeply on building specialized tooling,” Gupta says.“We can focus all our energy on building highly specialized tools for the specific types of things we want to achieve.”

Rather than maintaining harness infrastructure, the team invests that engineering time in the tools that make code review genuinely useful: better codebase understanding, smarter similarity detection, richer git history analysis.

The results show up in production. In one example from an NVIDIA open-source repository, Greptile flagged an issue that the reviewing engineer initially disputed. The agent responded with additional evidence—comparisons to similar functions across the codebase, relevant git history—and the engineer acknowledged the catch was correct. That kind of multi-step investigation, where the agent can defend its findings with evidence, is exactly what the agentic architecture enables.

Customers have noticed the difference. “Despite having a tech stack that has repeatedly proven difficult for AI to grasp, Greptile has delivered consistent review insights with a good signal-to-noise ratio that has won over even our most discerning engineers,” says Jarrod Ruhdland, Principal Engineer at Brex.

Greptile continues to expand what’s possible with the Agent SDK, building new capabilities that would have been far more difficult to develop and maintain without it. For a company reviewing over a billion lines of code each month, the ability to focus on domain expertise rather than infrastructure has become a strategic advantage.

“The Agent SDK has allowed us to ship faster with far more cost effectiveness and allows us to focus deeply on building specialized tooling.”
Daksh Gupta Co-founder and CEO, Greptile