Case study | Claude Platform

Gumroad’s customer support team ships code with Claude

Industry:
Software
Company size:
Small
Product:
Claude Platform
Location:
North America

300% increase

in new features shipped to production

4x faster

feature deployment with AI assistance

Gumroad, an e-commerce platform for digital creators, uses Claude to empower every team member to have a meaningful impact on its product. With Claude, Gumroad has seen improved customer support, faster feature shipping, and the creation of a “just fix it” culture across the company.

  • 300% increase in new features shipped to production
  • 4x faster feature deployment
  • Significant reduction in context switching for engineers to answer customer support tickets

Enhancing agility in a remote-first culture

Gumroad, an e-commerce platform for creators to sell digital products directly to their audience, wanted to deepen and solidify its innovative edge. As a remote-first, cooperative company, Gumroad’s success depended on empowering every team member to respond swiftly to customer needs and contribute to product development.

Sahil Lavingia, founder and CEO of Gumroad, shares, “Gumroad’s remote-first culture and cooperative business approach make it special. We’ve pioneered a unique model where team members, including customer support staff, contribute to product development.” This flat structure, while fostering innovation, created a need for tools that help non-technical staff contribute to technical tasks.

Lavingia approached AI cautiously. He explained, “I was concerned about its potential impact on creative industries.” However, his perspective shifted upon discovering Claude’s capabilities. “Seeing how Claude enhances productivity without replacing human creativity changed my perspective,” Lavingia explained. “I realized AI could be a powerful tool for creators and our team.”

Choosing Claude for speed, accuracy, and versatility

Gumroad chose Claude 3.5 Sonnet for its speed, accuracy, and versatility in coding tasks.

Claude 3.5 Sonnet is the only model fast and smart enough to assist in writing code more efficiently than a human engineer. It has virtually no hallucinations, which is important when writing code, and it’s super fast.

— Sahil Lavingia, Founder and CEO of Gumroad

Vatsal Kaushik from Gumroad’s customer support team, added, “Claude is also quite accurate at locating the appropriate files and sections of the codebase that require editing. This saves a lot of time for customer supporters who lack the contextual knowledge of engineers when dealing with an evolved codebase.”

Initially, some Gumroad engineers were reluctant to switch Integrated Development Environments to one that would support Claude, but every engineer has since made the leap. On convincing the team to switch, Lavingia says, “There’s no way to know how delicious something is without tasting it. To achieve that, I had to do a little ‘Founder Mode’ — but it did not take more than a couple months for the entire team of 30+ people to be on board.”

Claude improves customer support and expedites feature development

Since adopting Claude, Gumroad’s customer support team doesn’t just address queries—they proactively improve the platform.

“Our customer support team uses Claude to triage and often fix issues, reducing the load on our engineering team,” Lavingia explained. This enables support staff to take on tasks that previously required engineering intervention.

The following feature developments were led by the customer support team’s new capabilities:

  • Keyboard shortcuts for replying to tickets streamline response times
  • Sorting functionality based on creator earnings will improve user experience
  • Removal of assigned tickets from the “all” queue, enhancing workflow efficiency
  • Implementation of support ticket analytics, which provides valuable insights
  • Holistic updates to help documentation for comprehensive user guidance
  • Improved purchase lookup for quicker issue resolution

Kaushik adds, “Claude has effectively promoted us customer supporters at Gumroad. Just months ago, we primarily answered creators’ questions after they reached out. Now, not only do we resolve queries faster but also actively improve the platform by shipping features and squashing bugs.”

Gumroad mockup

Driving impressive business results and user benefits

The integration of Claude has improved Gumroad’s operations and user experience. Lavingia reported, “Quantitatively, the team has increased our shipping pace by 300% — shipping 4 commits in the time it took to ship 1.”

The impact extends beyond productivity gains. Gumroad has seen increased job satisfaction as team members expand their skills and contribute more directly to product development. For users, this translates to a more responsive platform that evolves to meet their needs, enhancing their ability to monetize their creative work.

Looking forward: AI-powered innovation for creators

Gumroad aims to create a more robust ecosystem for creators by leveraging Claude’s evolving capabilities, where AI enhances human creativity rather than replacing it. This positions Gumroad at the forefront of the e-commerce revolution for digital creators, with Claude as a key driver of their success and innovation.

Lavingia outlined prospects for Gumroad. He explained, “We’re exploring ways AI can help creators improve product descriptions and generate new product ideas. We’re also exploring AI applications for legal document generation, natural language account management, and automated content moderation.”

More generally, Lavingia envisions a future where AI empowers rather than replaces human creativity. “I don’t think artists, writers, and engineers will be ‘unemployed’ by AI. Instead, they’ll be promoted to directors, editors, and product managers. This is an exciting future for humans who enjoy being creative and thoughtful—like everyone we hire at Gumroad.”