Case study | Claude Platform

Harvey transforms legal work with Claude

Industry:
Legal
Company size:
Small
Product:
Claude Platform
Location:
North America

Under 1 month

deployment across enterprise platform

Highest performance

on BigLaw Bench evaluation

Harvey helps law firms and Fortune 500 enterprises revolutionize their approach to contract analysis, due diligence, and litigation by integrating Claude’s advanced reasoning into their domain-specific AI platform.

Key results with Claude:

  • Deployed Claude across the platform in under one month
  • Achieved one of the highest performance scores on Harvey’s proprietary BigLaw Bench evaluation
  • Delivered statistically significant improvements on complex workflows requiring long-context reasoning
  • Deployed Claude at enterprise scale and with enterprise-grade security and privacy.

Building AI for legal professionals requires processing thousands of documents with deep reasoning while maintaining the precision that legal work demands. With customers ranging from global law firms to Fortune 500 enterprises, Harvey needs AI models that excel at contract analysis, due diligence, compliance, and litigation support.

“Our secret sauce is this environment where we have domain experts embedded into teams and processes,” said Niko Grupen, Head of Applied AI at Harvey. “We have legal researchers who are former Big Law attorneys sitting alongside AI researchers and engineers. They whiteboard together from concept, mapping legal problems to model problems.”

This deep domain expertise drives Harvey’s rigorous approach to model selection. “Evaluation of models for domain-specific tasks is one of our core strengths at Harvey,” said Grupen. The company tests every model through BigLaw Bench, their proprietary benchmark that measures AI’s ability to complete real-world legal tasks. These outputs are graded for both substance—including accuracy, materiality, and hallucination rates—and form, such as tone, length, and formatting.

Harvey chose Claude for superior long-context performance

When Harvey evaluated models for their platform expansion, Claude delivered exceptional performance. “We found that Claude is one of the highest performing models on our evaluations,” said Grupen.

What distinguished Claude was its ability to handle long-context reasoning—critical for legal work involving extensive documents. “We’ve seen it perform really well on complex workflows that require long-context reasoning,” Grupen explained. “The ability to effectively reason over a maximally-utilized context window remains a significant challenge, and Claude performs really well at upper token thresholds.”

Harvey’s three-pillar evaluation process tested models through BigLaw Bench, real-world product environments, and unstructured assessments by both AI and legal researchers. Claude delivered statistically significant improvements on complex workflows where long-context reasoning proves essential. This performance, combined with Harvey’s commitment to offering their customers choice, made Claude an ideal addition to their platform.

Claude available across Harvey’s platform

Harvey customers can select Claude models across key product surfaces — including Assistant, Vault, and Workflows — to help review and draft documents faster, more efficiently, and in the voice and tone of their organization or end customers. The Workflows product, in particular, is well-suited for Claude’s instruction-following capabilities and ripe for customization.

“We’re taking complex legal tasks and turning them into end-to-end, interactive journeys. Instead of wrestling with natural-language prompts, you can engage with a Harvey agent that guides the process — proactively asking for input, asking the right follow-up questions, handling the heavy lifting behind the scenes, and surfacing intermediate work product for review.”

This human-in-the-loop approach is pivotal: “At every checkpoint you can step in—add, edit, delete, or reshape content—before giving it your stamp of approval.” Grupen explains, “The Harvey system then comes up with the final work product from there.”

Rapid deployment meets enterprise security demands

Harvey integrated Claude into their platform in under a month—remarkable speed for an enterprise deployment. “Initial feedback from beta testers has been quite strong,” Grupen noted.

The successful deployment required meeting stringent enterprise requirements: security and privacy standards, strict compliance protocols, and rolling out significant capacity across multiple regions (in accordance with local data processing requirements). This swift implementation reflected both Harvey’s technical capabilities and Anthropic’s support throughout the process. “Working with the Anthropic team has been a real delight. We’ve had support from day one—from leadership all the way to the implementation team,” Grupen shared. “We’re a company that moves at the speed of light, and having a partner that’s in the trenches with us goes a long way.”

With the addition of Claude to Harvey’s platform, legal teams can tackle their most complex matters with enhanced capabilities. Whether conducting due diligence on massive data rooms, drafting sophisticated agreements, or navigating intricate regulatory requirements, lawyers across Harvey’s global customer base have AI that understands the nuances their work demands.

Looking ahead, Harvey plans to expand Claude’s role in areas where deep reasoning matters most. They’re particularly excited about the growing interplay between models and agents, especially as they’re manifested in products like Workflows. “This ecosystem of models and their instruction-following capabilities become really important as we innovate,” said Grupen. “We’re optimistic about how we can evolve and grow together.”