Case study | Claude Platform

Hebbia helps knowledge workers save thousands of hours with Claude

Industry:
Financial services
Company size:
Small
Product:
Claude Platform
Location:
North America

1/3 of top 50

asset managers served

95% time reduction

with prompt caching

Hebbia is the AI platform for knowledge work, servicing over 1/3 of the top 50 asset managers as well as Tier 1 Investment Banks and Law Firms. Hebbia uses Claude to power their platform, analyzing vast amounts of complex documents and generating actionable insights.

Knowledge workers across industries face a critical challenge—processing, analyzing, and extracting insights from vast amounts of complex information efficiently and accurately. As the volume of data grows exponentially, traditional retrieval methods such as RAG fall short, unable to handle the nuance, context, and scale required for meaningful insights.

This challenge is particularly acute in finance and law, where workers must analyze thousands of dense documents to make critical decisions that require multiple steps of reasoning. The available tools compound the problem. Basic AI chat applications fail to handle 84% of real-world queries, according to Divya Mehta, Product Manager. “These questions required analyzing vast amounts of data across multiple documents. Simple retrieval of relevant text wasn’t enough—users needed comprehensive analysis to generate meaningful insights,” she explained. Users needed to analyze vast amounts of information across multiple documents to generate meaningful insights—something traditional tools couldn’t handle.

Why Hebbia chose Claude

Hebbia’s relationship with Claude is twofold—they offer it as a model choice for customers while using it to power core platform features. For customers, Claude excels at complex analysis tasks. “Users choose Claude for analysis over technical documents, credit agreements, or legal documents, especially when asking nuanced questions requiring detailed and descriptive answers,” Mehta said.

Internally, Hebbia leverages Claude to build key platform features, with meta-prompting being a cornerstone of their approach. “All of our meta-prompting in Hebbia is done using Sonnet,” Mehta explained. Meta-prompting allows Hebbia to automatically generate optimal prompts for different types of analysis tasks, essentially creating prompts that generate other prompts. Their prompt generator, for instance, was “largely inspired by the Anthropic prompt generator.” This sophisticated approach eliminates the need for users to master prompt engineering themselves.

“Investment analysts who leverage Hebbia love that they no longer need to become prompt engineers thanks to Hebbia’s ability to translate natural language into the most performant prompts,” notes Raymond Verbeke, Strategy Lead at Hebbia. This philosophy allows Hebbia to focus on their core innovation—orchestrating complex document analysis—while leveraging Claude’s proven capabilities for critical platform features.

How Claude powers the Hebbia platform

Hebbia’s Matrix lets users analyze hundreds of documents simultaneously. When users input queries, Claude helps in multiple ways:

  • Generates prompts for complex analysis
  • Provides metadata and quick summaries through Claude Haiku
  • Offers detailed analysis of technical documents via Claude
  • Enables natural language interactions so users don’t need to write technical prompts

Hebbia delivers speedy document analysis with Claude

Hebbia accelerates document analysis and improves accuracy by integrating Claude into their platform. The platform’s ability to handle massive document sets in parallel means “running 700 rows is actually not that different than running 10,” said Mehta. Speed is paramount for Hebbia’s customers, and the company is constantly innovating to deliver faster results.

They’re particularly excited about Claude’s prompt caching capabilities to speed up analysis. In their document processing, “the prompt is a handful of tokens, but the document is exactly the same every single time,” Mehta said. With 95% of tokens repeated across document analysis, prompt caching can reduce response times by up to 85%. This is key for follow-up questions, where users need rapid iterations on their analysis. “Customers want the best answer in the fastest amount of time,” Mehta noted. “With prompt caching, the minute users ask a follow-up question, we can load responses instantly.” This speed will let users dive deeper into their analysis, exploring different angles and insights in real-time.

Shaping the future of work

Hebbia envisions a future where AI augments knowledge workers’ capabilities, allowing them to transcend routine tasks and focus on strategic, high-value work. “Today’s smartest people graduate college and work in finance, consulting, or at law firms spending a majority of their time looking at documents, filling out spreadsheets, and doing mundane tasks,” said Mehta. By automating these time-consuming activities, Hebbia aims to unlock the full potential of human talent. “If you armed all knowledge workers with this technology, the industry could do so much more.”

Looking ahead, Hebbia is advancing toward their vision of a fully autonomous AI knowledge worker. “In three months, users will simply drop a folder into Hebbia, and it will orchestrate the analysis, split the document by categories, run all the matrices, and create the final report,” said Mehta. In five years, Hebbia sees AI evolving to achieve true autonomy, working alongside humans as an invaluable partner in knowledge work.

With Claude as a key enabler, Hebbia is not just changing document analysis—they’re reimagining the future of knowledge work, creating a world where humans are empowered to think bigger, dive deeper, and achieve more than ever before.