Case study | Claude Platform

Hostinger helps non-technical users build a website in minutes with Claude

Industry:
Software
Company size:
Medium
Product:
Claude Platform
Location:
Europe

3.5 million users

Served across 150+ countries

Minutes instead of weeks

to launch a fully functional website

Growing from a bootstrapped startup into a web services platform serving more than 3.5 million users across 150+ countries, Hostinger is on a mission to make the internet accessible to everyone. Their diverse customer base ranges from first-time bloggers to professional design firms, all drawn by Hostinger’s core pillars: reliable, high-performance web solutions, 24/7 user support, and exceptional affordability. Now the company has partnered with Anthropic to launch Hostinger Horizons, a website and app builder that transforms natural language prompts into fully functional online presences.

The problem

Aspiring entrepreneurs and creators come to Hostinger looking to bring their brilliant ideas to online life. At least half of this customer base, though, consists of business owners and creators who are experts in their own fields but lack coding skills, design expertise, and/or technical knowledge. Many of these new users, unfortunately, were abandoning their projects out of frustration before they finished or launched their website or app.

“The steep learning curve of traditional web builders was frustrating for these less-technical users, and this technical friction was driving substantial early-stage user churn,” said Dainius Kavoliunas, Head of Product for Hostinger Horizons. Simply making the existing platform easier to use wasn’t enough, though: these vanishing users were looking to describe their vision using natural language and have their site or app come to life instantly.

The company needed an AI solution that could serve as a true creative partner, not just another user tool. This meant finding technology that could interpret natural language user prompts to generate complete, multifaceted online presences – including functional codebases, conversion-optimized layouts, professional copy, and SEO-ready structures – all from a single interaction. Finding a way to do this would not just dramatically improve retention among Hostinger’s existing customers, but also open up a whole new market of creative users intimidated by traditional web building platforms.

With Claude, Hostinger:

  • Launched Hostinger Horizons, the first AI-powered coding tool with integrated e-commerce capabilities
  • Transformed web creation from a days-long technical challenge into a conversational process that takes just minutes
  • Enabled less-technical users to build custom applications and online stores through natural language prompts
  • Expanded their addressable market to include ambitious creators who previously couldn’t navigate traditional website builders
  • Banished the steep learning curve, delivered immediate results, and shrank early-stage user churn

From concept to launch in a single conversation

The natural solution, the company decided, would be an AI-powered website and web app builder they dubbed Hostinger Horizons. The goal was allowing less-technical users like entrepreneurs and business owners to simply describe their functional idea – say, a fitness tracker, or a specialized tool for their business – and have the system create actual, functioning applications customized to their specific needs.

Claude powers the core of Horizons, interpreting user descriptions to generate websites (complete with codebase, layouts, professional copy, and SEO structure) from a single API call. “Quality-wise, versus other models, we were blown away by the detail and scope of what Claude makes possible from a single API call,” Kavoliunas explained. The team found that Claude’s ability to understand complex, multi-step instructions allowed them to deliver unprecedented results with near zero technical overhead for users.

The Horizons application architecture was not a whole new build, but a hybrid combination of Claude’s code generation capabilities with Hostinger’s existing infrastructure. Kavoliunas, who led the Horizons project, said that the implementation proved remarkably straightforward. “Integrating Claude family models was a breeze,” he said. “The API documentation made it simple, clear and fast to get started.”

Claude handles prompt interpretation and code generation of ready-to-launch website components, while Hostinger’s platform provides related services like hosting, domains, and professional email. Most critically, Claude integrated with their own internally-built e-commerce engine that handles backend functionality like inventory, order management, and secure payments – making Hostinger Horizons the first ever AI-powered coding tool with integrated online store functionality.

The solution

Today, Hostinger Horizons delivers on what Kavoliunas calls their “no code, no wait” promise. Users begin by simply describing their idea in their own words. Within minutes, they receive a unique, fully functional website complete with professional copy, optimized layouts, and thoughtful design. They can iterate with the Horizons agent and, once satisfied, publish their new website with a single click. “Before, we offered tools that made a complex process easier.” Kavoliunas said. “Now, we offer a product that entirely removes complexity.”

The impact has been transformative for Hostinger’s customer base. One freelance graphic designer, previously frustrated by restrictive e-commerce platforms, used Horizons to describe their vision for a clean, minimalist portfolio site with a shop section to sell art prints, with categories for different sizes and a checkout. Within minutes, Claude helped Horizons generate a fully functional e-commerce site with product gallery, integrated payment gateway, and appealing design.

“This user was able to launch their business in a single afternoon, saving what would have been thousands of dollars and weeks of work with a traditional developer,” Kavoliunas said. “With Claude, we can finally fulfill the ultimate promise of our mission: we can help someone launch an idea they’ve been sitting on with virtually zero friction.”

Claude has also helped Hostinger’s bottom line. “Operationally, integrating Claude has significantly accelerated our feature development cycle for Horizons,” he continued. “Because the model is capable of understanding complex, multiple-steps instructions, we can prototype and deploy new application templates in response to user demand.” This is a major competitive advantage for Hostinger, he added.

Looking to the future

Hostinger views their partnership with Anthropic as central to their long-term mission of simplifying technology and empowering creators, and the launch of Hostinger Horizons is just the beginning. With each advancement in Claude’s capabilities, the team explores opportunities for new features like Hostinger Reach, an AI marketing assistant that designs and writes polished, mobile-ready emails.

But each new tool is simply part of the fundamental shift that’s already happened: the evolution from platform to partner. “We are no longer just a service provider,” Kavoliunas said. “Now we are an active AI-powered partner in the creation process, turning user vision into reality in minutes.”

‍

“The quality and the detail of what’s possible to achieve from a single API call from Claude models is quite mind blowing compared to other LLMs.”
Dainius Kavoliunas Head of Product for Hostinger Horizons