Case study | Claude Platform

HubSpot reclaims time for creativity with Claude

Industry:
Software
Company size:
Large
Product:
Claude Platform
Location:
North America

Up to 40% productivity increase

Across web development and content creation workflows

From 3-5 days to under an hour

Time savings when CSMs used Claude for direct troubleshooting of customer escalation workflows

Q&A
Q&A

HubSpot product and marketing leaders on scaling Claude Cowork

Read more
Claude Code

Anthropic's agentic coding tool. Claude Code understands your codebase, edits files, runs commands, and helps you ship faster.

Read more

HubSpot is an agentic customer platform that helps marketing, sales, and customer service teams drive growth. The company serves hundreds of thousands of customers worldwide, from startups to enterprise organizations, with tools designed to unify customer context to make growth easier and faster.

With Claude, HubSpot:

  • Achieved up to 40% productivity increases across web development and content creation workflows
  • Reduced complex technical troubleshooting from 3-5 days to under an hour
  • Accelerated developer onboarding, enabling new engineers to ship to production faster
  • Built hundreds of Claude projects across teams to centralize context and best practices
  • Shifted customer success conversations from product-focused to business outcome-focused

The problem

HubSpot’s teams faced a common challenge across the organization: too much manual work competing for too little time. Engineers spent significant hours on migrations and maintenance tasks—work that was necessary but didn’t directly add customer value. Marketing teams created endless content assets while struggling to maintain consistent context across campaigns. Customer success managers wanted to provide personalized guidance but couldn’t scale beyond their highest-priority accounts.

“I could be the best CSM and give the best strategic guidance, but without that handholding or accountability, I never saw the follow through,” said Sarah Caruthers, Senior Customer Success Manager at HubSpot. “It would take me an hour, maybe even more, to create personalized content for a customer. I had to reserve that personalization for key customers rather than applying it to my full book of business.”

On the engineering side, the challenge was navigating HubSpot’s distributed codebase—thousands of services interacting with each other daily. When teams needed to tackle large-scale migrations or understand unfamiliar code, the learning curve slowed everything down.

The team ran internal benchmarks using a battery of engineering tasks from real HubSpot work. Claude consistently required the least human intervention to reach finished solutions.

Choosing Claude for integration and intelligence

After evaluating multiple AI tools, HubSpot identified Claude as one of the preferred solutions in their AI tech stack. For engineering, Claude Code’s MCP support was decisive—it allowed the team to connect Claude directly to HubSpot’s existing services and internal systems.

“When Claude Code came out with Model Context Protocol (MCP) first-class citizen support, we were excited to give it a go,” said Francesco Signoretti, Engineering Lead on HubSpot’s Developer Experience AI team. “It did a superior job compared to some of the other tools we were developing or trying when it comes to solving real problems that HubSpotters were tasked with on a day-to-day basis.”

The team ran internal benchmarks using a battery of engineering tasks from real HubSpot work. Claude consistently required the least human intervention to reach finished solutions. Signoretti noted a particular improvement with Claude Sonnet 4.5: “I’ve seen Claude Sonnet 4.5 asking for four pieces of information at the same time, whereas Claude Sonnet 4 was more sequential in the way it asked for information,” Signoretti said. “That allowed us to speed up the development process even further.”

For marketing and customer success, Claude projects were the catalyst for adoption. “Once somebody’s done the hard work of finding the right context and creating a project with strong instructions, it just starts getting used and adopted,” said Kipp Bodnar, Chief Marketing Officer at HubSpot. “Those projects covered the tangential use cases that other teams needed.”

‍

Francesco Signoretti, Engineering Lead on HubSpot’s Developer Experience AI team

The outcome: HubSpot uses Claude across engineering, marketing, and customer success

Claude now supports multiple teams across HubSpot’s organization. Engineering uses Claude Code for development work, connecting it to HubSpot’s infrastructure through MCP. Marketing relies on Claude projects and artifacts to centralize campaign context and create content faster. Customer success managers use Claude to prepare for customer conversations and generate personalized follow-ups.

“One of the things we love about Claude is that it has really good taste, and marketing’s all about taste,” said Bodnar. “The Claude models have always been very strong at writing, whether it be writing code or writing prose.”

The impact is measurable across departments. Marketing reports a 40% productivity increase across web development and content creation workflows, thanks in part to the use of Claude. Customer success managers who once spent hours crafting personalized follow-ups now generate them in minutes, freeing time for deeper strategic conversations.

“Claude gives me the support and time to be a more strategic partner for my customers,” Caruthers says. “As a result, they’re now telling me our conversations are more meaningful than ever.”

Engineering uses Claude Code for development work, connecting it to HubSpot’s infrastructure through MCP.

For engineering, the changes run equally deep. During HubSpot’s 2025 rebranding, teams used Claude Code to accelerate a frontend migration that would have otherwise required months of manual work. New engineers now ship meaningful code to production faster than ever. “An intern recently joined my team and they’ve shipped updates to production much quicker compared to when I joined HubSpot four years ago,” said Signoretti.

Looking ahead, HubSpot sees Claude models as fundamental to how businesses will operate. The company’s internal success with Claude demonstrates the transformative potential for businesses everywhere. “Claude can be a huge support to those who need it, from small business owners to growing organizations and beyond.” said Caruthers.

For engineers, the shift is about more than productivity. “Claude Code has helped me become a better engineer,” said Signoretti. “As AI continues to evolve, I expect my role to become more and more creative—unlocking a lot of time for system design, as well as understanding the ideal user workflow that we want to develop.”

*Quoted statistics are based on HubSpot’s internal analysis of select customer implementations within specific departments through 2025. Metrics are illustrative only; results vary by configuration, usage, and context.

“One of the things we love about Claude is that it has really good taste, and marketing’s all about taste.”
Kipp Bodnar Chief Marketing Officer, HubSpot