Q&A | Claude Cowork

HubSpot product and marketing leaders on scaling Claude Cowork

Industry:
Software
Company size:
Large
Product:
Claude Cowork
Location:
North America

Hundreds of marketers using Claude Cowork

across HubSpot’s marketing organization

Multi-week internal builds compressed to three hours

Case Study: HubSpot
Case Study: HubSpot

HubSpot reclaims time for creativity with Claude

Read more

HubSpot is an agentic customer platform that helps marketing, sales, and customer service teams drive growth. Both product and marketing teams at HubSpot are scaling Claude Cowork across teams. We spoke with nine HubSpot leaders to walk through how their teams are using Cowork in practice.

How did your teams first start using Claude Cowork, and what were you hoping it would help with?

Chloe Tambe, Director, AI Transformation: The HubSpot Marketing team didn’t come to Cowork as strangers to Claude. We were already extensive Claude users: individual chats, shared projects, artifacts, integrations woven into daily work. So when Cowork came along, the question wasn’t “should we try this?” It was “how fast can we go further?”

Cowork’s automation really appeals to the Marketing Team. We have hundreds of marketers with very different jobs, and the administrative load is real. Cowork gives us the ability to schedule and run tasks even when people are offline, taking busywork off their plates so they can focus on actually being marketers. A thought partner that works alongside the team, not just on demand, is a meaningful shift.

Kathie Lui, Product Manager, Central AI: The specific pain point was connector sprawl. As Claude Cowork rolled out across HubSpot, I was managing requests to add new tool integrations through ServiceNow requests and Asana tickets, while simultaneously fielding questions in Slack, tracking approvals in Google Sheets, and coordinating with our security review team. It was the same kind of work happening in four different places. Cowork didn’t just help with one workflow. It was the first tool that could sit on top of all the others. For someone who collaborates across a lot of different teams and platforms, that continuity is a big shift.

Walk us through a specific Cowork workflow that’s become part of a regular routine for your team.

Sejal Parikh, Staff Product Manager: The biggest shift was thinking about skills as team assets, not personal ones. If I’ve built a workflow that saves me 30 minutes a day, my whole team probably needs it too. We have a team-level context repository where customer insights, decisions, data analysis, RFCs, and key Slack threads all live in one place, so any of us, or any agent, can pull from the same source instead of redoing the research. Run agents in parallel for the heavy lifting, it saves time and keeps your own context window clean. We also share skills for repeatable tasks so anyone on the team can use them.

Tim B., Principal AI Technical Specialist: I needed to build an internal AI enablement hub for our blog team: walkthroughs, prompt frameworks, Loom tutorials, polished UI. The kind of thing that normally takes weeks of wrangling across HubSpot’s scattered doc infrastructure. Instead I built it as a Claude artifact on our enterprise plan, gated to HubSpot by default, using skills I built and iterated on in a single Cowork session. The flow: record a Loom, paste the transcript, a skill I built converts it into a formatted walkthrough and links the video automatically. All my reference context lived in a local folder Cowork could reach directly. No upload loops, no re-establishing context. Full V1 in about 3 hours. Updates now take as long as it takes to record a Loom.

Oscar Estrada, Senior AI Creative Technologist: I built a dashboard for my team that tracks all the AI video tools we’re piloting. That dashboard is a Claude artifact that uses a JSON file on the back end, containing the entries for the various tools, with all the metadata that populates the dashboard. I also have a Claude skill that’s in charge of updating that dashboard periodically with new information pulled from notes, meetings, and other web sources. The dashboard also connects users to trainings and workflows. Leveraging Cowork’s file system access and sub-agents has been key in helping me keep the JSON file up to date.

“Cowork gives us the ability to schedule and run tasks even when people are offline, taking busywork off their plates so they can focus on actually being marketers.”
Chloe Tambe Director, AI Transformation, HubSpot

When you’re using Cowork to generate first drafts of documents or plans, what do you provide as input, and how usable is the initial output versus what you end up revising?

Daniel Jacobson, Director of Product Management, Developer Products: Most of my first-draft work in Cowork is strategy memos and decision docs. The input is usually a short brief plus pointers: a Slack thread or a meeting transcript. I wrote a memo-writer skill that captures my voice and decision frameworks so I don’t have to re-prompt that every time. The first output is usually 60 to 70% of the final shape. It pulls in context from connectors I didn’t have to paste. Most of my revision is sharpening claims, cutting hedge language, and adding the spiky take only I can write. The unlock isn’t “AI writes my doc.” It’s that the time from idea to reviewable draft collapsed from two hours to twenty minutes.

Estrada, Senior AI Creative Technologist: When I’m building docs, I provide multiple inputs, including Slack messages, documents, Asana tasks, and anything that can be connected to Claude. What I find most helpful is having Claude list its assumptions and ask me any questions it needs before building the doc. Cowork also makes it easy to edit docs without having to copy and paste from the artifact to a separate file and back. If I’m creating a type of document multiple times, I usually create a skill for it. That gets me over 80% of the way there.

Maggie Flinn, Lead Program Manager: I give Cowork the raw materials and a clear ask. For a recent enablement roadmap, I described the parameters: quarterly goals, monthly milestones, focus on user engagement across our AI tools, plus context about team structure, adoption data, and governance needs. What came back was a six-pillar roadmap with phased goals across the full year, specific deliverables on timelines, and a logical progression from foundation to scale to optimization. That structural thinking is what saves the most time. Organizing parallel workstreams into a coherent, sequenced plan is what would normally take me hours. Instead I was refining a draft that already had a point of view.

For executive decks, same pattern. I upload raw analysis from a tool rollout and say “8 slides, cut the granular data, spotlight adoption momentum, end with three asks.” I get back a narrative arc with speaker notes and strategically placed data points. The structure and framing are usually 80 to 90% usable. Where I do rework is the stuff that requires my context, like pressure-testing whether the asks are realistic given actual resourcing constraints.

Iteration matters. I don’t take the first output and run. I’ll say “flag where I’m under-resourced” or “reframe this as an ask instead of a status update.” Each round sharpens it. The workflow is now less “generate and hope” and more fast collaborator who gets me to a strong starting point in minutes. Now I spend more time on judgment calls.

What surprised you most about how Cowork has spread inside HubSpot?

Kolin Koehl, Sr. Director of Product Management, GM of Service Hub: How quickly it clicked for PMs. It started as a pilot and immediately turned into us onboarding our entire PM org. We have a Slack channel for PMs to share their AI experiments, and after rolling out Cowork, PMs filled it with demos of how they set up their Cowork brain and what workflows they’re executing. The learning was contagious. Cowork is not just a tool for PMs, it’s a new way to get product work done.

How did this work look before Cowork, in terms of time and people involved?

Tim B., Principal AI Technical Specialist: Before Cowork, the content wasn’t hard, the infrastructure was. At HubSpot, building something polished and gated for non-technical writers means filing requests, learning new tools, or producing something that looks DIY. The bigger hidden cost was context: before using Claude Cowork, I’d be manually uploading docs and re-establishing context every session. Now everything lives in one local folder for the entire build. One person, one session, three hours with rave feedback the same week. The quality was way better than it would have been without Cowork. A multi-week project with multiple teams involved is now typically reduced down to a few hours.

Jon Blackwell, Manager, Business Systems: Writing a Business Requirements Document used to be the part of every project that nobody looked forward to. The process was the same every time, and not in a good way. It involved reviewing handwritten notes, comparing versions across the team, and coordinating reviews before anything could be finalized. It was days or weeks of overhead before the real work could begin.

Now, the BRD shows up to the kickoff meeting before we do. Using Cowork, we developed custom document-formatting skills built specifically for how our team works. By the time we sit down for that first meeting, a first draft is already built. As the project moves forward, meeting transcripts and new inputs get added to the session, and the document evolves with them.

Cowork
Cowork

Give Claude access to your local files and let it complete tasks autonomously. Agentic capabilities for non-technical knowledge work.

Read more
“Using Cowork, we developed custom document-formatting skills built specifically for how our team works. By the time we sit down for that first meeting, a first draft is already built.”
Jon Blackwell Manager, Business Systems HubSpot

What advice would you give to another team thinking about getting started with Cowork?

Jacobson, Director of Product Management, Developer Products: Three things made this work for our team. First, build skills, not prompts. The first time I asked Claude to write a memo, the output was generic. The hundredth time, with a memo-writer skill that captured my voice and decision frameworks, it was 70% there. Skills compound. Prompts don’t. Second, connect everything. The leverage isn’t the model. It’s the model with access to your Slack, transcripts, Calendar, issue tracker, and Gmail. A daily briefing that pulls live data is worth ten generic productivity tools. Wire up connectors before you spend time prompting.

Third, treat your personal and team knowledge bases as architecture. Information scaffolding improvements often compound as much as, or more than, model improvements. Spend the time investing in your information scaffolding and it will pay dividends. Pitfall: don’t let it stay generic. Week one feels magical, week five feels disappointing if you didn’t invest in scaffolding. Skills + connectors + structured memory turn it from a chatbot into a thinking partner.

Blackwell, Manager, Business Systems: Don’t skip the setup. Invest time upfront to establish your connections, identify relevant pre-built skills, and configure settings that fit your workflow. Build out a thorough personal context file. The more context Claude has, the more useful its outputs will be. Think of it less like configuring software and more like onboarding a new teammate. An early win: start with a Mission Control Dashboard. Once your connections are configured (Google Drive, Asana, Slack, calendar), Claude can pull context from all of them into one place. It’s a low-effort, high-visibility win that makes the power of connected context tangible, and tends to be the moment teams go from curious to convinced.

Parikh, Staff Product Manager: The skill I’d never give up is my daily reflection. It pulls from Gmail, Calendar, Fellow, Slack, Google Docs, and Linear and hands me a short EOD recap with top follow-ups already drafted in my voice. A writing style guide skill keeps every draft sounding like me. My context lives in my Obsidian vault, so I move between Claude Code and Cowork without losing anything.

Koehl, Sr. Director of Product Management, GM of Service Hub: Feed it your actual work. Tell it to run your weekly competitive analysis and ask it to find pain points in customer interviews you may have missed. If you only use Cowork for five-minute chores, you’ll never feel the step-change in leverage.

‍

Skills explained

Where do Skills fit in the Claude stack alongside prompts, Projects, MCP, and subagents? Learn what tool to use when—and how they work together.

Read more