Case study | Claude Platform

Humach enhances AI-powered customer experience solutions with Claude

Industry:
Software
Company size:
Small
Product:
Claude Platform
Location:
North America

15-20% increase

in operational efficiency

20% increase

in customer support automation

Humach, a customer experience solutions provider, uses Claude to power AI-assisted agents and digital workers that streamline customer interactions across multiple channels. By leveraging Claude in Amazon Bedrock, Humach has created a comprehensive, one-stop solution for customer experience management.

With Claude, Humach delivers:

  • 15-20% increase in operational efficiency
  • 20% increase in customer support call automation
  • Improved customer satisfaction through expanded self-service knowledge
  • Increased scalability and flexibility in CX operations

Transforming digital customer interactions

Humach (humans + machines), a leader in customer experience solutions for over 35 years, wanted to modernize and future-proof their business by adapting to the new digital and AI-driven landscape. Bruce Sharpe, Chief Product Officer at Humach, recognized the need to revolutionize their CX operations by introducing real-time insights into customer interactions and enhancing their digital agent layer. Their goal was to manage repetitive requests and empower customer self-service, demonstrating a new approach to customer experience.

Humach aimed to enable human agents to handle more complex customer interactions, leading to higher job satisfaction, longer agent tenure, and better customer experience. In a time of global service shortages, effective customer self-service was key to preventing undesirable call experiences and customer dissatisfaction.

Choosing Claude for versatility, accuracy, and integration

To address these challenges, Humach partnered with Innovative Solutions, an Amazon Web Services (AWS) Premier Tier Services partner specializing in AWS AI and machine learning services. Travis Rehl, CTO at Innovative Solutions, led the implementation of Large Language Model Technology from Amazon Bedrock, providing access to various LLMs, including Claude.

Humach and Innovative Solutions chose Claude in Amazon Bedrock for several key reasons:

  1. Versatility: Claude’s ability to handle multiple use cases within a single model family was a significant advantage. Kelly Uhlrich, COO at Humach, emphasized the importance of a unified solution for customer experience management without relying on multiple vendors.
  2. Accuracy: Claude demonstrated superior responsiveness and output quality compared to other models, ensuring high-quality customer interactions.
  3. Integration: Claude’s availability in Amazon Bedrock simplified deployment and management, allowing seamless integration with Humach’s existing AWS infrastructure.
  4. Cost-effectiveness: By using a single model family for multiple tasks, Humach avoided integrating disparate solutions, saving time and resources in implementation and maintenance.

How Claude powers Humach’s comprehensive CX solution

Innovative Solutions collaborated with Humach to develop a Custom Language Model (CLM) framework for Humach-specific and customer-specific interactions. This solution, powered by Claude in Amazon Bedrock, integrates various AI functionalities into Humach’s mAI Pilot platform:

  • Digital Voice Agent: Enables natural language interactions with customers through voice channels, providing quick and accurate responses.
  • Live Agent Assistance: Helps human agents by summarizing information and providing relevant knowledge during customer interactions.
  • Custom Language Models (CLMs): Processes and indexes client-specific content, creating tailored knowledge bases for digital and human agents.
  • Sentiment Analysis: Analyzes customer interactions for insights on sentiment and satisfaction.
  • Content Classification: Categorizes and organizes large volumes of customer and business data for easy retrieval and analysis.

This solution allows Humach to offer a fully integrated, AI-powered CX platform without relying on multiple vendors or technologies.

Transforming customer service efficiency and quality

The collaboration between Humach and Innovative Solutions, leveraging Claude in Amazon Bedrock, has significantly improved Humach’s customer service operations. The solution has led to a 15-20% increase in operational efficiency through optimized Custom Language Model responses. Additionally, Humach has automated about 20% of calls through customer adoption of AI-powered self-service options.

Claude’s assistance has also transformed human agents’ work. By quickly summarizing relevant information and providing context-aware suggestions, Claude helps agents resolve customer issues faster and more accurately. This improves customer satisfaction and enhances job satisfaction for agents by reducing repetitive tasks and allowing them to focus on complex, high-value interactions.

The impact extends to Humach’s clients as well. The AI-powered platform provides self-service knowledge that enhances customer satisfaction and empowers users to find answers quickly and efficiently without having to speak to a live agent. This solution enables Humach’s clients to deliver superior customer experiences while optimizing operational costs.

Looking forward: The future of AI in customer experience

As Humach innovates in the CX space, they see AI playing a crucial role in shaping the future of customer interactions. Bruce Sharpe envisions a world where AI-powered digital workers handle complex tasks based on natural language requests, eliminating the need for elaborate, predefined workflows.

“Think of it as an individual persona that you can send information or requests to, and it does it on your behalf,” explains Sharpe. This vision aligns with Humach’s commitment to blending human expertise with advanced AI capabilities.

Humach plans to expand its use of Claude and other AI technologies to enhance its mAI Pilot platform. They’re exploring advanced features like AI-powered testing and evaluation of their own systems, deeper sentiment analysis, and sophisticated content generation.

By partnering with Anthropic and leveraging Claude’s capabilities, Humach aims to stay at the forefront of CX innovation. They see Claude as a key enabler in their mission to provide more personalized, efficient, and satisfying customer experiences while empowering human agents to focus on high-value interactions.