Case study | Claude Platform
Hume AI creates emotionally intelligent voice interactions with Claude
Hume AI uses Claude to power natural, empathetic voice conversations that help their customers build trust with users in healthcare, customer service, and consumer applications.
Key impact metrics:
- Over 2 million minutes of AI voice conversations completed
- 36% of users choose Claude, higher than any external LLM integrated with Hume’s speech-language foundation model
- 80% reduction in costs and 10% decrease in latency through prompt caching
From emotion research to AI innovation
Alan Cowen’s journey to founding Hume AI began over a decade ago during his PhD research in Psychology at Berkeley, where he pioneered the use of AI to understand human emotions. Cowen said, “About 15 years ago, people were interested in understanding expressive behavior, voice and facial expression, and were classifying it in a reductive way.” His groundbreaking research revealed that traditional approaches missed over 80% of the information present in human expressions.
This work led to collaborations with Google and Facebook’s affective computing teams, where Cowen advocated for integrating deeper emotional understanding into AI models. Cowen said, “I was an early advocate within those organizations for building empathy into AI models.” Recognizing the need for more comprehensive data and research, he founded Hume AI in 2021 to advance the field of emotionally intelligent AI.
A vision for emotionally intelligent AI
Hume AI was founded to build AI systems optimized for human wellbeing. “We want the AI to understand what frustrates and confuses you, because it understands your voice and not just what you’re saying. It can then learn from that and better understand your personal preferences,” said Cowen.

Why Claude stands out for voice interactions
After evaluating multiple AI models, Hume chose Claude for its unique combination of capabilities. The decision came down to Claude’s vibe and natural conversational abilities. “Claude is very eloquent,” said Cowen. “It has a really good personality that people enjoy talking to.”
Claude’s reliability in following complex prompts was crucial for diverse use cases, while its emotional intelligence excelled at interpreting user expressions. The model’s extensive context handling for long conversations and built-in safety features reduced development overhead, making it ideal for powering Hume’s voice platform.
Powering EVI: Hume’s Voice-to-Voice AI Platform
At the heart of Hume’s technology is EVI, their flagship voice-to-voice AI platform. EVI represents a breakthrough in conversational AI, capable of understanding and responding to users with natural, emotionally intelligent voice interactions. The platform can detect nuances in a user’s tone of voice and generate responses with appropriate emotional resonance, while supporting a wide range of personalities, accents, and speaking styles.
“By integrating Claude with EVI, we’ve created something truly special. Claude’s natural language capabilities and emotional intelligence complement EVI’s voice processing abilities perfectly, enabling fluid, context-aware conversations that feel remarkably human,” said Cowen.
Hume’s Claude-powered EVI platform enables compelling use cases:
- Practice sessions for difficult emotional interactions
- Mental health support conversations
- Customer service interactions
- AI tutoring
- Personal digital assistants

Measurable impact for customers
The integration of Claude with EVI has driven remarkable adoption and engagement across Hume’s platform. Users have conducted over 1 million distinct conversations totaling nearly 2 million minutes of interaction time, with an average conversation lasting 3 minutes and many extending beyond 30 minutes. Developers have created hundreds of thousands of custom EVI configurations, with Claude models being the most popular choice, commanding 36% of all specified AI model selections.
“Our users say that they love Claude 3.5 Sonnet, and find its personality fits really well with EVI. One customer is using EVI for immersive coaching simulations, helping managers practice delivering feedback to a defensive direct report. They’ve found Sonnet through EVI adapts to complex personality traits throughout a long conversation,” said Cowen.
The technical benefits have been equally impressive. Prompt caching has helped Hume reduce costs by 80% and decrease latency by 10% or more. Hume encourages their customers to look beyond traditional metrics to measure impact through the lens of user wellbeing. They track not just customer satisfaction but also how interactions affect users’ overall experience over time.
Hume encourages their customers to look beyond traditional metrics to measure impact through the lens of user wellbeing. They track not just customer satisfaction but also how interactions affect users’ overall experience over time.
Looking ahead to a voice-first future
Hume envisions a future where voice becomes the primary interface for human-AI interaction, driven by its inherent advantages in speed and emotional expression. Cowen said, “In a few years, voice AI will be omnipresent, serving as the primary interface for human-AI interactions. Voice AIs will have human-level emotional intelligence and indistinguishable voices. They’ll speak all languages and be embedded in almost every software product, smartphone, and wearable.”
As this future approaches, Hume sees personalization as key to building trust. “People will need their own personal AIs,” said Cowen. “From a psychological perspective, it just makes sense for this to have recognizable voices. You recognize this AI as your personal AI based on its voice, and there’s a big psychological impact of that.” This vision of personal, trusted AI assistants will be crucial as AI-powered interactions become more prevalent in daily life.
The alignment between Hume and Anthropic’s core values and long-term vision makes their collaboration powerful. Both are committed to research-driven development and responsible AI prioritizing human wellbeing. “Hume and Anthropic are mission-driven, research-based companies with strong scientific cultures and a long-term focus on AI alignment,” said Cowen. Together, we aim to ensure that as voice AI becomes ubiquitous, it optimizes for human wellbeing and builds genuine trust with users.
