IFS Nexus Black builds AI-powered software for companies in manufacturing, field service, energy, aerospace, and defense—industries where keeping planes in the air, power grids running, and factory lines moving isn’t negotiable.
Their flagship product, Resolve, is an AI assistant built on Claude that works alongside engineers on transmission poles, in engine rooms, and out in the field—spotting what humans might miss by analyzing equipment images, correlating sensor readings, and catching problems before they become failures.
With Claude, IFS Nexus Black:
- Helps manufacturers move from reactive repairs to predictive maintenance—William Grant & Sons is set to save millions annually at one distillery site
- Resolves faults in assets at a plant, site or in the field 25% faster with AI that works for engineers in the field
The challenge
Industrial companies need AI that works in their actual operating environments. Engineers can’t type into a chatbot when they’re wearing gloves. Offshore wind farms need systems that work without signal. Manufacturing plants require solutions that speak the language of their 40-year-old machinery.
In these environments, one mistake prolongs a power outage, shuts down a production line, or costs millions in wasted inventory. Results need to happen fast.
IFS Nexus Black brings together AI specialists and the industrial knowledge of IFS, a global software company with four decades of experience across manufacturing, energy, utilities, telecoms, construction and engineering, aerospace and defense.
Claude enables production-ready AI for critical industries
Claude’s capabilities opened up approaches that weren’t possible before. Resolve uses Claude’s multimodal capabilities to analyze thousands of equipment images, correlate sensor readings, and connect patterns across visual inspections and operational data to catch problems before they become failures.
The Model Context Protocol (MCP), built and open-sourced by Anthropic, facilitates easier connections between systems—including legacy infrastructure that has traditionally been challenging to integrate. This enables Claude to bridge data silos that have long complicated industrial operations. And Skills by Claude helps IFS manage the complex context that comes with decades of industrial data—ensuring engineers get relevant, accurate information without drowning in documentation.
“We’re working in environments where safety and compliance aren’t optional,” said Kriti Sharma, CEO of IFS Nexus Black. “If you don’t build AI safety-first in our world, lives are put at risk.”
Anthropic’s commitment to safe and reliable AI aligns with the operational requirements of industries where system failures have severe consequences.
Transforming a Scottish distillery’s operations
William Grant & Sons—whose iconic distilleries produce Grant’s whisky and Hendrick’s gin—had just completed a major expansion at their facility on Scotland’s west coast. They saw an opportunity to improve efficiency in their operations.
Fragmented data meant technicians had to react to problems instead of preventing them. 38% of repairs were reactive, leading to costly downtime.
With Resolve, the distillery can now predict failures before they happen. The solution reads complex plant schematics like a trained engineer and connects to existing sensors to catch problems early. During repairs, it diagnoses faults in real time, thanks to Claude’s multimodal capabilities combined with IFS’s domain expertise.
“IFS Nexus Black understood our industry—they weren’t trying to apply something generic,” said Badri Narasimhan, Chief Technology & Business Growth Officer for William Grant & Sons. “It’s been innovation that’s practical, fast, and connected to results, not theory.”
The distillery has slashed downtime and boosted output, and the team estimates that these changes will save them £8.4 million a year at this one site alone—once they are in business-as-usual mode.
Moving disaster relief beyond clipboards
The team used Anthropic’s Agent SDK to develop agentic capabilities that can coordinate across multiple field service workflows, from initial diagnostics to parts ordering and final verification. And possible use cases extend from the factory floor to disaster recovery efforts.
Resolve is assessing when storms could intensify and identifying which areas face the highest risk of disruption. Utility technicians are then directed to the highest-priority sites, and teams across different utilities are coordinated for a faster response. On-site, Resolve acts as an extension of an engineer’s expertise—advising on repairs based on image or video capture and automatically redirecting essential parts.
The outcome
Resolve represents the first major product from IFS Nexus Black’s work with Anthropic, but the applications will continue to extend beyond emergency response and manufacturing.
“Industries like these may not make headlines,” said Kriti Sharma. “But there’s a quiet transformation happening here—supporting the workers who keep the lights on, the shelves stocked, and the world turning.”
“With Anthropic, the AI we build goes where it’s needed most.”
