Case study | Claude Enterprise
IG Group boosts productivity and saves operational costs with Claude for Work
IG Group, a global leader in online trading and financial services, uses Claude for Work to streamline internal processes across teams and departments. By empowering employees with Claude’s capabilities, they have enhanced productivity, accelerated time-to-market, and delivered significant cost savings.
With Claude, IG Group saw:
- 100% productivity increase in certain cases
- 70 hours saved weekly for analysts with AI-assisted analytics and query handling
- Less than 3-month payback period on their AI investment
- Triple-digit improvements in speed-to-market
- Significant reduction in outsourcing costs
Meeting complex challenges in global financial services
IG Group operates in a highly regulated financial environment across multiple international markets, creating unique operational challenges. Their teams need to produce high-quality content in different languages while navigating complex regulatory requirements and responding quickly to market changes. The technical and strategic communications require precise language and nuance.
By adopting Claude for Work, IG Group aimed to empower employees with an AI solution that understood financial context, enhanced cross-team collaboration, accelerated content production, and reduced dependence on external agencies. The strategic implementation of Claude transformed their internal processes by combining human expertise with AI assistance, resulting in efficiency gains across the organization.
Choosing the right AI partner
The Data and AI transformation team at IG Group, led by Olga Pirog, focused on integrating generative AI into its core business processes. The team ran a comprehensive experimentation program to evaluate potential use cases and technology partners.
During this evaluation, IG Group tested multiple AI providers, with Claude consistently outperforming competitors. Pirog notes, “Claude could solve problems that other models could not.” The team was particularly impressed with Claude’s reasoning capabilities and ease of use.
What truly distinguished Claude was its sophisticated understanding of nuance and context, which proved valuable for a global financial services organization where precision in communication is essential. “Claude’s natural communication style won over colleagues,” explains Pirog. “It doesn’t just provide information—it challenges your thinking, identifies overlooked areas, and offers valuable suggestions.”
Adoption across teams
The team carefully designed the rollout strategy for implementing Claude across IG Group to maximize adoption and impact. They developed a phased implementation plan from December to April that included tiered training programs and specific adoption targets, aiming for at least 60% adoption across the organization.
Anthropic provided crucial support during IG Group’s implementation. Pirog explains, “What differentiated Anthropic was their commitment to coming on the journey with us. Their teams demonstrated exceptional problem-solving abilities, even navigating difficult conversations with stakeholders or complex approval processes.”
Claude’s conversational design and human-like communication style significantly reduced the learning curve for non-technical employees. Pirog says, “For non-technical stakeholders who might struggle with typical AI interfaces, Claude’s natural conversation style made adoption seamless. There’s no complex setup or extensive training needed—once we provide access, teams intuitively understand how to interact with it and start getting value immediately.”
IG Group discovered effective implementation strategies through analysis of adoption patterns. Pirog notes, “In teams where managers actively use Claude, team-wide adoption rates were significantly higher than in teams that relied solely on individual champions.” This insight prompted them to focus on training and engaging managers first, accelerating adoption across departments.
Productivity gains across the organization
IG Group strategically implemented Claude across diverse functional teams, each finding unique applications to transform their workflows:
In HR, Claude helps managers align with performance management approaches by generating feedback templates and suggesting effective language for different scenarios. Pirog notes, “This seemingly simple use case has gained traction. Several executive committee members use Claude to streamline performance reviews. They find it incredibly helpful because it handles nuances well and saves time, while maintaining a high quality bar.”
The marketing team uses Claude for content creation and translation, crucial for a global business. Pirog says, “We need to produce an immense amount of content in various languages, and Claude’s writing and translation capabilities have enabled us to scale globally.” This has accelerated their global content production pipeline.
Claude assists with coding and query generation in technical departments. Analysts use it to write SQL queries and automate routine data processing tasks, while technical teams use it for quality assurance. Development teams report Claude helps expedite QA processes “to an unprecedented speed.”
Measurable business impact
Claude’s implementation delivered exceptional returns across multiple business metrics. Pirog explains, “We achieved full ROI within the first three months, through productivity improvements, speed-to-market gains, and agency cost reductions. In some use cases, productivity increased by 100%, beyond my wildest expectations.”
The IG Group analytics team saves about 70 hours weekly through AI-assisted workflows, allowing them to focus on higher-value analysis. Marketing teams have achieved triple-digit improvements in speed-to-market, significantly enhancing campaign agility. These efficiency gains reduced dependence on external agencies, generating substantial cost savings while maintaining quality.
Beyond operational metrics, Claude has transformed team collaboration. Employees use it as a strategic advisor, with prompts like “If you were my coach, how would you critique this?” to identify blind spots. This has proven invaluable for preparing executive communications, helping craft messages that resonate with specific stakeholders.
The team created a structured exercise that walked executives through a complete business analysis workflow to demonstrate Claude’s capabilities to leaders. Pirog says, “We designed an activity that showed how Claude could assist with every step of a strategic project, from brainstorming to presentation. When executives saw how Claude transformed a days-long process into under two hours, they were completely blown away. This hands-on experience immediately expanded their vision of AI’s potential across our business.”
Looking ahead to an AI-powered future
IG Group’s AI implementation provides a blueprint for continued innovation in financial services. Their balanced approach of advanced technology and strategic change management has positioned them as leaders in AI-powered financial operations.
Their partnership with Anthropic remains foundational to this success. Pirog notes, “Anthropic is the only generative AI company that delivered on time, all the time. For our organization driving business transformation, having a reliable partner is priceless.”
As IG Group evolves their AI strategy, they’re focused on empowering teams to work smarter—enhancing collaboration, innovation, and value delivery. In an industry where speed, accuracy, and insight define competitive advantage, IG Group demonstrates how AI can help financial services firms not just adapt to change, but lead it.

