Case study | Claude

How Impel is building an agent for every job with Claude

Industry:
Automotive
Company size:
Medium
Location:
North America

Ramp time cut to 1 month

down from the 3 to 6 months reps once needed per new product

85% less prep time

per dealer business review

Impel builds vertical AI solutions for automotive dealers and OEMs, including digital voice assistants that field dealership calls. Inside the company, AI adoption starts from a stack-rank of its biggest business problems, funded like investments and built on Claude. One agent workflow is built from Claude’s analysis of more than 150 thousand recorded dealer calls so that 150+ customer-facing reps can practice hard conversations in advance.

With Claude, Impel:

  • Cut new-product ramp time from 3 to 6 months to an average of 1 month of roleplay and certification
  • Reduced monthly business review prep from 3 to 4 hours to about 30 minutes with Claude-drafted briefs from Snowflake
  • Handles 20% more support cases, with reclaimed time going to migrations and strategic projects
  • Saw roughly 25% of go-to-market staff practicing voluntarily in the past month, beyond any certification requirement
  • Built the flagship roleplay agent in about 3 weeks
  • Maps 30 to 40 agent opportunities into six root-cause problem clusters, funded in priority order

The challenge

A product engine that outran its own training

Impel’s training problem started with its own success: once its product and engineering teams adopted Claude Code and became, in the team’s words, “10x engineers,” features shipped faster than its 150-plus customer-facing reps, out of nearly 500 employees, could learn to sell and support.

Presentations and FAQ documents were never going to close that gap. “People only really learn when they go and do the thing,” said Britt DeJohn, SVP of Operations at Impel. “We didn’t want our team to stumble in the market and practice for the first time with actual dealers.” The audience includes dealership staff with 20-plus years of expertise. Small-group roleplay with colleagues felt inauthentic, and practicing on live dealers risked real relationships.

Reps needed 3 to 6 months, sometimes more, to get comfortable with a new product, pulling solutions engineers and sales leaders into conversations they could not yet carry. Account reps hand-assembled every monthly business review, spending 3 to 4 hours each, and each quarter brought strategic projects nobody was free to run.

Claude Fable
Claude Fable

Next generation of intelligence for the hardest knowledge work and coding problems.

Read more

The solution

The first model trusted to carry the work

Impel selected Opus for the multi-step work needed across engineering and product. “The tipping point was Opus 4.5: it felt like the first truly agentic model we had used,” said Benjy Kest, Chief of Staff at Impel. “We could hand off multistep workflows across MCPs and trust it to carry the work through without hardcoding every step. It felt like learning how to work effectively with a coworker.”

The push beyond engineering started when engineers shared what they had been building with Claude Code: “We realized that these powerful capabilities had applications far beyond just product development,” Kest said. “As a company trusted by thousands of automotive dealers, we needed powerful models without compromising company or customer data, and our InfoSec and Legal teams were particularly impressed with Anthropic.” Impel now runs 400-plus Claude Enterprise seats across knowledge work and engineering.

Impel runs a mix of foundation models alongside its own verticalized models, and what settles on Claude is the complex, reasoning-intensive work spanning large datasets and multiple systems. “We use frontier models like Opus 5 and Fable 5.1 where stronger reasoning matters most: designing new agents, navigating messy context, solving workflows we haven’t mapped before,” Kest explained. “Once a flow is proven, we test lighter models like Sonnet and routinely find they deliver sufficient results as executor agents.”

Fable for the unmapped work, Sonnet for the proven

Roughly 70 to 80% of Fable usage sits with engineering for code generation; the rest is knowledge work where reasoning is the bottleneck. “We found Fable to be much more opinionated than the other models, in a good way,” said Kest. “It’s more willing to make decisions instead of taking a neutral path or referring back to the user. It absorbs the context and acts on what it thinks is the best path forward, which is really helpful because it’s usually right.” Depending on how much users want to stay in the loop, he added, “the smarter models need less babysitting and are more likely to get to the right output on a first attempt, even with less context.”

For example, Kest pointed Fable at Salesforce to map every object, field, and relationship into a reusable skill for lighter models. “Now if I have a quick question about Salesforce, I’m using Sonnet because it’s a lightweight one-off task,” he explained. “It references the skill Fable made and performs almost five times better, and the reliability is almost 100% at this point. When it comes to documenting business processes and mapping out our internal systems, we’ve found Fable to do that in a way that the other models haven’t been able to.”

Claude Code

Anthropic's agentic coding tool. Claude Code understands your codebase, edits files, runs commands, and helps you ship faster.

Read more
“We found Fable to be much more opinionated than the other models, in a good way.”
Benjy Kest Chief of Staff Impel

The outcome

One-month certifications, thousand-review weeks

With Claude in 400-plus hands, leadership collected close to 100 agent candidates and culled the list to less than 40. “We started asking: what are the biggest business problems?” DeJohn said. Each candidate mapped to one of six root-cause clusters, from revenue leak & retention risk to talent performance & ramp speed. Each cluster was then scored on impact and build complexity, then landed in buckets labeled fund-now, back-half, or next-year.

Training ranked near the top of that first stack-rank on the strength of one question: “How do you encode in-the-room judgment that veteran reps have developed through years of experience?” DeJohn said. The dealer roleplay agent is Impel’s answer. Every dealer-facing call at the company is recorded, and Claude worked through that archive to build the training, “digging through more than 150 thousand Gong calls and our entire Salesforce instance,” in Kest’s words, “analyzing an amount of data that no team of even 20 humans could reasonably get through in two months.” “Standing it up with Claude was the easy part,” DeJohn noted: about 3 weeks, against the 1 to 2 months spent aligning go-to-market leaders on scenarios and rubrics. The agent runs custom tracks from sales through support, speaks via speech-to-text and text-to-speech, opens in character (“I’ve got about 30 minutes before I need to jump into a floor meeting, so let’s make this count. I’m Derek”), and scores each session on objection handling, rapport, product knowledge, and next steps, DMing the scorecard in Slack.

Ramp time on new products, which used to run 3 to 6 months, now averages 1 month of structured roleplay and certification, and escalations fell with it. Reps who once had to tap in a solutions engineer or the VP of sales now carry the conversation themselves. “With this method, there’s up to 20% fewer escalations in the first two months of a new product or feature rollout, because they’re feeling more comfortable in that knowledge themselves,” DeJohn explained. In the past month, roughly 25% of the go-to-market organization logged in to practice on their own time. “That wasn’t mandated,” DeJohn said. “That was them seeing the value in this sandbox practice environment.”

Other clusters show results too. Support reps handle 20% more cases with Claude-based triage agents that read open cases against account history and draft resolution notes, and the reclaimed time goes to platform migrations and what DeJohn calls “plenty of side quests.” Account teams build monthly business reviews in about 30 minutes, with Claude drafting each brief straight from Snowflake and surfacing the moments worth spotlighting, which helped the team deliver close to 1,000 reviews in a single week, a company record.

Leadership re-scores the portfolio each month against whatever new problems the company is seeing, with the team aiming for an agent for every job, department, role, and process. Rob Murphy, Impel CMO, sees the whole effort as a mirror of Impel’s own pitch to dealers. “Our entire business is about bringing highly specialized vertical AI solutions to dealers and OEMs,” he said. “The things we’ve done with Anthropic’s models and tools have delivered the same impact that we have with dealers: making the employee experience better, driving business results, and improving relationships with our customers.”

“As a company trusted by thousands of automotive dealers, we needed powerful models without compromising company or customer data.”
Benjy Kest Chief of Staff Impel