Case study | Claude Platform

Inscribe cut time spent on fraud review 20x with Claude

Industry:
Financial services
Company size:
Small
Product:
Claude Platform
Location:
North America

20x reduction

from 30 minutes to 90 seconds fraud review time

70x increase

in output for one client example

Inscribe uses Claude to power AI Risk Agents that automate fraud detection, document verification, and risk analysis for banks and fintechs.

With Claude, Inscribe was able to:

  • Reduce fraud review time by 20x, from 30 minutes to 90 seconds
  • Increase output by 70x in one client example
  • Implement their new AI models in one day

Confronting the growing challenge of financial fraud

Financial institutions face an uphill battle against increasingly sophisticated fraud tactics as digital transactions surge. Once a reliable safeguard, manual review processes now create bottlenecks that hinder growth and customer satisfaction. Inscribe recognized this critical pain point in the industry, especially among emerging fintechs and digital-first banks.

Conor Burke, CTO and co-founder of Inscribe, articulates their mission: “We aim to create instant trust in financial services and unlock superhuman abilities for risk teams with AI.” This ambitious goal required a powerful AI solution to automate tasks while maintaining strict data privacy and security standards – a delicate balance in the highly regulated financial sector.

Choosing Claude for unmatched performance and security

After evaluating AI technologies, Inscribe chose Claude for its speed, accuracy, and privacy measures. Burke explains, “Claude stood out for its performance, low latency, and ability to scale costs according to task complexity. Crucially, Claude’s approach to data privacy aligned with our need to protect sensitive financial information.”

The seamless integration with Inscribe’s existing Amazon Web Services (AWS) infrastructure was a game-changer. “We started testing and deploying Claude in Amazon Bedrock within a day,” notes Burke, “allowing us to iterate and refine our AI Risk Agents quickly.”

How Claude powers Inscribe’s AI-driven risk management

Inscribe uses Claude to drive its suite of AI Risk Agents, automating key aspects of the risk management processes:

  • Fraud detection: Claude analyze patterns and anomalies in application data to flag potential fraud quickly and accurately
  • Document verification: Claude authenticates financial documents, drastically reducing manual review time.
  • Risk analysis: Claude summarizes complex financial data and provides nuanced risk assessments, enabling faster decision-making.

The recently launched AI Fraud Analyst exemplifies these capabilities. “Our AI Fraud Analyst can detect fraud in images and PDFs, verify applicant details through KYC and KYB checks, uncover risky transactions, and provide auditable risk reports – all in about 90 seconds,” said Burke.

Inscribe product screenshot
Inscribe screenshot

Transforming the financial landscape

Inscribe’s Claude-powered solutions have had a profound impact on their clients’ operations. A representative from a leading fintech client shares, “We’ve increased our loan application processing capacity by 70 times without adding headcount with Inscribe’s AI Risk Agents. This has been transformative for our business growth and customer satisfaction.”

Inscribe’s AI-driven approach is reshaping fairness in financial services beyond speed. These tools expand access to financial products for underserved populations by reducing reliance on traditional credit metrics. “We’re working towards increased fairness in financial services, opening doors for thin-file, unbanked, and credit-invisible individuals who are creditworthy but often overlooked,” Burke explains.

For end-users, this means faster application processing and potentially greater access to financial services. The reduction in manual review processes allows financial institutions to offer more cost-effective products and improved customer experiences.

Claude’s implementation gives Inscribe a significant competitive edge. Burke notes, “Our ability to rapidly deploy and iterate AI solutions puts us leagues ahead in the risk management space. We’re not just keeping pace with fraud tactics; we’re staying several steps ahead.”

Shaping the future of AI in financial services

Looking ahead, Inscribe sees AI as the cornerstone of a transformed financial services industry. Burke outlines their goal: “We’re driving towards mass adoption of AI in financial services, helping the industry achieve the full potential of digital transformation.”

To realize its vision, Inscribe plans to expand its suite of AI Risk Agents, automating and improving fraud, credit, and compliance workflows. The company sees its partnership with Anthropic as key to staying at the forefront of AI innovation in the financial sector.

“Our journey with Claude is just beginning,” Burke concludes. “We’re inspired by Anthropic’s relentless innovation and confident that together, we’ll continue to push the boundaries of what’s possible in financial risk management. The future of finance is AI-driven, and with Claude, we’re leading that revolution.”

As financial services evolve in a digital world, Inscribe and Claude stand at the forefront, creating more efficient, fair, and secure risk management processes benefiting institutions and consumers alike.