Case study | Claude Platform

Intercom provides customer service tech that delivers up to 86% resolution rates with Claude

Industry:
Software
Company size:
Medium
Product:
Claude Platform
Location:
Europe

86% resolution

rate with human-quality support responses

51% average

resolution rate out of the box

Intercom is a leading customer service platform that uses Claude to help its over 25,000 customers automatically resolve millions of customer support queries with human-quality responses. Powered by Claude, Intercom’s AI agent Fin provides instant, accurate answers for customers 24/7, delivers personalized, conversational support, and enables human agents to focus on more complex queries.

With Claude, Intercom’s Fin:

  • Resolves up to 86% of customer’s support volume with human-quality, personalized responses
  • Achieves a 51% average resolution rate out of the box
  • Reduces response times from 30 minutes to seconds
  • Delivers responses in over 45 languages for global customers
  • Provides customized tone of voice and answer length for each business

‍

The challenge of delivering human-quality support at scale

As a pioneer in customer service software, Intercom has consistently pushed the boundaries of what’s possible. Through years of experience, they saw that traditional support models were breaking under modern pressures: support teams were stretched thin, customers expected instant, human-quality answers, and businesses needed to scale support without sacrificing the personal touch.

“Customer support is very expensive to deliver,” said Fergal Reid, VP of AI at Intercom. “Support reps spend a lot of time searching for authoritative answers, even for questions they’ve seen before. Meanwhile, businesses must choose between slower response times, lower quality, or hiring to scale their team in an unsustainable fashion.”

While other AI agents focused on deflecting customer inquiries, Intercom saw an opportunity to build something fundamentally different with Fin. “We never wanted to build a deflection engine that would just frustrate a customer and get in their way. We’ve always believed that truly resolving customer questions is the better approach to customer support in the long run,” said Reid.

Choosing Claude for superior intelligence and reliability

“Our testing process is exhaustive,” explains Pedro Tabacof, Staff Machine Learning Scientist at Intercom. “Every change, from minor tweaks to major updates, is rigorously tested against our production baseline.” The evaluation goes beyond basic metrics, examining answer accuracy, resolution rates, customer satisfaction, and response quality. Most importantly, each model must prove it can deliver consistent, high-quality responses at scale.

After analyzing millions of real customer conversations, three key factors led Intercom to choose Claude:

  • Superior performance: Through comprehensive evaluations, Claude consistently outperformed other models. “We switched to Anthropic because its Claude models are the best at providing high-quality answers to our customers at scale,” said Reid. The results speak for themselves—Fin achieves a 51% resolution rate out of the box, before any customization or tuning.
  • Reliability and scale: Claude demonstrated enterprise-grade reliability at global scale across Intercom’s diverse customer base. Claude helps Fin maintain high-quality responses while handling millions of support queries daily, delivering consistent results whether serving startups or global enterprises. This scalability enables Intercom’s customers to grow their support operations without compromising on quality or response time.
  • Strategic partnership: Intercom’s relationship with Anthropic has proven valuable beyond model performance. “The partnership with Anthropic was excellent because we had very good solutions engineers who shared important expertise,” noted Tabacof. This collaboration helped Intercom optimize their implementation and unlock new capabilities, including personalized answer length and tone, policy-aware responses, and sophisticated conversation analysis.

The strongest validation of Intercom’s approach comes from Anthropic choosing Fin as their customer service AI agent. Mike Krieger, Chief Product Officer at Anthropic, describes the Intercom linkup as his “favorite kind of partnership” because it’s based on “experimentation and evaluation.” Des Traynor, Co-founder & Chief Strategy Officer of Intercom adds, “Working with Anthropic keeps us at the forefront of AI, letting us explore the future and work on the bleeding edge, while delivering stable, reliable, and incredible results for our customers.”

The four pillars of high quality AI support

Through testing and refinement, Intercom integrated Claude into their Fin AI agent to revolutionize customer support through four key capabilities:

  • Knowledge: Fin learns everything about a company’s products and services, using their entire knowledge base to generate accurate answers. “Previously, someone might spend 30 minutes searching through help articles. With Fin powered by Claude, they get their answer instantly,” said Reid.
  • Behavior: Fin adapts its communication style to match each business, maintaining a consistent tone of voice while following specific policies and procedures. This ensures reliable, personalized support that aligns with each company’s brand and guidelines.
  • Actions: Rather than just providing information, Fin can take concrete actions on behalf of customers - from processing refunds to managing account changes. “This capability to handle complex workflows autonomously will take us from 50% average resolution rates to potentially 80 or 90%,” said Tabacof.
  • Insights: Fin provides visibility across the entire support operation through AI-generated analytics. This helps businesses ensure consistently high-quality support while identifying areas for improvement.
Intercom product screen

Customer success: How companies like Synthesia, Fundrise, and Lightspeed measure the business value of Claude

Through rigorous testing and monitoring, Intercom has documented that Fin powered by Claude consistently achieves a 51% average resolution rate across their customer base. This impact is evident across organizations of all sizes.

For startups like Synthesia, the results were immediate. Within six months of implementing Fin, the software company saw the AI agent resolve over 6,000 conversations, save over 1,300 hours, and achieve self-serve support rates as high as 87%.

Growing companies like Fundrise underwent similar transformation. Within three months of implementing Fin, the real estate investment platform automated over 50% of their total support volume while maintaining a 95% response accuracy rate. During seasonal support spikes, Fin helped reduce their case volume by nearly 50% year-over-year.

Large enterprises like Lightspeed demonstrate Fin’s ability to scale while maintaining quality. Using AI across their global support operations, Lightspeed achieves resolution rates of up to 65% while maintaining stable customer satisfaction scores. Their AI system is involved in 99% of conversations, enabling their support agents to close 31% more conversations daily while reducing training time and costs to serve.

The impact extends beyond just automation metrics. By handling routine inquiries, Fin enables support teams to focus on more strategic work. “We’re seeing people deploy Fin and switch roles. The customer service team does things they couldn’t do before and move up the value chain,” said Reid. At Fundrise, this meant their Investor Relations team could focus on complex investment strategy questions rather than routine password resets or account statement queries.

Intercom product screen

Leading the future of human-AI collaboration in customer support

With Claude, Intercom is reimagining the partnership between AI and human support teams. Their next frontier is enabling Fin to handle complex tasks like processing refunds and managing account changes autonomously.

The transformation goes far beyond automation metrics. Intercom has already seen how AI can elevate the role of support teams, enabling them to focus on strategic work instead of repetitive tasks. “When people deploy Fin, they don’t do layoffs. Instead, the customer service team moves up the value chain, doing things they couldn’t do before,” said Reid.

Looking ahead, Intercom envisions support teams becoming strategic operators who enhance AI systems while focusing on the most complex customer needs. “We build product at the very boundary of what’s possible,” said Reid.

With Claude, we’re not just automating customer service—we’re elevating it to truly human quality. This lets support teams think more strategically ab
Fergal ReidVP of AI, Intercom