Case study | Claude Platform

Intuit helps millions of customers confidently file taxes with federal tax explainers powered by Claude

Industry:
Financial services
Company size:
Large
Product:
Claude Platform
Location:
North America

Millions served

TurboTax customers during peak season

Higher ratings

for helpfulness vs non-Claude experiences

Intuit, the global financial technology platform for consumers and small businesses, integrated Claude into their AI financial assistant to generate clear and accurate tax explanations for millions of TurboTax customers, driving more customers to successfully file their taxes in 2024 and boosting helpfulness ratings. With Claude, Intuit:

  • Served millions of TurboTax customers during peak season.
  • Achieved higher helpfulness ratings compared to non-Claude-powered experiences last tax season.
  • Improved conversion rates for completed federal tax filings.
  • Increased performance and output quality through partnership with Anthropic

Making tax filing fast, accurate, and understandable

Intuit’s flagship product, TurboTax, helps millions of Americans accurately prepare and file their taxes each year.

“There is a lot of fear associated with doing your taxes because you’re worried about unintentionally making a mistake,” explains Nhung Ho, Vice President of AI at Intuit. “We want to build experiences that help our customers feel much more confident at every step.”

Applying its years of domain expertise, robust data set and proprietary tax knowledge engine, Intuit worked closely with Anthropic and Amazon Web Services to further boost filer confidence by integrating Claude via Amazon Bedrock into their AI financial assistant, Intuit Assist for TurboTax. During federal tax reviews, where customers see a summary of their return, the combined work of Intuit, Anthropic and AWS provides simple explanations of tax calculations, helping users better understand how their tax result is calculated and feel assured their taxes were completed correctly.

Combining tax domain expertise with trusted AI

As an early pioneer in incorporating generative AI into their products and services, Intuit is always on the lookout for cutting-edge technologies.

By combining Claude’s advanced natural language capabilities with its extensive tax knowledge engine, Intuit provides consumers with more comprehensive, precise, and helpful generative AI-powered explanations throughout the tax filing experience.

Intuit’s tax engine codifies more than 100,000 pages, including descriptions and interpretations of the tax code, and more than 15,000 federal tax forms and state tax forms for individual and business tax filers in the U.S. Intuit customers know they can count on TurboTax to be up to date on the latest tax laws when guiding them through the filing process.

To further optimize Claude’s performance for TurboTax, Intuit collaborated extensively with Anthropic’s team. “Anthropic provides exceptional support, giving us direct access to expert researchers who help us get the most out of Claude,” remarks Nhung. “Our close partnership has been instrumental in pushing output quality for our customers.”

Increasing confidence for millions of tax filers

By powering federal tax explanations with Claude, Intuit saw an increase in customer ratings on helpfulness compared to previous experiences that weren’t powered by Claude. The company also observed an increased conversion rate for successful federal tax filings—a win-win for customers and Intuit.

Notably, Claude was able to scale to meet incredible demand, serving millions of customers during peak tax season—a necessity given the concentrated nature of days when people file their taxes. Intuit could depend on Claude’s safety, security, and reliability to deliver optimal performance to their end customers.

Looking ahead, Nhung notes, “We are incredibly excited about Anthropic’s current Claude models and future developments, as each advancement has the potential to unlock more capabilities.”