Case Study | Claude Enterprise

The International Rescue Committee turns fragmented health data into faster decisions with Claude

Industry:
Nonprofit
Company size:
Large
Product:
Claude Enterprise
Location:
North America

Under 30 minutes

To prepare management-ready analysis that previously took a full working day

4+ hours per month

Saved by half of surveyed pilot users

The International Rescue Committee (IRC) delivers health care and humanitarian aid in some of the hardest places to work, serving 16.8 million people annually through more than 2,700 health facilities in 40 countries. At that scale, timely, practical data is essential to helping teams adopt programs, target outreach and plan staffing and supplies. Much of this information originates in national health systems and is captured across different paper and digital formats, creating an opportunity to make it easier for teams to bring data together, identify trends, and act on insights more quickly.

With Claude, the IRC built:

  • Offline HTML dashboards covering more than 15 core health and reproductive health indicators, with no changes to how Ministry of Health facilities collect data
  • A drag-and-drop workflow where staff load facility Excel files locally, no connectivity or coding required
  • Time savings for every surveyed pilot user, with half saving four or more hours per month
  • Data analysis that surfaced a sharp rise in STI consultations among under-18s, validating the team’s youth outreach efforts.
  • Visibility into a previously invisible gap between prenatal care and facility births, prompting a field investigation
  • Multi-month trend analysis that caught an early respiratory infection spike, informing staffing and supply planning

The challenge

Health data trapped in paper notebooks

Data-driven decision-making is central to how the IRC operates, particularly in its health programs. The organization relies on programmatic data to know when to shift a program model, where to focus outreach, and how to plan staffing and supplies. But most of the health facilities IRC supports are run by national ministries of health, which means the IRC can’t control what data gets collected or how. Formats differ from country to country and even between sites in the same region.

In much of sub-Saharan Africa, that data starts life in a paper register at the facility. Sometimes the numbers land in DHIS-2, a digital health system. But more often they stay on paper until IRC staff transfer the aggregate numbers into Excel by hand, a process that is time consuming. “With health programs, there’s a lot of seasonality to it, or windows for intervention periods close,” said Kristy Crabtree, global lead of technology for programs at the IRC. “You might catch something, but it’s too late to do anything about it.”

Standardizing the data was never a realistic option. “The scale of this problem is significant,” Crabtree explained. “It’s close to 2000 healthcare facilities in sub-Saharan Africa that have the same problem. Claude created an opportunity for us to build flexible tools, helping teams make better use of the data already available to them.”

The solution

An offline dashboard built in the chat window

Rather than overhaul the data pipeline, the team changed a single variable: visualization. In 2025, the IRC piloted a new approach to health data visualization, deploying Claude Enterprise to frontline health staff and measurement specialists. Burkina Faso served as one of the pilots, supported by an in-kind license from Anthropic. Staff load aggregate facility data, not individual patient records, into the dashboard locally. No connectivity or coding is required, and the data is not sent externally or stored on Claude’s servers.

“We went into this truly as an experiment,” Crabtree said. “Can Claude efficiently generate high quality visualizations of this data that’s in these inconsistent formats that we’re taking from tally sheets? Will people trust these visualizations? And are they going to bring these into their decision-making around programs?”

Working with the Burkina Faso team’s list of 15 core indicators, IRC used Claude to create a customized visualization template rendered as a single HTML file. That format choice solved two problems at once. Building and customizing an HTML dashboard the traditional way “would have required engineers involved in the process,” Crabtree said. “It would have been costly, and given the number of facilities that would need unique visualizations, we just wouldn’t have gone down that road.” Claude also let the team prototype and adapt the tool directly, at a scale that would otherwise have been out of reach.

Most importantly, it works where the internet doesn’t. “It’s a super light file that I can send to a facility manager and say, here’s the file,” Crabtree said. “Then they can take their Excel file from that local facility and just drag and drop it in there. No connectivity needed.”

IRC Measurement Advisor Banny Attiey serves as the local measurement focal point in Burkina Faso, updating the dashboard in natural language as health facility teams request changes. “The team was able to make the dashboard “speak” and steer the data presentation in the desired direction without needing any special expertise; it’s a step forward in real-time support for decision making.”

“The team was able to make the dashboard “speak” and steer the data presentation in the desired direction without needing any special expertise; it’s a step forward in real-time support for decision making.”
Banny AttieyMeasurement Advisor, IRC

The outcome

Data reviews that turn into decisions

The shift showed up immediately in how teams worked. “We saw really quickly, even in their first data review meeting, how health care workers went pretty immediately into, ‘how can we think about this strategically’,” Crabtree said. Strategic planning for the health team in the pilot is now informed by all core indicators rather than the two or three indicators the teams previously worked from.

In pilot feedback surveys, every health and measurement respondent reported working more efficiently: half are saving four or more hours per month, and another 30% are saving two to three hours. One program user now prepares analysis and slides for senior management in under 30 minutes, work that previously took a full day. A senior program coordinator said portfolio-level synthesis that once required more than a month of manual Excel work is now immediately available.

The improved visibility is already influencing how teams investigate trends and plan services. Across three health facilities, the dashboard flagged STI consultations among people under 18 jumping from an average of 21 per month to 88, more than four times higher, since April 2025. The health team investigated the trend and concluded that awareness of the team’s youth-friendly services—and access to them—had increased. As a result, young people who previously would not have sought care were coming forward. “Rather than this being a cause for alarm, they were able to confirm from that data that their modified approach on outreach to youth was having a positive impact,” Crabtree said.

The dashboard also surfaced a gap no one had seen across facilities before: from January through May 2026, more than 6,000 pregnant women attended prenatal checkups at IRC-supported facilities, while only 1,762 births in the same areas were attended by medical personnel. A field investigation revealed how women in conflict-affected areas navigate pregnancy and childbirth, from traveling to relatives in safer locations to relying on trained community midwives when health centers close, findings now informing service access, planning, and outreach.

Another outcome of the dashboard was multi-month trend analysis. This used to be impossible when data was reviewed one month at a time. As a result of the analysis, the team caught a February 2026 spike in respiratory infections, more than 25,000 pneumonia cases in a single month, and traced it to unusually warm, dusty harmattan winds arriving ahead of the usual seasonal peaks. The team can now anticipate surges and plan staffing, supplies, and outreach accordingly.

“One of the most exciting parts of this is that it’s going to let us turn data we already had but couldn’t visualize into something we can actually use to make the decisions that we want to make,” Crabtree said.

The pilot in Burkina Faso ran about six months from onboarding to active use, and the Burkina Faso teams have no intention of stopping. “The teams were clear that the pilot will conclude, but they want to keep going,” Crabtree said. “They can no longer do without the insights these analyses provide.” The nutrition and economic recovery teams have asked for the same approach to visualization, and the regional measurement advisor is planning to deploy dashboards to other countries in West and Central Africa. “We’ve given a lot of thought to the best approaches and options for adopting and integrating artificial intelligence into our workplace,” Attiey said. “Now that adoption seems to be moving so quickly, we’re focusing on how to better guide its use and ensure its security, reliability, and integrity,” Attiey says.

“The lesson from Burkina Faso is not simply that AI can make analysis faster,” Crabtree added. “It’s that, when paired with local expertise and appropriate safeguards, it can help teams turn existing information into earlier action—strengthening how programs respond to the needs of the people and communities they serve.”

“One of the most exciting parts of this is that it's going to let us turn data we already had but couldn't visualize into something we can actually use to make the decisions that we want to make”
Kristy CrabtreeGlobal Lead of Technology for Programs, IRC