Q&A | Claude Enterprise

A conversation with IRC on turning frontline health data into action in Burkina Faso

Industry:
Nonprofit
Company size:
Large
Product:
Claude Enterprise
Location:
North America

2,700+

health facilities across 40 countries

20 minutes

to create HTML dashboards in Claude

The International Rescue Committee (IRC) delivers health care and humanitarian aid in some of the hardest places to work, serving 16.8 million people annually through more than 2,700 health facilities in 40 countries. Kristy Crabtree, the IRC’s global lead of technology for programs, has spent 15 years at the organization working where humanitarian programs and technology meet. We spoke with her about a pilot in Burkina Faso that uses Claude to turn inconsistent frontline health data into offline dashboards.

Anthropic: As the IRC’s global lead for technology in programs, you describe yourself as an AI skeptic. How do those fit together?

Kristy Crabtree, IRC: As excited as I am about new technology, I start from a place of caution. My approach to any of these tools is, ‘Prove it to me.’ I don’t go into it thinking, ‘This is going to save us all.’ I needed to see the actual impact on our work for myself, and that’s what convinced me.

Anthropic: You’ve been at the IRC for 15 years. What does “technology for programs” mean day to day?

Crabtree: The way IRC is structured, we have technical units at headquarters that drive our global practice areas: malnutrition, immunization, contraception, cash assistance, anticipatory action, early education, infectious disease control, violence prevention, social work and crisis. In Technology for Programs, we work with the global practice leads on priority projects that have identified some way that technology can help drive or deliver or measure or scale the program. This example in Burkina Faso came from a higher level need around visualization for our data across sub-Saharan Africa. We reached out to six different countries, and Burkina Faso was one of them. They were actually the ones that raised their hands first.

Anthropic: For you, a lot of that proof came from a pilot in Burkina Faso. Give us the short version: what were you testing?

Crabtree: We did a pilot in Burkina Faso that was starting with our real world constraints and seeing where AI could address some of these challenges. We went into this truly as an experiment of saying, can Claude efficiently generate high quality visualizations of this data that’s in these inconsistent formats that we’re taking from tally sheets? Will people trust these visualizations? Can they use them in sites that have low or poor connectivity? And are they going to bring these visualizations into their decision-making around programs?

We really weren’t sure with any of those things how it was going to turn out, because it’s a pretty big change for folks. What we found was, even in the early weeks of the pilot, we started seeing really positive results, and I’d say results we weren’t expecting as well. And when you consider that nearly 3,000 health facilities across sub-Saharan Africa face the same data challenge, what works in Burkina Faso has the potential to change how health teams across the region use data.

Anthropic: What makes frontline health data so hard to work with in the places where the IRC operates?

Crabtree: The ministries of health in different countries are organized in different ways, some more top down, and some more local. What they decide to track could be static, or it could change rapidly depending on who’s in leadership at a local, subnational, or national level. So even within a country, there’s no chance for IRC to change all of the indicators the Ministry of Health is deciding to collect or their means for collecting the data.

Anthropic: Where does that data live before it reaches your team?

Crabtree: Because of electricity issues, connectivity issues, and lack of resourcing, especially in sub-Saharan Africa, a lot of data often goes into a register. A register is just a paper notebook that holds aggregate numbers from that health facility. They might record things like: “We served four children in the zero-to-two age group with malnutrition treatment.” Our staff will then go into the facility and transfer that information to Excel. It’s all a very manual process, and the staff doesn’t have time to develop unique visualizations for each of these sites on a regular, recurring basis.

Anthropic: Why did this feel like the right problem for AI?

Crabtree: We really want data to drive our decisions. And yet to utilize this data, there are significant barriers. It’s unique to each facility, it could change at any moment, and the scale of this challenge is significant. It’s close to 23,000 healthcare facilities in sub-Saharan Africa that have the same problem. We want to take action based on data, but the scale of the data problem made that insurmountable until AI was an opportunity.

Anthropic: Walk me through what you actually built.

Crabtree: We wanted to test if we could make a custom visualization template that could be applied at a facility level and modified at a facility level by someone with no coding or engineering experience, just a measurement specialist. How can we just change the visualization as one variable in this process? We asked Burkina Faso to come up with indicators that they are commonly tracking.

We worked on a visualization template with the team, which became just an HTML dashboard. For us to create an HTML dashboard would normally have required engineers involved in the process. It would have been costly. We just wouldn’t have gone down that road. And we don’t have connectivity in a lot of these settings, so we can’t build a fancy dashboard that requires the internet. The beautiful thing about the HTML is it’s a super light file that I can send to a facility manager. Then they can take their Excel file from that local facility and just drag and drop it in there. No connectivity needed.

And we just did it in the chat. We didn’t even need Claude Code, that’s the amazing thing. Once you have the base HTML file, making changes is a quick process you can just do with natural language.

“We want to take action based on data, but the scale of the data problem made that insurmountable until AI was an opportunity.”
Kristy CrabtreeGlobal Lead of Technology for Programs, IRC

Anthropic: What surprised you about how the teams responded?

Crabtree: Normally with these kinds of tech projects it would require a lot more coaching. But in this case, they just took this template that myself and the Regional Measurement Advisor made and ran with it because of the ease of use. They said things like: “I want to change this, and I actually just did it myself.” They came up with better ideas because they’re health professionals working with measurement professionals. They started to track things like targets versus actuals, and associated grants, which is not something I would have normally tracked on my own.

The quality of the visualizations also made it easier for non-measurement staff like health professionals to engage with the information, instead of the pivot table. Having these visualizations that they were able to adjust and adapt over time made it so they could have better discussions about the data than they had ever had before.

Anthropic: What results are you seeing so far?

Crabtree: The Burkina Faso team wants to continue using this, and I think might protest if we refused, because they’re already taking action based on the visualizations. For example, the health team was able to see this visualization really quickly and speak with the truly frontline workers about what they were doing. It turns out, the frontline workers had already changed how they communicate about STI prevention and response with youth in health facilities. The dashboard surfaced the spike, and rather than this being a cause for alarm, the team was able to confirm that their modified outreach approach was actually working. More young people were coming in to seek services.

Both the nutrition and economic recovery teams want to do the same thing, just from word of mouth. This is trying to scale on its own.

We have traditionally always been worried about what if something doesn’t work out. Now we have to worry about what if something does work. AI adoption will spread organically, which is what you want, but it also brings up new governance questions. Banny Attiey, the Regional Measurement Advisor for the IRC leading the pilot in Burkina Faso, put it well: “Now that adoption seems to be moving so quickly, we’re focusing on how to better guide its use and ensure its security, reliability, and integrity.” That’s something we’re addressing both centrally and within our local programs.

“We have traditionally always been worried about what if something doesn’t work out. Now we have to worry about what if something does work.”
Kristy CrabtreeGlobal Lead of Technology for Programs, IRC

Anthropic: Why is data agility so crucial in humanitarian work specifically?

Crabtree: For us to get funding for a program, it takes a lot of advance planning. If we put out a proposal to do a mobile outreach program, we will do a mobile outreach program even if things change on the ground. But if we find out in real time that a community-based model for service provision would actually be more effective—because there was just a flood or a drought in this area that no one could have planned for—it can be difficult to pivot.

Everybody wants the whole industry to do more with less. Now more than any other time, while funding is so tight everywhere, the ability to be more flexible and more responsive to what the community needs is huge. The data allows us to make that decision, instead of a gut feeling.

Anthropic: What would you tell other organizations trying to figure out where to start with AI?

Crabtree: There’s not a perfect place to start. Start with something that’s easy to measure or easy to know if it’s working well or not. We really understood the problem that Burkina Faso was having, and we still spent a majority of our time defining that problem; that actually took a lot more time than developing the dashboard. The dashboard was the easiest part of that process.

The other advice I’d give is where you can get a cross-functional team together, you will build something better than you would have built on your own. People will be bought into the process because they developed their own judgment as part of the process. I would suggest organizations think beyond the immediately shiny thing and think about the thing that’s annoying and painful for staff to do, because then it will allow them to do more of the stuff that they want to do.

Anthropic: How should the sector be talking about AI?

Crabtree: Having these visualizations made for better health outcomes in Burkina Faso—that’s the story that we need to share. The STI prevention and response worked, and the reason we know it worked is because we had better visualizations, and we had better visualizations because we were able to address this really unique challenge that was also really huge at scale, in the data visualization. Instead of “AI did this thing,” it’s “health outcomes changed in this way, and AI was a part of that.”