Case study | Claude Agent SDK

JAKALA brings production AI agents to enterprise clients across Europe with Claude

Industry:
Professional services
Company size:
Large
Product:
Claude Agent SDK
Location:
EMEA

~70% reduction in time spent

on systematic and repetitive tasks across senior delivery teams

<24 hours campaign-optimization cycle

on accounts running the hybrid agent model, down from 5-7 days

JAKALA is a data and AI company headquartered in Milan, with more than 3,600 people across 30+ countries, serving clients in banking, insurance, luxury hospitality, telco, cruise, and education. The company’s flagship offering is an integrated delivery model—the AI Factory—that combines proprietary data infrastructure, in-house AI products, and production agents into a single governed engagement. Claude is the reasoning engine: it runs across 3,000+ employee seats and inside the production agents JAKALA deploys in client environments.

With Claude, JAKALA achieved:

  • Under 24-hour campaign-optimization cycles on accounts running the hybrid agent model, down from 5–7 working days.
  • ~70% of senior team time redirected from data assembly, reporting, and other systematic work to higher-judgment client work.
  • ~30% uplift in overall team productivity, with senior strategists now spending the majority of their time on strategic and advisory work.
  • 35–40% increase in client satisfaction scores on hybrid-managed accounts, measured through structured client feedback cycles.
  • Production agents shipping into client environments in weeks, down from a quarter for the first agent.
  • 3,000+ Claude seats spanning data scientists, AI consultants, planners, platform engineers, and corporate functions.

The challenge

Industrializing AI delivery across regulated European industries

For more than a decade, JAKALA had been developing hundreds of AI/ML models in-house, including propensity models, segmentation, marketing mix modeling, geospatial analytics, and recommendation systems. To scale that work into a single repeatable delivery model across regulated industries, the company needed a reasoning engine that enterprise customers could trust. “The bottleneck was not model availability,” said Marco Di Dio Roccazzella, Global Managing Director of JAKALA’s Data and AI Business Line. “It was model trustworthiness inside multi-step agentic workflows at enterprise scale.”

External pressures compounded the internal one. Generative AI engines were displacing traditional search as the way customers find brands, and JAKALA’s clients had no established way to measure brand visibility inside those AI engines. At the same time, the economics of labor intensive delivery were tightening. “If we did not evolve our delivery model from labor-intensive execution to AI-augmented service, our ability to keep investing in higher-value work for clients would erode,” said Amedeo Guffanti, Global Managing Director of JAKALA’s Activation Business Line.

These pressures showed up most concretely inside JAKALA’s Activation business, which runs media, campaign, and engagement delivery for global clients. Senior planners on multi-market accounts were spending 40 to 60 percent of the week assembling data, building reports, and stress-testing hypotheses rather than making decisions. A complete optimization loop on a complex multi-channel account took 5 to 7 working days, including pulling data from 8 to 12 systems, hand-consolidating it in business intelligence tools, running scenarios, building a deck, and presenting it to the client. Each iteration set the upper limit on how fast ROI could improve. JAKALA wanted that time spent on client decisions instead.

Claude on Google Cloud
Claude on Google Cloud

Build advanced AI agents with Claude on Google Cloud.

Read more

The solution

A reasoning core for the AI Factory

JAKALA evaluated leading frontier models against representative workloads: documents and prompts running up to 200,000 tokens, multi-step agents that needed to call JAKALA’s internal APIs, and synthesis work where the model had to nail tone, factual accuracy, and auditability simultaneously.

“The question was never which model wins,” said Di Dio Roccazzella. “It was which model becomes the reasoning core of the AI Factory.” The team graded each candidate on factual reliability, instruction-following across long agentic chains, latency and cost per task, and what they called “safe failure”: whether the model would admit uncertainty rather than fabricate an answer.

Three factors tipped the decision toward Claude. First, Claude reasoned well over the long, messy inputs that defined real client data across JAKALA’s verticals. Second, the team saw markedly more consistent behavior from Claude inside the multi-step, tool-calling workflows production agents required. Third, Claude’s safety and steerability posture matched the bar regulated clients set. “Claude refuses cleanly, asks for clarification rather than guessing, and is auditable in the way our regulated clients in banking, insurance, and telco genuinely require,” said Di Dio Roccazzella.

For Guffanti, the moment of conviction was more concrete. JAKALA had set several frontier models the same assignment: handle a full week’s media-performance analysis for a luxury cruise client, end-to-end, including tool calls into JAKALA’s geo-intelligence engine. Only Claude’s output cleared the senior strategy directors without revisions. “That was the signal,” Guffanti recalled. “We were no longer talking about a generative tool. We were talking about a colleague.”

Today Claude runs across the company on two tracks. The productivity layer is Claude Enterprise, deployed to more than 3,000 employees including data scientists, AI consultants, planners, platform engineers, and corporate functions. The production layer is a network of agents built on the Claude Agent SDK, with Claude Opus 4.6 for the most demanding analytical work, Claude Sonnet 4.6 as the default for agentic workflows, and Claude Haiku 4.5 for high-volume, latency-sensitive steps.

Each major client account runs a network of specialized Performance Agents covering search and shopping, programmatic, social platforms, creative-asset diagnostics, and incrementality reads. Each agent connects via MCP to the client’s ad accounts and to JAKALA’s geo-intelligence engine, reasons across the combined data, flags anomalies, and proposes specific actions. A human pod handles review, approval, and execution. “The agents do not replace planners,” Guffanti explained. “They turn every planner into a senior planner.”

Two proprietary products sit on this stack. JHexagon uses Claude Opus 4.6 to reason over multi-channel signals and 400+ external data sources, recommending how clients should allocate marketing spend at the micro-territory level. JHorizon measures how visible client brands are inside generative AI engines, producing a Findability Index that clients use as a recurring KPI.

JAKALA accesses Claude through whichever surface matches each client’s infrastructure: Claude on Amazon Bedrock, Claude on Google Cloud Agent Platform, or the Claude Platform directly with the API. “Most of our enterprise clients have already settled their AI procurement, security review, and data-governance frameworks around AWS or GCP,” said Di Dio Roccazzella. “Going through Bedrock or Google’s Agent Platform meant we inherited those controls. In regulated verticals, this collapsed a process that historically took months into weeks.”

Claude on Amazon Bedrock
Claude on Amazon Bedrock

Build innovative AI applications with safer systems from Anthropic, supported by secure infrastructure from AWS.

“Claude refuses cleanly, asks for clarification rather than guessing, and is auditable in the way our regulated clients in banking, insurance, and telco genuinely require.”
Marco Di Dio Roccazzella Global Managing Director, JAKALA

The outcome

Production agents shipping in weeks

On client accounts running JAKALA’s hybrid agent model, the shift was immediate and measurable. The campaign-optimization cycle compressed from 5 to 7 working days to under 24 hours. Overall team productivity is up about 30 percent. Roughly 70 percent of the senior time previously spent on data assembly, reporting, and status documentation moved to strategic and advisory work. Client satisfaction scores on those accounts rose 35 to 40 percent.

What changes inside accounts is the texture of the conversation. “The conversation with a CMO is no longer ‘when will we have the analysis?’” said Guffanti. “It is ‘the analysis is here, what do we want to do?’” One luxury-cruise account described the new dynamic as “the feeling that our agency suddenly has the same operational tempo as our revenue management team.”

Inside JAKALA itself, the heaviest Claude users turned out to be directors and partners, not junior staff. The agents were absorbing the assembly work, so the value concentrated where senior expertise has the most impact: client strategy, advisory, and direction. Teams who initially feared automation became its strongest advocates, Guffanti added, “once they saw the shift in repetitive work translating into more interesting assignments, not fewer assignments.”

The agent deployment process matured fast. JAKALA’s first production agent took about a quarter to go from design to live client deployment. The second was half that. By the fifth iteration, the team had a repeatable pattern that now ships new production agents into client environments in weeks.

Beyond marketing activation, JAKALA has begun extending the AI Factory model into Ardian’s private equity operations, applying Claude to due diligence and portfolio company management workflows, with adoption now underway at additional European PE firms.

“AI at JAKALA is not a pilot anymore,” said Di Dio Roccazzella. “It is the default operating mode of the company. The roadmap is not about adding more AI to JAKALA. It is about making the AI Factory the reference operating model for enterprise AI transformation in Europe.”

“Going through Bedrock or Google’s Agent Platform meant we inherited those controls. In regulated verticals, this collapsed a process that historically took months into weeks.”
Marco Di Dio Roccazzella Global Managing Director, JAKALA