Case study | Claude Enterprise

How Jamf reached 89% active usage in eight weeks with Claude Enterprise in AWS Marketplace

Industry:
Software
Company size:
Large
Partner:
AWS
Location:
North America

89% active usage among licensed employees

within eight weeks of company-wide launch

285 use cases documented across all 16 departments

with 98 fully implemented

Jamf manages and secures Apple devices for more than 70,000 customers worldwide. When the company set out to bring AI to its entire workforce, they chose Claude Enterprise as a tool any employee could pick up on day one. They paired the rollout with a governance framework that sorted use cases by risk and complexity, and a campaign that focused on what employees could reclaim rather than what they could optimize.

With Claude, Jamf achieved:

  • 89% active usage among licensed employees within eight weeks of company-wide launch
  • 285 documented use cases across all 16 departments, with 98 fully implemented
  • ~838 estimated hours saved per month from HR’s 21 implemented use cases alone, with 15 additional departments still completing documentation
  • 208 employees actively creating and sharing reusable Claude Skills, including HR, Legal, and Enterprise Transformation
  • An interactive AI Department Scorecard built with Claude in roughly eight hours, now reviewed weekly by all 16 department leaders
  • Expansion from 1,000 to 2,000 licenses in two months

The challenge

Routine work crowding out what matters

As Jamf grew globally across service desk, infrastructure, and client platform engineering functions, skilled employees were spending significant hours on documentation, communications drafting, information synthesis, and policy navigation. That work was necessary, but it was leaving less time for the analytical depth and creative judgment the same roles required at their best. Rather than letting AI adoption happen organically and inconsistently across departments, Jamf’s leadership looked for a way to build a deliberate, governed program from day one.

“Not all work is equal,” said Melissa Dunham, Senior Director of Information Technology at Jamf. “Some work requires your full attention, judgment, and creativity. Some just fills your day. Our AI program exists to help every employee find that difference.” The program was built around one central question, she added: “What would our employees work on if the routine took care of itself?”

Q&A: Cowork at Jamf
Q&A: Cowork at Jamf

How Jamf's engineering team turns structured workflows into interactive tools with Cowork

Read more

The solution

Claude Enterprise as a day-one tool, not an engineering project

Jamf evaluated several enterprise AI platforms on model quality, data privacy, administrative controls, cost, and ease of adoption. Building on an API would have required engineering resources and produced a tool primarily accessible to technical users. Claude Enterprise provided a secure, immediately deployable interface that any employee could use on day one, with enterprise-grade controls that met Jamf’s SOC2 and ISO-27001 compliance posture. Jamf chose to procure Claude Enterprise via AWS Marketplace to ensure accelerated procurement cycles and consolidated billing, enabling teams to access Claude Enterprise capabilities sooner.

For the programmatic half of the strategy, Jamf chose Claude on Amazon Bedrock as the API layer for embedded automation. Amazon Bedrock is a platform for building generative AI applications and agents at production scale. “Bedrock fits naturally into our infrastructure and procurement frameworks: No new vendor relationships, no new procurement overhead, and it maps cleanly to our existing cloud security and compliance controls like SOC 2 and ISO-27001,” Dunham said.

The architecture is split by design: Claude Enterprise handles broad employee knowledge work through a governed interface, and Claude on Amazon Bedrock handles developer-controlled API access for embedded workflows that don’t need a human at every step. Usage-based pricing also suits engineering-driven workloads where per-seat licenses don’t make economic sense.

Claude stood out for the quality and nuance of its responses on the tasks Jamf cared about most: complex analytical work, long-form drafting, and situations requiring careful reasoning. The context window also proved significant for use cases involving large documents and technical content.

Rather than treating governance as a gate that slows adoption to a crawl, Jamf built a model designed to be self-sorting. Developed by Nick Benyo, Principal Solutions Architect on Jamf’s Enterprise AI and Automation team, the “One Framework, Three Roads” approach applies one consistent set of principles around data security, acceptable use, and documentation, but provides three distinct paths based on use case complexity.

The Express lane covers approved tools like Claude Enterprise with no special approval required. The Toll Road handles configured use cases (custom Skills, MCP connectors) that need documentation and department-level review. The Off-Road path covers fully custom API implementations requiring architecture and security sign-off. An HR partner drafting job descriptions picks up the tool and goes. A software engineer embedding Claude into a workflow knows they need architecture sign-off. Nobody has to ask which process applies.

Jamf’s internal campaign, “Work on What Matters,” carries the same intentionality through to its language. “We deliberately avoid words like ‘efficiency’ and ‘optimize,’ which feel corporate and cold, in favor of language like ‘focus on what only you can do’ and ‘reclaim your time,’” Dunham explained.

The result: 285 documented use cases across every department without compliance exposure or ungoverned sprawl.

Claude on Amazon Bedrock
Claude on Amazon Bedrock

Build innovative AI applications with safer systems from Anthropic, supported by secure infrastructure from AWS.

“Bedrock fits naturally into our infrastructure and procurement frameworks: No new vendor relationships, no new procurement overhead.”
Melissa DunhamSenior Director of Information Technology, Jamf

The outcome

From individual productivity to organizational infrastructure

Claude has become embedded across all 16 departments as working infrastructure. HR leads with 21 implemented use cases with a pipeline of 55 more. In practice, automated new hire data eliminates five years of manual copy and pasting from another software tool. A monthly policy review Skill flags compliance deadlines across regions before they’re missed. The team built an HR virtual agent deflecting Tier 0 inquiries before they hit the service desk. Non-technical employees created many of the HR use cases, a proof point for the program’s broader democratization thesis.

Marketing’s story is about execution velocity: 62.5% of submitted use cases are in production, one of the highest conversion rates in the org. Competitive intelligence, SEO optimization, personalized social content at scale, and AI-powered live chat are all live — compressing the cycle from insight to execution across the entire content operation. Perhaps most telling: Enterprise Transformation, a 15-person team of strategic program managers, has Skills creators representing 60% of its licensed users. The people whose job is to drive organizational change have made building with Claude part of how they work.

One example captures what changes when AI tools become broadly accessible. Jamf’s AI program team used Claude to build an interactive department scorecard, processing data from Okta, the company’s learning management system, usage reports, and Jira into a self-contained HTML dashboard. The alternative would have been an engineering ticket and an estimated two to four weeks of development. Instead, it was built in roughly eight hours and is now reviewed weekly by all 16 department leaders. The scorecard has driven specific decisions: identifying a department with low access despite strong training completion, surfacing a training gap that led to a gamification initiative, and helping redistribute licenses to employees who needed them.

The same kind of time compression shows up on routine drafting, not just bespoke tool-building. “When Jamf changed its hardware refresh cycle policy, the full communications package was drafted, reviewed, and finalized in about four hours,” Dunham said. “Previously, that scope would have required two to three business days. The output quality was high enough that the review cycle dropped from three rounds to one.”

The adoption pattern has reached employees who were initially skeptical. Jamf’s campaign uses a four-persona framework to meet employees at their readiness level; for skeptics, the message is deliberately low-stakes: “You don’t have to overhaul anything. Just try automating one thing you’d rather not do.” The most common trigger for conversion is communications drafting. Employees who worried Claude would produce generic output changed their position when they saw a colleague use it to produce a strong first draft they could refine in minutes instead of hours. Heavy document loads are a close second: when employees with compliance reviews or policy research saw Claude process a 40-page document in seconds, the conversation shifted quickly.

The pattern extends to building Claude Cowork, enabled across all Claude Enterprise licenses at Jamf since early 2026, which gives non-technical employees a way to build interactive, reusable tools without engineering involvement. “Bespoke dashboard building for a specific question was impossible before,” Dunham noted. Jamf’s Facilities Director used Claude to create a dashboard that revealed office patterns at each company location, providing context for data-driven facilities decisions. She built it on her own with no technical assistance, the kind of one-off analytical tool that would never have cleared an engineering backlog.

Demand has outpaced supply. The first 1,000 Claude Enterprise licenses were assigned within four weeks. A waitlist of more than 200 employees built up in days. Jamf is now expanding to 2,000 licenses, already past its 2026 goal of 60% active usage across the organization. API-based implementations are underway through Claude on Amazon Bedrock for more deeply embedded use cases, and the 285 use case library serves as a pipeline for identifying which workflows merit deeper integration.

“It’s a completely different mindset we’re trying to cultivate,” Dunham said. “It’s not just ‘go use a new tool.’ It’s thinking differently about how you work, and what your time is actually for.” The company plans to close the year by asking each team a simple question: what did you free up, and what did you do with it?

“Bespoke dashboard building for a specific question was impossible before.”
Melissa DunhamSenior Director of Information Technology, Jamf