Q&A | Claude Cowork

How Jamf’s engineering team turns structured workflows into interactive tools with Cowork

Industry:
Software
Company size:
Large
Product:
Claude Cowork
Location:
North America

45 minutes

to build a conversational UI in Cowork with branching logic, role-based filtering, Jira integration, progress tracking, and structured file export

16 departments

using Claude Enterprise

Cowork
Cowork

Give Claude access to your local files and let it complete tasks autonomously. Agentic capabilities for non-technical knowledge work.

Read more

Jamf manages and secures Apple devices for more than 70,000 customers worldwide. The company recently rolled out Claude Enterprise across all 16 departments. Then the engineering team found Cowork and started replacing spreadsheets and checklists with guided, reusable workflows. Nick Benyo, Software Engineer on Jamf’s Enterprise AI and Automation team, sat down with Anthropic to discuss how the team is using Cowork, what surprised them about adoption, and where they see the most untapped potential. The following conversation has been edited for length and clarity.

What made Cowork click for your team?

Nick Benyo: It stopped feeling like a chatbot and started feeling like a lightweight app framework. It changed how we thought about what we could build. We saw that a Claude skill could show a visible checklist tracking progress through a multi-step process, then use the ask-question feature to pause and wait for real input. And MCP integrations show up almost like a heads-up display. Each of those pieces on its own is useful, but together they give you structure, interactivity, and live context in one place. And anything you build is reusable by default. You’re not writing a one-off script, you’re building a tool anyone on the team can pick up and run.

Has adoption spread beyond engineering?

Nick Benyo: The biggest surprise is that it’s not engineers driving the broadest adoption. People across the org are using Cowork for data blending, analysis, and dashboard building. Bespoke dashboarding has been huge. Tasks that previously required a BI tool or an engineer’s help, people are now doing themselves in minutes. Nobody had to teach them how to write a skill or explain what an MCP server is. The barrier to building isn’t technical skill, it’s just knowing what you want and making sense of what you’re getting back. Once people realized that, adoption took care of itself.

Walk us through a specific skill you’ve built.

Nick Benyo: Our engineering team has a performance review spreadsheet that covers seven areas across levels from Associate to Principal. Depending on your role, some competencies don’t apply. Engineers doing self-evaluations had to navigate all of that on their own with limited guidance on what a good answer looks like. Many people found it intimidating.

We built a skill that turns that spreadsheet into a guided conversation. It asks your name, level, and role type, then builds a personalized checklist of competencies to cover. From there it works through each one: asks about a specific behavior, listens to your answer, then pushes for a concrete example. In the old process, someone might write “I do thorough code reviews” and call it done. The skill won’t let you off the hook: what review, what feedback did you give, what changed because of it? If you get stuck, it can pull up your recently closed Jira tickets to jog your memory.

A typical session runs 60 to 90 minutes with a visible checklist tracking progress. At the end it generates a file you can review and paste back into the original spreadsheet and a summary report with a level assessment and development plan.

How long did that take to build?

Nick Benyo: Under 45 minutes. At a previous employer, something comparable was a full team and three months of build time. You’re talking about a conversational UI with branching logic, role-based filtering, Jira integration, progress tracking, and structured file export. Testing was just as fast. I told the skill to sample a few questions from each competency instead of running the full set and it adjusted on the fly. No code change, no redeployment. The test framework was up and running in a single prompt.

“The biggest surprise is that it’s not engineers driving the broadest adoption. People across the org are using Cowork.”
Nick Benyo Software Engineer, Jamf

How does the quality compare to the old process?

Nick Benyo: Before this, engineers either rushed through it or were overwhelmed and avoided filling it out entirely. The results were inconsistent and managers had to work with whatever they got. When I went through the evaluation myself, the skill reframed something I said about my own work and I almost typed back “I feel so seen right now.” The engineer walks away feeling like they had a real conversation instead of the painfully awkward self-promotion vibe of a self-evaluation.

Are there other workflows you’ve brought into Cowork?

Nick Benyo: The software vendor review skill is another good example. It’s a structured 12-question review with clear steps, but the startup cost of manually researching a vendor’s capabilities meant reviews were often late. The skill researches the vendor, drafts answers, and walks the reviewer through each one for approval.

We’re also looking at plugins as a way to put guardrails around how data gets queried. A plugin is a bundle of related skills and configurations that ships as a unit. When a skill needs data, it shouldn’t have to know whether to hit a live API or a warehouse. Plugins can set those rules through the MCPs they include and the logic in their skills. A plugin might route to the data warehouse first for anything historical or aggregated, and only reach out to live sources when the request needs real-time data. That keeps API load down, keeps responses fast, and means the person using the skill never has to think about where the data came from.

The human is still making the decisions. Cowork just makes sure the process doesn’t stall or come back with the wrong data.

Where do you see the most untapped potential?

Nick Benyo: Structured workflows are the big opportunity. I’ve worked with teams that have full React webapps dedicated to provisioning resources and spinning up pipelines. There’s usually an entire team building and maintaining those. That’s a natural fit for Cowork, and a stronger case than the evaluation skill, because those React workflows are rigid. When something goes wrong or a step doesn’t apply, they break. Cowork is adaptive by default.

The most exciting piece is shared read/write between users. So far, most of what we’ve done is read-heavy. But we’re exploring a skill that gives engineers a guided template to workshop ideas, walk through feasibility, then write the output to a persistence layer and use similarity search to connect them with others working on something related. Right now, those connections happen by accident. Building discovery into the workflow itself is where we think the real leverage is.

What advice would you give another team getting started with Cowork?

Nick Benyo: Lean into the interactive elements. The task list, the ask-question feature, the MCP calls visible on the side. Once you start thinking of Cowork as a canvas with interactive elements you can fill, the use cases become obvious. Look for high-value knowledge work that has structure: a checklist to get through, inputs to collect, data to pull in, outputs to produce.

Don’t overthink the first skill. Pick a workflow that’s annoying, structured, and repeatable, and build it. The engineering evaluation took 45 minutes. Once people saw what came out of that, they started finding their own use cases without being asked.

Claude Enterprise, now available self-serve

Any organization can now purchase Claude Enterprise directly—no sales conversation required. Set up SSO, invite team members, and start working in minutes.

Read more
“The human is still making the decisions. Cowork just makes sure the process doesn’t stall or come back with the wrong data.”
Nick Benyo Software Engineer, Jamf