Case Study
Frontier intelligence a trading firm can trust
Results
- +32%: Claude Fable 5.1 performance over Fable 5 via Jane Street’s internal agentic coding eval
- ~1 week: Time to migrate large codebase with Claude Fable, down from months
Background
Jane Street is a global trading firm whose edge depends on the quality and speed of its quantitative research. It builds the models, strategies, and systems that price and trade a wide range of financial instruments. For years, its developers struggled to build AI agents that could complete research tasks on their own across large datasets. Early attempts were frustrating and inconsistent.
Impact
That changed as models became more capable and reliable. When Jane Street adopted Claude 3.7 Sonnet, it saw a step-change in how its agents performed on long, multi-step tasks. Agents could carry a task from start to finish without stopping partway through or needing rework. With each successive model generation, AI adoption accelerated across the firm, and teams built AI into their daily work in research, engineering, and design. Claude is now deployed nearly wall-to-wall across the organization.
The payoff is higher research throughput. Researchers now supervise teams of agents that analyze code, monitor training runs, and process results. Experiments that once needed constant supervision now run on their own over a weekend. One researcher estimates completing about 50% more analysis than they did a year ago; the effect is more studies, tested faster.
Claude Fable enables agents to take on longer, multi-step tasks. A researcher also used it to refactor a large Python application that he built, organizing the sprawling code into a clean structure. He then migrated the codebase to a more robust language in about a week. Similar work would normally have taken a team months to complete. For a firm whose edge depends on research speed, Fable has cut the time it takes to run experiments and test new financial tools.
For Jane Street, what sets Fable apart is “research taste”—the judgment to pursue reasonable strategies and produce thoughtful work. Its agents check their own work, take on more complex projects, and stay focused on long-term goals. As their results become more reliable, Jane Street is bringing agents deeper into its research. Use has spread well beyond the research teams. Designers now often write production-ready code for features and hand it directly to developers to merge.
Jane Street has watched model capability climb quickly on its internal evaluations, which grade an agent’s work on quality, accuracy, and trustworthiness against work its own engineers have already done. Models that once passed just 1% of those tests eventually outgrew them, so Jane Street built a harder agentic coding evaluation. On it, Claude Fable 5.1 improved on Fable 5’s score by 32%. “In internal benchmarks, Claude Fable 5.1 solves more of our coding problems than Fable 5 or Opus 5, and achieves state of the art on trading intuition,” said Craig Falls, Head of Quantitative Research at Jane Street. “While prior models became hard to follow the longer they worked, Fable 5.1 remains readable over long, multi-step tasks.”
“We’ve always had more ideas than we’ve had the bandwidth to execute on. Agents like Claude have dramatically improved our velocity, multiplying the impact each person can have.”
