Case study | Claude Platform

JetBrains builds developer tools with Claude in Amazon Bedrock

Industry:
Software
Company size:
Medium
Product:
Claude Platform
Partner:
AWS
Location:
Europe

19% improvement

in documentation generation

59% increase

in refactoring success rate

JetBrains, a leader in integrated development environments (IDEs), uses Claude in Amazon Bedrock for their AI-enhanced development tools, including Junie, their AI coding agent, helping programmers code faster, more accurately, and with greater enjoyment.

According to JetBrains’ internal benchmarks, Claude outperforms a popular frontier LLM with:

  • 19% better documentation generation (measured by chrF score, which evaluates text similarity and quality)
  • 59% increase of user-driven refactoring success on ratio of syntactically correct code
  • 53%+ task completion success, placing it among top-tier AI coding agents

Making development more productive and enjoyable

JetBrains has helped developers work efficiently since 2000. The company’s mission is to make the development process more productive and enjoyable by creating tools that understand developers’ work and how they write code.

With the emergence of large language models and generative AI, JetBrains saw an opportunity to transform their approach.

Why JetBrains chose Claude in Amazon Bedrock

After evaluating multiple AI models, JetBrains selected Claude in Amazon Bedrock for its exceptional performance in code-related tasks and the comprehensive benefits of AWS’s fully managed service, Amazon Bedrock.

“Claude consistently outperformed other models in our coding applications,” said Vladislav Tankov, AI Director at JetBrains. “When we implemented it for in-editor code generation, we achieved 100% syntactically correct code on multiple datasets—something we hadn’t seen with any previous model.”

Beyond Claude’s capabilities, Amazon Bedrock delivered significant advantages. Amazon Bedrock provides a useful Converse API with minimal customization requirements, creating substantial development efficiencies for JetBrains.

Customer demand also validated their decision. Tankov shared, “Our customers actively requested Claude integration in our AI assistant—some contacted our technical leads directly through LinkedIn.”

Through Amazon Bedrock, JetBrains can maximize Claude’s capabilities while benefiting from Amazon Web Services’ (AWS) robust and secure infrastructure, creating a foundation for their AI-enhanced development tools and Junie coding agent.

How Claude enhances traditional development tools

JetBrains integrated Claude into their suite of development tools to power AI-enhanced coding features that deliver significant improvements:

  • Documentation generation (19% improvement): Claude creates comprehensive, accurate documentation for code.
  • User-driven refactoring (59% higher success): User-driven refactoring success improved by 59% in terms of generating syntactically correct code, showing that Claude handles developer-requested improvements more reliably.
  • Agentic workflows: Claude excels in complex scenarios, like applying GraalVM to a Gradle project—a notoriously complex task.

How Claude powers Junie’s agentic capabilities

In January 2025, JetBrains launched Junie, the coding agent, designed to handle tasks of any complexity for developers. With the launch of Junie, JetBrains proposed a new way of working with AI tools in JetBrains IDEs when an agent acts as a collaborator in a project.

While Junie uses multiple AI models, JetBrains depends on Claude for complex coding challenges already saving hours of work for developers. Coupled with the power of JetBrains IDEs, a coding agent powered by trusted LLMs is capable of not only proposing the solutions for the task, but also running and testing the code, exploring the entire project.

Andrew Zakonov, a product leader of Junie by JetBrains explains, “Our philosophy is simple: it’s our job—not developers—to determine which model performs better for a task. The data-driven approach and constant testing and benchmarking ensures Junie’s model choices consistently remain one of top-tier coding agents.”

Junie follows a four-step workflow that balances autonomy of the agent with developer control:

  1. Task assignment: Developers delegate coding tasks ranging from simple changes to complex features
  2. Project exploration: Junie analyzes the codebase to understand project context
  3. Solution proposal: Junie presents a plan for developer review before making changes
  4. Task execution and testing: Junie implements, tests, and adjusts the code if needed

Making coding agent a reality for developers and teams

Integrated into JetBrains IDEs, Junie makes coding agents the reality for millions of developers bringing a few advantages to daily development work:

  • For new projects, Junie can help minimize “blank page syndrome” by generating initial scaffolding. This helps developers start working faster–without the fear of the blank page when you’re not sure where to begin.
  • For routine tasks, Junie quickly and efficiently automates repetitive work across multiple files, while developers focus on more creative aspects of development.
  • For testing, Junie automatically writes, runs, and corrects tests, streamlining the most tedious part of development.
  • Most importantly, Junie enhances creativity by freeing some time or proposing unexpected solutions. Andrew Zakonov explains, “Developers that used Junie before were surprised by Junie’s approaches to tasks. These unexpected solutions encourage more experimental thinking in development.”

Reimagining the future of software development

JetBrains sees autonomous coding agents as a new AI tool that complements traditional IDE and can increase end-to-end developer productivity. “We believe coding agents will open two doors,” says Zakonov. “First, they multiply development speed and improve code quality. Second, they make coding more pleasant and fun by helping developers find better creative solutions.”

Through their collaboration with Anthropic and AWS, JetBrains continues their mission of making development more productive and enjoyable. By deploying Claude within both their IDE features and their groundbreaking Junie agent, JetBrains is helping shape a future where AI and human creativity combine to transform how software is built.

Enterprise

Security, compliance and admin controls for your whole team.

US$20 + tax

Per seat / month, billed annually.
Usage is charged at API rates, based on what your team uses. Annual commitment required. Minimum 20 seats.

Need help with your rollout? Contact sales

Usage limits (opens in new tab) apply. Prices shown don’t include applicable tax. Price and plans are subject to change at Anthropic's discretion.