Case study | Claude Code

JetBrains pioneers multi-agent IDE experience with Claude Agent

Millions of developers now benefit from the Claude Agent SDK, the same underlying technology that powers Claude Code, natively inside of JetBrains

JetBrains, the company behind IntelliJ IDEA, PyCharm, and other IDEs trusted by 15+ million developers worldwide, has integrated Claude Agent as their first third-party coding agent available directly inside the IDE—no additional plugins or subscriptions required.

Using Anthropic’s Claude Agent SDK—the same technology that powers Claude Code—JetBrains is pioneering an open, multi-agent approach to developer tooling. Claude Agent gives developers frontier agentic coding capabilities within the workflows they already know and love

The Strategy Move Toward Multi-Agent Choice

Since launching Junie, their first-party coding agent powered by Claude in April 2025, JetBrains observed strong developer demand for an open AI ecosystem. Internal benchmarks consistently showed Claude’s superior performance in code generation, documentation, and refactoring tasks. As Claude Code gained traction as a leading standalone agent, the path forward became clear.

“Claude Code has earned broad recognition among professional developers,” said Denis Shiryaev, Group Product Manager at JetBrains. “We’re excited to build off Anthropic’s Agent SDK to power our Claude Agent, and to make this natively available to our developers. Developers can now use the power of Claude’s agentic capabilities, the same ones that make Claude Code so effective, to accomplish high-value tasks directly inside Jetbrains. This brings the power of JetBrains and Claude to the next level together.”

The integration aligns with JetBrains’ philosophy of leveraging the best innovations, whether developed internally or with Anthropic, to ensure developers have access to best-in-class tools and the power of choice.

Seamless Integration

Claude Agent is included in the JetBrains AI subscription, at no extra cost, alongside Junie. This unified subscription model eliminates complexity while giving developers flexibility with which agent to use in their work.

Key advantages:

  • Native IDE access: Claude Agent operates directly within JetBrains’ AI Chat interface, accessing IDE functionality through the JetBrains MCP server. Developers can navigate codebases, execute searches, and apply refactorings without switching contexts
  • No deployment overhead: No separate plugins to install, authentication flows, or standalone tools to manage
  • Unified experience: All AI assistance appears in a single chat interface via JetBrains AI Assistant, streamlining workflows

An Open Ecosystem Vision

The Claude Agent integration represents JetBrains’ first step toward an open AI ecosystem within their IDEs—giving developers real choice.

“This is just the beginning of opening up our AI ecosystem,” Melnikov explained. “Developers will have the freedom to work with various agents, all seamlessly integrated into their IDE. No extra plugins to install. No extra subscriptions to manage.”

This approach acknowledges that different developers have different preferences and different tasks may call for different AI capabilities. By supporting multiple agents within a consistent interface, JetBrains lets developers optimize their workflows without sacrificing the integrated experience their IDEs are known for.

Build on Claude Code’s Foundation

By building atop the Claude Agent SDK, JetBrains leverages the same foundational building blocks that make Claude Code effective– context management, file operations, tool calls and code execution–-all now native within the JetBrains IDEs that developers love.

JetBrain’s launch of Claude Agent represents more than a product integration. It demonstrates how Claude Code’s success can extend into open, multi-agent developer ecosystems. As JetBrains continues expanding their AI ecosystem, they’re taking a leadership role in defining the future of AI-powered software development.

“Developers will have the freedom to work with various agents, all seamlessly integrated into their IDE.”
Denis Shiryaev Group Product Manager, JetBrains