Case study | Claude Platform

Jumpcut helps Hollywood find the next big script with Claude

Try Claude
Contact sales
Industry:
Entertainment
Company size:
Small
Product:
Claude Platform
Location:
North America
35,000+ hours
saved in script reading time
200+ companies
using ScriptSense

Read more
Next

Video caption
Next

Read more
Next

Video caption
Next

Prev
Next

Jumpcut uses Claude 3 Opus to save Hollywood studios, agencies, and production companies hundreds of hours on script reviews by generating comprehensive reports that help entertainment teams review more scripts and more writers catch their big break.

Finding the right script

Each year, hundreds of thousands of screenplays compete for attention from creative executives, agents, managers, and talent. But meticulously analyzing a script takes hours at a time, and many decision makers prioritize reading projects from established writers, leaving most scripts unread and hindering the production of novel ideas from new writers.

Jumpcut offers a radically different approach using generative AI. Its founders have built a product, ScriptSense, to reduce the hours spent analyzing each script so entertainment teams can deeply consider a more diverse array of projects.

Teams upload scripts to ScriptSense to produce comprehensive script coverage on everything from scene summaries to character breakdowns to similar titles—all in seconds. In order to capture the rich stories and unique subtext from each script, the team chose to power ScriptSense with Claude.

App screen from the Jumpcut platform
In storytelling, subtext matters. Other foundation models required significant prompt engineering and still weren’t able to capture the nuances of what made a script unique. Claude analyzes scripts more effectively and produces work that sounds more human, all with significantly less prompt work.

— Kartik Hosanagar, Chairman and Founder of Jumpcut

Evaluating scripts in seconds

Over the course of a 100+ page screenplay, a reader will often encounter multiple storylines, flashbacks, and changing points of view. The story is woven together by lines of dialogue, scene and action descriptions, and transitions. Standard LLM summaries fall short of capturing the nuance and subtext contained in these documents. And it’s these small details that elevate an award-winning screenplay from the rest of the pack.

With ScriptSense, the Jumpcut team built a multi-step, agentic architecture to break a script down into its core components and understand the plot, character, and thematic devices that form the story.

App screen from the Jumpcut platform
We ran tests and evaluations across all major foundation models, which revealed that Claude performed best at the summarization and creative analysis subtasks involved in the multi-step script breakdown process. The end result was more context-rich results that help entertainment teams make informed decisions faster.

- Dilip Rajan, Co-Founder and Head of Product of Jumpcut

In addition to high quality, unbiased script coverage, ScriptSense breaks down silos across large teams by indexing all uploaded material and making it easily searchable in a centralized database. When a studio or agent is looking to meet a very specific content mandate, they can easily search across the thousands of scripts that their teams have collected, down to the detail of subgenres, settings, themes, type of characters, or storylines.

Results with Claude

After integrating Claude, Jumpcut observed a dramatic increase in both the quality of generated script coverage and reported user satisfaction. The coverage started to capture nuances in complex screenplays that were previously being missed—such as certain types of humor, or implied character motivations.

With the increased quality of script coverage, Jumpcut was able to close several key enterprise deals. To date, users at 200+ companies are using ScriptSense and have saved 35,000+ hours in reading scripts to save time in finding their next big hit. As a creative executive at a leading production company put it, “ScriptSense gives me a superpower — it helps me kiss all the toads to find the diamond in the rough”.

Even better, building Claude into ScriptSense was a smooth and straightforward process for Jumpcut. “The workbench in the Anthropic Console made it easy for the team to collaborate, iterate, and test the various prompts involved in the script breakdown process,” says Rajan. “The prompt engineering process was faster than with other LLMs that Jumpcut had previously tested—and the team found Claude to be more responsive to detailed instructions and easier to steer.”

Next

Video caption
Next

Prev
Next