Case study | Claude Platform
Juno helps people with chronic illness find patterns in their symptoms with Claude
Juno is an AI health assistant for people living with chronic illness. People talk to it by voice or text about how they’re feeling each day, and it draws on the medical history and biometrics they bring in to turn those conversations into symptom patterns and doctor-ready summaries. Its voice and text agents run on Claude. The product took shape during Y Combinator’s Spring 2026 batch, when a two-person team had to ship fast.
With Claude, Juno:
- Increased next-day retention 10% across 4,000 users after using Claude’s large context window to process its onboarding flow.
- Lifted first-conversation conversions 3-4% after moving from Claude Sonnet to Claude Opus.
- Built automatic symptom tracking with Claude Haiku to infer severity from how users describe their day.
- Created voice and text agents with access to roughly 50 tools, for tasks like medication tracking and calendar management.
- Onboarded more than 100,000 patients since launching in October, with the app built and maintained by a two-person team using Claude Code.
The challenge
Building for a community many tools overlook
The apps built for people with chronic illness can often be thin and fragmented, aimed at what many treat as a niche. “A lot of people treat this as a minority community, when in fact one in three adults live with a chronic condition,” said Marshall Gould, co-founder and CEO of Juno.
People with chronic illness often manage several symptoms a day, many of them correlated with environmental factors. Finding what drives a flare-up means tracking everything, and most people won’t keep a manual log. They also tend to be less than fully candid with the professionals meant to help them, leaving out what feels embarrassing or beside the point. The people with the most to gain from pattern detection are often the least likely to produce the data that makes it possible.
Gould and his co-founder both live with chronic conditions, and while earning a master’s in genomic medicine at Oxford, Gould researched how people with chronic illness use social media. “When people think about chronic illness, they think about someone looking obviously ill,” he said. “The reality is many people with a chronic condition look fine on the outside, but it’s just a mask for trying to live a normal life.”

Claude helps healthcare organizations move faster without sacrificing accuracy, safety, or compliance. Less administrative work, more time with the people you serve.
Read moreThe solution
Reading symptoms in how people talk
To pick a model, Juno’s founders ran a head-to-head usability test with 100 people living with chronic illness. Each user asked a real health question, like describing a symptom and asking what to do, then scored how useful each model’s answer was. Claude Opus scored highest of the models they tried. Early on, the team relied on a fine-tuned model, but found that prompting Claude, and moving to each newer release, beat what fine-tuning gave them. So they shifted to a system prompt, refining it to roughly 4,000 lines over three to four months to consistently perform well for their users.
The product runs on a mix of Claude models, each doing a different job. Claude Sonnet carries the everyday conversation, the daily check-ins where someone describes how they’re feeling. Claude Opus takes the tool calls where accuracy matters most, drawing on the roughly 50 tools the voice and text agents share: a user can tell Juno they have taken their morning medications and have it update the log, ask what they have missed, or, on a low-energy day, have it reshape the calendar around the most important tasks and push the rest to later in the week.
The agents work from the health data each person chooses to share. Users upload their medical history, records, diagnoses, and medications directly into Juno, and the app pulls in data from connected devices and wearables where available. A newly-available Gmail connection lets users import the test results and referral letters buried in their inboxes, and direct integrations with health systems’ electronic records are in development.
Underneath each conversation, Claude Haiku reads the transcript and extracts symptoms and patterns, scoring them on Juno’s own severity scale. Someone who mentions their head hurts and wonders whether it’s the coffee gets a headache logged with the time and a likely trigger, no form required. Logging a symptom as a five out of ten, with the time and a probable cause, is the kind of structured chore patients tend to abandon. Juno reads it from the conversation instead, learning each person’s baseline way of speaking and inferring how bad a day is from the words they use.
The tone is a deliberate choice, too. Because Juno stays non-judgmental, people tell it the things they might hold back from a live conversation, surfacing patterns a clinical intake might miss. The same closeness creates a risk, though. A model that agrees with whatever a user says can also be highly retentive and quietly harmful. “It creates a cascade that’s almost limitless,” Gould explained.
Juno’s prompts draw on motivational theory, guiding people toward their own realizations rather than naming what’s wrong. The prompts also rely on Gould’s Oxford research showing that people with chronic illness engage roughly eight times more with encouragement and small wins than with negative content. “Our aim isn’t to be the nicest chatbot in the world,” he said. “It’s to create something more actionable, to make people healthier.” Juno’s semantic analysis shows the pattern: mood often dips over the first few sessions, when Juno isn’t simply telling people what they want to hear, then climbs over time.
Building and testing the app as a team of two
The founders lean on Claude Code and Claude Cowork to move fast. “Being a team of two, you have to be extremely efficient,” Gould said. Cowork can take a task like building a pitch deck most of the way to done on its own, and for heavier work the team kicks off large batches of agents, sometimes around 100 at once, to work a complex build in parallel. The front end started in Claude Design, where the team wrote a design.md spec covering fonts, structure, and colors that Claude follows when generating new screens. “We like to give Claude some free rein to experiment with what would be good UX and UI,” Gould said, “and then, using our own taste, we make it better.” In practice that means letting Claude draft ten layouts before they pick one and refine it by hand.
Mobile testing is the hardest part for a two-person team, with a long list of devices and screen sizes to cover. Juno connects Claude Code through the Model Context Protocol (MCP) to mobile simulators that run in the cloud around the clock. When a bug appears, Claude Code reproduces it across devices, applies a fix, runs CI/CD checks with a Claude Code review, and confirms the fix before it ships.

Give Claude access to your local files and let it complete tasks autonomously. Agentic capabilities for non-technical knowledge work.
Read more“We want to take the average time to diagnosis from 7.6 years down to just a couple of months, if not days.”
The outcome
Higher usability, and users who stay
Since launching in October, Juno has grown to more than 100,000 users, and the founders run five to ten user calls a day to shape what comes next. Half of its users manage more than three conditions at once.
On the first conversation, moving from Claude Sonnet to Claude Opus lifted conversion by 3 to 4%, as new users reached a moment of value sooner. That same move helped retention: once Opus could take in Juno’s full onboarding, about 50 slides of personal history, through its large context window in one pass, next-day retention rose by 10%. “The more that you do, the less useful the app becomes,” Gould said. A generalist app can only stretch so far, which is why Juno is moving toward generative UI that reshapes itself per condition: a period-tracking section for endometriosis, live blood pressure tied to energy for POTS.
The larger goal is diagnosis. “The one thing every person with a chronic illness has in common is that they were once undiagnosed,” Gould said. By Juno’s own figures, getting that diagnosis in the U.S. is often slow and expensive, on the order of $30,000 per patient. For rare conditions, the path is longest: studies have found it takes an average of 7.6 years in the U.S. to reach a correct diagnosis, through visits to as many as eight physicians and two to three misdiagnoses along the way. By structuring a long medical history, lab results, and daily conversation into something a doctor can read in a page, Juno wants to compress that. “We want to take the average time to diagnosis from 7.6 years down to just a couple of months,” Gould said, “if not days.”
Anthropic's agentic coding tool. Claude Code understands your codebase, edits files, runs commands, and helps you ship faster.
Read more“Our aim isn’t to be the nicest chatbot in the world. It’s to create something more actionable.”
