Case study | Claude Platform

Kai delivers preemptive exposure management with Claude

Industry:
Cybersecurity
Company size:
Startup
Product:
Claude Platform
Partner:
AWS
Location:
North America

99.5% of 2.5 million software composition analysis findings eliminated

as false positives, with true findings auto-remediated

Investigated and triaged 250 million vulnerabilities

surfaced by enterprise scanners in 20 hours, eliminating 83% as benign and triggering auto-remediation for the exploitable findings

AI has made attackers fast: the window between a vulnerability’s discovery and its exploitation has shrunk from weeks to hours, and sometimes minutes. Defenders, meanwhile, face more findings than any human team can investigate. Kai is a cybersecurity company with an AI-native platform for autonomous defense. Using Claude as the analysis layer, the platform autonomously investigates, triages, and remediates security findings across application security, enterprise and infrastructure.

With Claude, Kai:

  • Investigated and triaged 250 million vulnerabilities surfaced by enterprise scanners in 20 hours, eliminating 83% as benign and triggering auto-remediation for the exploitable findings
  • Eliminated 99.5% of false positives across 2.5 million findings from Software Composition Analysis (SCA) of 5,000 container images within one hour, saving 3 million hours annually
  • Reduced zero-day and supply-chain attack response from days or weeks to a few minutes, with all affected assets identified, mitigation steps generated, and threat hunting launched autonomously

The challenge

A human-led process built for a threat environment that no longer exists

Inside a large enterprise, security scanners never stop producing findings, and every finding waits on a human security team to investigate it. “A skilled security analyst can thoroughly investigate 10 to 20 vulnerabilities per day,” said Damiano Bolzoni, Kai’s co-founder and CTO. “Our customers were sitting on millions of findings.” AI-enabled attackers are moving faster than human defenders can resolve their backlog, creating an exploitable time gap that is structurally impossible to close with human-led workflows alone.

The industry’s answer to that backlog is Continuous Threat Exposure Management, or CTEM, a process of identifying, prioritizing, validating, and remediating exposures. The process was designed to close the gap, but was also designed to be executed by humans. Every phase that depends on human investigation or coordination becomes a bottleneck. The vulnerability stays exploitable for as long as the cycle is stalled, and a process measured in weeks never catches up to attackers who move in hours.

Kai’s goal was to run every phase of that cycle autonomously, as fast as attackers move and as accurately as a senior analyst. The obstacle was distilling intelligence from unstructured data at scale. That intelligence informs how inputs are selected and enriched, how context is gathered and applied across millions of findings, and how outputs translate directly into remediation plans and mitigating detection rules. Kai needed a model that could produce analyst-grade intelligence from that data, across millions of signals, without sacrificing the accuracy that makes the output actionable.

Claude on Amazon Bedrock
Claude on Amazon Bedrock

Build innovative AI applications with safer systems from Anthropic, supported by secure infrastructure from AWS.

The solution

Selecting Claude as the analysis layer

Kai’s founding bet was that defending against AI-enabled attacks required collapsing and replacing the fragmented stack of security tools rather than adding AI on top of it. “When the foundation is fragmented, AI makes fragments faster,” Bolzoni explained. “It does not close the gaps between them.”

Many security platforms carry the weight of architecture decisions made before the AI era. “For us, there was no before,” Bolzoni said. “Kai was conceived and built at a moment when Claude and frontier models already existed.”

That put the weight on model selection. At Kai’s scale a single model error does not stay contained; it propagates through the pipeline, leaving a real vulnerability unremediated or an asset misattributed. The bar, Bolzoni added, was commercial as much as technical: “The CISOs we spoke with were not going to act autonomously on findings from a system that could not function at the level of their best analysts,” Bolzoni said.

To find the right model, the team ran side-by-side tests against representative CTEM tasks, measuring extraction accuracy, schema compliance, hallucination rate, latency, cost, and how much human cleanup each result required. “What stood out about Claude was its consistency,” Bolzoni said. “The combination of analysis, depth, and instruction-following held up across the volume and variety of inputs our customers bring to the platform every day.”

Trust shaped the access path as much as the model choice. Kai builds for Fortune 500 and Global 2000 enterprises, and the vulnerability data, asset metadata, and environment context those customers put into the platform come with hard requirements about where it goes and who can access it. “For a security platform handling sensitive data at the scale Kai handles it, the access path to the model is not an implementation detail,” Bolzoni noted. “It is a security decision in its own right.” Kai’s decision was Amazon Bedrock.

“Bedrock gave us the access controls, monitoring, and compliance framework that made autonomous execution at enterprise scale something our customers could approve, not just evaluate,” Bolzoni said. The setup paid off in the evaluation itself: with identity, access control, and logging patterns already in place, the team spent its time testing model quality against real workflows rather than on procurement and security setup. Consolidation mattered too. “Using fewer vendors means leaner infrastructure and tighter control over how customer data is handled,” he added.

An AI-native platform for autonomous defense

Kai built an AI-native platform to run the entire exposure management cycle. The platform autonomously pulls from scanners, logs, asset inventories, and threat feeds, and multiple investigative agents correlate that data, separating true exposures from noise. Kai then scores severity in the context of the environment, assessing network reachability, vulnerability chaining, and real-world exploitability so the issues that matter surface first. Validated exposures get remediation plans routed to the responsible owner, with ticketing and verification built into the pipeline.

At the core of the architecture is a harness: a layer of deterministic algorithms that ingests, cleanses, deduplicates, validates, and chunks raw security data before any of it reaches the model. Claude then analyzes inconsistent findings and extracts insights from unstructured data. Kai routes that work across Claude Sonnet and Opus models, applying the one best suited to each task. “We implemented Claude, and LLMs in general, as a fully autonomous system rather than as a chatbot,” Bolzoni said. “That allowed us to use LLMs in sensitive and complex workflows while keeping control, auditability, and reliability.”

Choosing the right Claude model
Choosing the right Claude model

Learn when to use Haiku, Sonnet, or Opus to get better results and stay inside your rate limit. A practical guide to picking the right Claude model.

“Amazon Bedrock gave us the access controls, monitoring, and compliance framework.”
Damiano BolzoniCo-founder and CTO, Kai

The outcome

Preemptive exposure management

For one Global 1000 company, the numbers were straightforward: Kai processed 2.5 million Software Composition Analysis (SCA) findings from 5,000 images in under an hour with 99.5% eliminated as false positives. The triage work Kai absorbed saved roughly 3 million engineering and security hours annually. When threat intelligence identified a new supply chain attack, Kai delivered a remediation solution within minutes.

The remediation side is where Kai’s ability to preempt attacks becomes concrete for engineers. For validated findings, Kai generates least-invasive auto-remediation, resolving dependencies upstream and downstream so a fix would not introduce a breaking change. “Engineers do not receive a vulnerability report and a problem to solve,” Bolzoni said. “For AppSec findings, they receive commit-ready fixes with the dependency analysis already done. What remained was the work that actually requires human judgment.”

Looking ahead

Kai’s architecture is designed so that as frontier models advance, its capabilities advance with them. “Kai’s roadmap expands autonomous defense beyond the CTEM cycle, into domains where the intelligence Kai has already built creates a direct path to deeper, more specialized coverage,” said Galina Antova, co-founder and CEO. “Frontier model advances are accelerating what is possible faster than we anticipated when we started building.”

“What stood out about Claude was its consistency. The combination of analysis, depth, and instruction-following held up.”
Damiano BolzoniCo-founder and CTO, Kai