Case study | Claude Code

How a philanthropy veteran built an AI fundraising tool for nonprofits with Claude Code

Industry:
Beneficial Deployments
Company size:
Small
Location:
North America

328 nonprofits on the platform

within months of beta launch

Prototype approach raised $100,000 in year one

8 grants from mostly cold outreach for co-founder’s nonprofit

The first challenge for a small nonprofit raising money is figuring out which funders to approach. The tools that exist are often expensive and blunt, returning thousands of potential matches that a small team has no capacity to evaluate. Kindora, co-founded by Justin Steele, uses Claude to build AI-powered prospecting that evaluates funder fit the way a program officer would, filtering thousands of matches down to the few worth pursuing. Kindora’s MCP connector lets nonprofits access its prospecting tools directly within Claude.

With Claude, Kindora:

  • Attracted 328 nonprofits within months of beta launch
  • 2x in monthly signup growth from January through March 2026
  • Moved from working prototype to launched beta in weeks after adopting Claude Code, pushing 10x the code output
  • Grew out of a prospecting approach that raised $100,000 for co-founder Steele’s own nonprofit, landing eight grants through mostly cold outreach

The challenge

Small nonprofits can’t find the right funders

Steele spent a decade at a major tech company leading one of its largest philanthropy teams, overseeing nearly $700M in total giving across the Americas. He knows the funder side of the equation well: program officers have specific priorities, and as Steele described it, they only “want to talk to you if you’re in my area of interest.” Broad outreach rarely leads anywhere.

In 2024 when Steele co-founded Outdoorithm Collective, a nonprofit connecting urban families with nature experiences, he found himself on the other side of the table with $30,000 in the bank, dwindling fast, and hundreds of families waiting to go on trips. He went looking for prospecting tools and found them either prohibitively expensive or unhelpful. One platform he paid $4,000 for returned 3,000 matches with no meaningful filtering. “Structuring unstructured information is AI’s superpower,” Steele said. “How are you not using these models to make these matches?”

Kindora MCP Connector
Kindora MCP Connector

Kindora’s MCP connector lets nonprofits access its prospecting tools directly within Claude.

Read more

The solution

From personal script to product with Claude Code

Steele decided to start building his own solution. Using Claude Sonnet to write the code, he built a Python prototype that eliminated 90% of 3,000 funder matches as poor fits, narrowing the list to about 75 worth pursuing. He and Sally, his wife and the nonprofit’s co-founder, applied to every one and landed eight grants totaling $100,000 in the first year, most through cold outreach, funding the trips families were already waiting for.

The prospecting approach worked well enough that other nonprofit leaders started asking Steele to run matches for them. He realized this could be a product for the thousands of small and mid-sized nonprofits that can’t afford enterprise prospecting tools or the staff to run them.

Steele and his co-founder Karibu Nyaggah, a business school classmate of 25 years, started building Kindora in April 2025. They hired a developer to help move the prototype toward a real product. In July 2025, Steele tried Claude Code, and the pace changed.

“It just changed everything,” Steele said. “We pushed 10 times more code than before, with fewer errors.” Kindora launched its beta in August, and 50 nonprofits signed up in the first week. By the end of the beta period that fall, 200 had joined the platform.

Shipping features as fast as users can request them

Kindora runs three Claude models matched to different jobs inside the live product. Claude Sonnet 4.6 powers the AI assistant, writes funder outreach, generates deep-research briefs on prospective funders, and drives the agentic deep-search feature that autonomously scores new funder matches. Haiku 4.5 handles the behind-the-scenes batch processing where speed and cost matter: classifying user intent, scoring thousands of matches during discovery, and powering the free-tier public grant critique tool. Opus 4.6 generates newsletter content where narrative quality is the priority.

Steele’s background is in chemical engineering and philanthropy, not software development. Claude Code closed that gap. Since December, he has handled all of Kindora’s development himself through Claude Code, shipping the product’s full feature set based directly on what users ask for. One of those requests came from Briana Baker, a founder in one of Kindora’s accelerator cohorts, who wanted to teach young people how to do fundraising pitches. That evening, Steele sat down with Claude Code at 9 PM. By 1:30 AM, he had a working interactive voice tool that acts as a program officer, asks challenging questions, and then uses Claude to analyze the transcript against a nonprofit sales training curriculum.

“I couldn’t sleep because I was so excited,” Steele said. He tested it himself, practicing a pitch to a real foundation. The voice tool pushed back on his nonprofit being early-stage, asked about impact measurement, and flagged where he had waited too long to lean into storytelling. The next morning, he showed it to the accelerator cohort and it was ready to use.

Nonprofits
Nonprofits

Turn limited resources into lasting impact. Generate grant proposals, track program outcomes, and free your team to focus on serving your community.

Read more
“We pushed 10 times more code than before, with fewer errors.”
Justin Steele Co-founder, Kindora

The outcome

328 nonprofits and a growing roadmap

Kindora now has 328 nonprofits on its platform, with monthly signups roughly doubling from January through March 2026. The company has been accepted into three accelerators: AWS/Deloitte Social Entrepreneur Accelerator, Blackbaud Social Good Startup Program, and Camelback Ventures, with Camelback providing a $50,000 SAFE Note investment.

Steele has also started using the platform to expand beyond grant prospecting. In March, Kindora piloted an individual donor engagement feature with Outdoorithm Collective. The tool assessed who in the founders’ network to target, and Claude generated the campaign outreach, raising $101,000 in a single month.

For Steele, the broader significance is about who gets to build technology. He has a chemical engineering degree, but he had never built web applications before starting to code with AI tools a few years ago. Claude Code made it possible for someone with deep domain expertise in philanthropy to build a product that serves that community directly. “If you have a little bit of computational thinking mindset, you can do this,” he said.

The social impact sector, Steele argues, has the most to gain from AI but has been the slowest to engage. Kindora’s roadmap keeps expanding based on what nonprofit users ask for, and Steele sees the current moment as urgent. “There’s such a unique opportunity right now for people who understand their problem space, who understand their communities,” he said. “The people who are closest to the problem have the best solutions. This window won’t be open forever.”

“The people who are closest to the problem have the best solutions. This window won’t be open forever.”
Justin Steele Co-founder, Kindora