Case study | Claude Platform

Law&Company transforms legal services in South Korea with Claude

Industry:
Legal
Company size:
Small
Product:
Claude Platform
Location:
Asia Pacific

6,000 users

20% of South Korean practicing lawyers

60.2%

free-to-paid conversion rate

Law&Company uses Claude to power SuperLawyer, South Korea’s first AI legal assistant that helps lawyers reduce time spent on legal research and document preparation while maintaining high accuracy for sensitive legal work.

With Claude, Law&Company:

  • Attracted 6,000 users—20% of South Korean Practicing lawyers—within 180 days
  • Achieved a 60.2% free-to-paid conversion rate and a 79.1% second-month retention
  • Helped lawyers increase efficiency 1.7x, saving 25 minutes per hour of work
  • Enabled legal teams to save over 2.3 million collective work hours in the first 180 days

The legal industry faces the challenge of handling complex cases while managing routine document preparation and research. In South Korea’s legal sector, lawyers struggle to balance client meetings and court appearances with time-consuming documentation tasks. For many firms, a single case requires hours of research and document preparation, creating bottlenecks that limit their ability to serve more clients.

Law&Company recognized that AI could transform workflows while maintaining the high standards of accuracy essential in legal work. Their goal was to help legal professionals focus on high-value tasks by automating routine document work without compromising the precision required in legal services.

Why Law&Company chose Claude

After evaluating multiple AI models, Law&Company selected Claude for its superior performance in Korean legal documentation and robust technical capabilities. “Claude demonstrates exceptional capabilities in generating Korean legal documents. Its advanced knowledge and understanding of legal matters, combined with extensive training in Korean enables it to outperform other models in producing high-quality legal writing,” said Bon-hwan Kim, CEO of Law&Company.

Claude’s ability to minimize AI hallucination was crucial for handling citizens’ fundamental rights. Law&Company implemented a sophisticated Retrieval Augmented Generation (RAG) system that allows Claude to reference relevant legal data before responding. Claude’s function-calling capabilities help organize information in the needed sequence for each unique user request.

How Claude powers SuperLawyer

Law&Company built a flexible architecture for SuperLawyer that could accommodate various AI models while enabling easy updates to system prompts and experiments with diverse data implementations. While the initial architecture development required significant effort, implementing Claude within this framework proved straightforward. The team continues to fine-tune Claude’s system prompts to optimize performance according to their standards.

SuperLawyer uses Claude to streamline key aspects of legal work:

  • Legal research and precedent analysis
  • Document drafting and creation
  • Case law summarization
  • Document-based conversation
  • Regulatory compliance checking

The platform initially faced scaling challenges as user numbers surged, requiring an expansion of API usage limits. However, with support from Anthropic’s customer service team, they quickly resolved these issues to maintain service reliability.

Delivering measurable impact

The success of SuperLawyer demonstrates AI’s potential in legal services. Survey results show 92.5% of users saved time, with 46.8% saving over 30 minutes per hour of work. Additionally, 70% reported cost savings, with 30% noting a “meaningful reduction in costs.”

The impact extends far beyond simple time savings. A partner attorney with 15 years of experience said, “Tasks that used to take 3 hours to 2 days now take minutes, allowing me to devote more time to high-priority tasks.” For independent lawyers, the impact is even more dramatic. One solo practitioner explained, “SuperLawyer enables the modularization of case handling—it’s like how a single developer using Claude can be as effective as a team of 10 junior developers.”

Recent improvements, including the adoption of Claude 3.5 Sonnet, have reduced response times by over 40% while maintaining high accuracy. This upgrade allows Law&Company to better serve their rapidly growing user base.

Law&Company sees AI as key to democratizing legal services in South Korea. Building on SuperLawyer’s success, they plan to extend Claude’s capabilities across their product suite, including LawTalk, their premier legal portal with 1.3 million monthly visitors, and Big Case, their comprehensive legal information service.

Law&Company secured an exclusive supply contract with Park Young Sa, South Korea’s leading legal publishing house, to enhance their AI capabilities. This partnership will improve response quality and reliability by leveraging expert legal content. Furthermore, Law&Company is focused on rapidly advancing their service to reduce AI hallucination. Recently, They’ve implemented a citation appropriateness evaluation feature to mitigate hallucination.

“We believe that introducing generative AI technology to provide essential and valuable solutions within the actual workflows of legal professionals will naturally enhance consumer convenience,” said Kim. Through their expanding partnership with Anthropic, Law&Company aims to innovate in legal technology while maintaining their commitment to accuracy and efficiency in legal services.