Case study | Claude Enterprise

League cuts product development cycle times in half with Claude

Try Claude
Contact sales
Industry:
Healthcare
Company size:
Medium
Location:
North America
Cycle times cut in half
from idea through pull request across League's product organization
98% Claude adoption,
up from 80% when League's company-wide rollout began

League builds the consumer health experiences that health plans and providers put in front of their members. Over the past six months, the company has rebuilt itself around Claude: development cycle times are down by half, 98% adoption of AI tools, and processes from engineering to finance run on agents.

With Claude, League:

  • Cut product development cycle times in half, from idea through pull request
  • 98% adoption of Claude, up from ~80% when the company-wide rollout began in March 2026
  • Reduced vendor security risk assessments from multiple weeks to 15 minutes, with 49 of the last 53 validated as safe by Claude, and then signed off by a human.
  • Runs overnight autonomous coding sessions through Swarm, League's internal orchestration tool built on Claude Code
  • Delivered a customer implementation two months ahead of schedule
  • Automated more than 60 finance processes, built largely by the finance team itself
  • Stood up the security foundation for company-wide AI access in under a quarter

The challenge

Claude for Healthcare

Claude helps healthcare organizations move faster without sacrificing accuracy, safety, or compliance. Less administrative work, more time with the people you serve.

Read more
Claude for Healthcare
Next

Claude helps healthcare organizations move faster without sacrificing accuracy, safety, or compliance. Less administrative work, more time with the people you serve.

Next
Claude for Healthcare

Claude helps healthcare organizations move faster without sacrificing accuracy, safety, or compliance. Less administrative work, more time with the people you serve.

Finding efficiency in a regulated industry

League has spent almost 12 years building digital health experiences for organizations that answer to regulators: benefits navigation, care programs, and member apps that run on protected health information. Every new tool clears a high compliance bar before touching real work, which kept AI adoption cautious even as employees gained access to AI assistants. "We had those tools, and it was creating tiny little pockets of efficiency for people in their day-to-day," said Signy Roland, AVP of AI Transformation at League. "But it wasn't transformational by any means."

Security reviews backed up about three weeks. Customer implementations ran on traditional healthcare timelines. League saw the market was headed towards agentic member experiences and knew that traditional software approaches would no longer be viable.

The solution

for a Claude skill to complete vendor security risk assessments, down from weeks

Next

for a Claude skill to complete vendor security risk assessments, down from weeks

Next
15 minutes

for a Claude skill to complete vendor security risk assessments, down from weeks

A company-wide commitment instead of a formal evaluation

That changed in December, when a new generation of Claude models arrived. Teams already experimenting saw a step change in what agents could carry, and leadership made a call that cut against enterprise habit. The usual enterprise move is a formal head-to-head evaluation, weeks of pitting tools against each other before committing. League decided to skip it. "The pace of change is so fast that your bake-off is going to be wrong as soon as you finish the bake-off," explained Jordan Christensen, SVP, Data and AI Engineering. "We'd rather pick the direction we believe in and go deep."

New releases keep proving the point. "I went into Fable the day it came out and started using it, and I was unlocked even further," Christensen said of Claude Fable 5. "Anthropic keeps delivering and keeps opening up these new things. It was really changing the way that I was working."

League signed its Claude Enterprise agreement on a Friday and had the whole company live by Monday. The security work took longer, about a quarter. Patient data is kept in a separate environment that Claude does not have access to, and League placed strict limits on what agents could do as controls were put in place. "We're a company that's been around for almost 12 years, and it took us less than a quarter to stand up all of the security things we needed to become AI-native," Roland said.

Shipping to production in 48 hours 

The forcing function came in March: a 48-hour company event League named the Accelatron. "It was not a hackathon," said Dan Galperin, CTO and co-founder. "The brief was: go into your backlogs, take real problems, and see if you can get from the backlog to production in 48 hours." Teams shipped real fixes and features that week, and the event set the expectation: this is the new normal speed.

Two-week sprints gave way to micro-sprints: pods of three or four people scoping, building, and landing production-ready code behind a feature flag in a single sitting. "What we would have called two weeks of scope, we now practice doing in three hours," Galperin added. For larger builds, engineers turn to Swarm, League's internal orchestration tool built on the Claude Platform. A lead agent breaks the work down and spawns a team of agents to execute it in parallel, running overnight. An engineer reviews the work the next morning. To prevent review from becoming the bottleneck, a principal engineer built a Claude-based bot that triages every pull request by the scale of the change and the risk. 

"I went into Fable the day it came out and started using it, and I was unlocked even further."
Jordan Christensen
SVP, Data and AI Engineering, League
Claude Code

Anthropic's agentic coding tool. Claude Code understands your codebase, edits files, runs commands, and helps you ship faster.

Claude Code
Next

Anthropic's agentic coding tool. Claude Code understands your codebase, edits files, runs commands, and helps you ship faster.

Next
Claude Code

Anthropic's agentic coding tool. Claude Code understands your codebase, edits files, runs commands, and helps you ship faster.

The outcome

Everyone becomes a product developer

Adoption outside engineering didn't need a mandate. League's chief operating officer scheduled Claude to run tasks overnight, and when the results started appearing in Slack, the most common reply was a request for access. The finance team has since automated more than 60 of its own processes. A designer who kept spotting UI bugs mentioned never having opened a pull request; the answer was to ask Claude to open one, and designers now ship fixes directly. "The walls between the functions are coming down," Galperin explained. "Everyone is becoming a product developer."

The same shift cleared operational backlogs. A Claude skill now completes vendor security risk assessments that used to take multiple weeks in 15 minutes, with 49 of the last 53 assessments validated as safe by Claude, and then signed off by a human. The security team's response times went down from 3+ weeks to a few hours. "Nothing is intimidating anymore," said Roland, who has led the rollout without a technical background. "I actually love every aspect of my job now."

Half the cycle time and 98% AI-authored code

In the four months since the Accelatron, cycle times from idea through pull request have fallen by half, and the share of code that is AI-authored has climbed from roughly 70% to 98%, tracked on the company's engineering metrics platform. Engineers merge roughly two to three times as many pull requests per week as before the rollout.

Customers feel the speed directly. One customer implementation landed two months ahead of schedule, and when a health plan needed a more streamlined way to coordinate non-emergency medical transportation across tens of thousands of member requests, League designed and built a working demo agent in days. "Before, we would show up with a PowerPoint or a Figma prototype," Galperin noted. "Now we're showing up with the working prototype."

That capacity is changing what League considers a reasonable bet. "How ambitious can we be?" Christensen said. "Let's take the constraints off, while still maintaining the level of safety our industry requires."

"We're a company that's been around for almost 12 years, and it took us less than a quarter to stand up all of the security things we needed to become AI-native."
Signy Roland,
AVP of AI Transformation, League