Q&A | Claude Enterprise

How League went all in on Claude in a regulated industry

Industry:
Healthcare
Company size:
Medium
Location:
North America

98% Claude adoption,

up from 80% when League’s company-wide rollout began

Under a quarter

for a 12-year-old regulated healthcare company to go company-wide on Claude Enterprise

Case Study: League
Case Study: League

League cuts product development cycle times in half with Claude

Read more

League has spent almost 12 years building software for health plans and providers. They work in an industry where new tools typically wait weeks to get off the ground, yet roughly 98% of League’s code is AI-authored. We asked CEO and Co-founder Dan Galperin, SVP of Data and AI Engineering Jordan Christensen, and AVP of AI Transformation Signy Roland how they move this fast in a highly regulated industry.

Anthropic: Why did you choose Claude, and what stands out to you about its frontier capabilities?

Dan Galperin, League: What Anthropic has built covers the whole arc of the work in healthcare tech: research, brainstorming, execution, validation, design, security, and more, all in one place, end to end. And it’s connected to the dozens of other tools we already use every day using MCP. Claude also keeps shipping features before we even know we want them. Our engineers, and everyone else, spend their time on harder problems now because we trust Claude with the execution. That has taken us further and faster than we expected.

“Our engineers spend their time on harder problems now because we trust Claude with the execution. That has taken us further and faster than we expected.”
Dan Galperin CEO and Co-founder, League

Anthropic: What’s the hardest problem your engineering team has handed Claude, and what was the outcome?

Galperin: We build AI agents into the member experiences we ship, and an internal system scores how well each one performs. When one agent scores badly, though, improving it means an engineer rewriting the prompt by hand and guessing. The score tells you if something is off, but it doesn’t tell you how to fix it. Our team set out to close that loop and build something with Claude that reads the scores and rewrites the prompt itself. That is not a feature. It is a small machine-learning system: it has to turn a critique of a bad answer into an actual edit, it has to be stopped from writing a prompt that aces the test cases but fails on real work, and it spans four codebases in two languages.

First came an exploratory session with Fable running parallel agents to work out what to build. That session produced the biggest transcript anyone at League has on disk. Then came the implementation, deliberately broken into eight stacked pull requests so each layer could be reviewed on its own instead of landing as one unreviewable blob. All eight merged, roughly 48,000 lines across 271 files. The manual guesswork was gone: a failing agent now gets its prompt rewritten automatically. And in that early exploration, Claude arrived at an approach matching GEPA, a published prompt-evolution technique nobody had pointed it to, then ran the check that confirmed the two were the same.

Anthropic: One of your engineers recently shared a picture of a workflow running 50 parallel agents. What keeps that work on Claude?

Jordan Christensen, League: I use other agentic coding systems and platforms as well, and I always just keep coming back to the trust. With Claude, I know it’s going to do the thing that I need done. As I give it harder problems, it keeps handling them. That’s the whole reason you can run fifty agents at once on one problem. Our engineers do that through Swarm, our own orchestration layer built on Claude Code. Each agent takes a real piece of the build, writes the code, runs the tests, and opens a pull request. Nobody is watching them work, and nobody needs to, because none of it ships until an engineer reviews it and signs off.

The ceiling also keeps moving. Every release I’ve picked up has let me hand off something I was still doing by hand a month before that. The question we’re asking now is how ambitious we can be, while keeping the level of safety and security our industry requires.

Anthropic: Did you run an evaluation against what you were already using?

Signy Roland, League: There was no eval. After Opus 4.5 came out in December, we just realized we needed to have it, and we were willing to commit to a minimum spend, which we blew through very quickly. It was just a matter of getting it into people’s hands and making sure they were actually using it. This was the one we knew was going to make a huge difference this year.

Galperin: What was released in December was a massive step function in the ability to agentically create and solve problems. I showed up at our company conference in January and said that by mid-year I expected everyone on our team to be a manager of agents. It happened much sooner than that, around March.

Anthropic: What changed for the people who don’t write code?

Roland: For the teams that aren’t coders or engineers, they went from AI telling them how to do something to AI just doing it. Our finance team is the clearest example. They now have more than 60 automated processes for month-end, quarter-end, and payroll, work that all used to be handled manually. The earlier tools we had tried could set up the plan or tell you which formula to use in a spreadsheet. Doing the work itself was the part only Claude unlocked, and it has been a big eye-opener for everyone. I am someone with zero computer engineering background, and even I have opened a pull request.

Claude for Healthcare
Claude for Healthcare

Claude helps healthcare organizations move faster without sacrificing accuracy, safety, or compliance. Less administrative work, more time with the people you serve.

Read more
“Security is the first question on everything we do, and Anthropic clearly treats it the same way. We can set the boundaries we need.”
Dan Galperin CEO and Co-founder, League

Anthropic: How far does that go across the rest of the company?

Roland: Everyone’s roles are blurring. Infrastructure teams like compliance, legal and finance are now coding, along with our COO. We are also all designing with Claude Design. Getting ready for our all-hands used to mean setting aside hours or days just to make slides. Now the content for our weekly town hall and company conference come out of Claude Design, with our own design system and branding built in, so we are not spending hours polishing decks anymore. That’s just one example. Nothing feels intimidating now. There is a lot of work I used to procrastinate on that today I just get Claude to do a first draft.

Anthropic: How do you square all of that speed with healthcare’s regulators, and where does it go from here?

Galperin: Security is the first question on everything we do, and Anthropic clearly treats it the same way. The controls reflect that: we can tier model access, manage which connectors are available and to whom, and set the boundaries we need. Claude Security itself has been excellent. The spend and usage transparency is the best we have seen in this market. Most importantly, Anthropic already understands what it takes to operate in a regulated industry, and that shows up in how they build. What it adds up to is that our whole R&D process now runs on what we call bets: a small team takes two or three weeks to build out an ambitious idea we would previously have ruled out as taking too long, and comes back with a working prototype we can put in front of the market. The cycle is insanely fast, and our ability to experiment and execute on those bets is phenomenal.