Case study | Claude Platform

Lex streamlines the writing process with Claude

Try Claude
Contact sales
Industry:
Entertainment
Company size:
Small
Product:
Claude Platform
Location:
North America
25,000 signups
within 24 hours of launch
50% reduction
in cost vs competitive model

Read more
Next

Video caption
Next

Read more
Next

Video caption
Next

Prev
Next

Lex, an AI-powered writing platform, uses Claude to provide writers with AI-powered assistance—helping professionals, academics, and creative writers improve their content and streamline the writing process.

With Claude, Lex saw:

  • 25,000 sign ups within 24 hours of launch
  • 20-30% decrease in monthly customer churn
  • 50% decrease in cost

Improving creative writing tools

Nathan Baschez, Lex’s founder, saw a gap in the market for high-quality writing tools. He explains, "The tools that writers and editors use in their workflow aren't nearly as good as those used by programmers and designers." Baschez envisioned a platform that could rival industry-standard creative tools like Adobe Photoshop, but for writing.

The Lex team initially focused on improving the user interface for writers, addressing pain points like cumbersome track changes. However, they soon realized the potential of generative AI to enhance the writing process, offering benefits like instant feedback, idea generation, and personalized learning.

Choosing Claude for a more human touch

After experimenting with various large language models, Lex chose Claude as their primary AI model for its tone, cost, and quality of output.

Baschez described Claude's output as more natural and human-like. "Claude is like a sage editor. Its tone and personality give its answers a smarter, more human vibe. It feels less bullet point-y and less robot-generated."

“Cost was another consideration,” notes Baschez. “A 50% reduction in cost from a competitive model we had previously used was helpful to the business!”

Lex's decision to use Claude was also based on qualitative improvements in user experience. Baschez explains, "We focus on how the advice impacts users emotionally. It's like casting the right actor - Claude's 'voice' matched the brand and user experience we wanted to create."

Transforming the writing process with AI assistance

Lex leverages Claude in several key ways to enhance the writing experience:

  • AI-powered comments: Users can tag the AI in comments for specific feedback or revisions on highlighted text.
  • High-level document feedback: Claude provides comprehensive feedback, identifying weak arguments and suggesting improvements.
  • Customizable prompts: Users can create and share saved prompts for consistent feedback across teams or projects.
  • Style and brevity checks: Claude helps refine prose by suggesting ways to streamline text and adhere to style guidelines.
Lex product image

Driving impact for Lex and its users

Adopting Claude immediately boosted growth and user satisfaction for Lex. Within 24 hours of launching their AI-powered features, Lex saw an explosive 25,000 new signups. After fully implementing Claude, Lex had a 20-30% reduction in monthly churn and a 50% decrease in cost.

The impact on individual writers has been equally impressive. Nathan shares, “Lex has helped me build confidence and publish in a way I never could have or would have before. It makes writing feel less agonizing and anxiety-inducing to have real feedback to work against.”

This sentiment resonates across Lex's diverse user base, from business professionals to academics to creative writers. Users consistently report increased confidence, productivity, and willingness to tackle challenging writing projects. Baschez adds, "Before AI, very few people had access to a good editor. Now, anyone can have instant access to high-quality writing assistance."

With Claude, Lex has created a writing environment that feels like collaborating with a knowledgeable, supportive editor rather than a robotic assistant. This human-like interaction has transformed the writing process for thousands of users, helping them overcome writer’s block and produce higher-quality content.

Looking forward

As Lex evolves, Baschez and his team focus on refining the user experience, creating an interface for writers to compare versions, collaborate with AI, and navigate complex writing projects with ease.

This approach lets Lex play to its strengths while leveraging Anthropic's AI expertise. "We're focused on improving our application layer, while Anthropic is focused on developing even better models for us to use,” Baschez notes.

With Claude, Lex aims to set a new standard for digital writing tools to make the writing process more efficient and rewarding while unlocking new realms of creativity and productivity for writers across all domains.

AI can help you agonize less while writing, getting work done faster. But it can also push you to think more deeply about your content. By facilitating fluid revisions and offering diverse perspectives, Claude will ultimately help create better writing for everyone.

Nathan Baschez, Founder and CEO

Author’s note: This case study was written with help from Lex!

Next

Video caption
Next

Prev
Next