Case study | Claude Code

LG CNS modernizes 20-year-old enterprise systems with Claude

Industry:
Professional services
Company size:
Large
Product:
Claude Code
Partner:
AWS
Location:
Asia Pacific

99.1% API conversion completion

2,888 of 2,913 APIs migrated from a 20-year-old legacy system

7-month full migration

delivered at roughly 50% of the cost of a conventional rebuild

LG CNS is the IT services and digital transformation arm of LG Group, with approximately 7,000 employees and $4.2 billion in 2025 revenue. The company has built and operated mission-critical systems for financial institutions, manufacturers, and public-sector organizations for more than 35 years. Claude Code is the engine of its newest offering: LG CNS Build Factory, a turn-key software development service that modernizes decades-old enterprise systems at production scale.

With Claude, LG CNS:

  • Converted 2,888 of 2,913 APIs from a 20-year-old legacy system, a 99.1% completion rate
  • Delivered a multi-million dollar system migration in seven months, at roughly 50% of the cost of a conventional rebuild
  • Migrated 1,340 screens from a proprietary legacy frontend platform to React, with backend and frontend converted simultaneously on 24/7 parallel tracks
  • Adopted Claude Code as the standard development approach across the 200-engineer Build Center
  • Made a new category of project viable: modernizations that customers had deferred for years because of cost, risk, and specialist shortages

The challenge

The modernization projects that never get started

The migration requests landing at LG CNS follow a pattern. Customers need stored procedures over 10,000 lines long moved to a modern database, or Oracle Forms screens rebuilt in React. Many need to retire MiPlatform, proprietary UI platforms that dominated Korean enterprise IT two decades ago and have now reached end of service.

These systems are mission-critical, but the engineers who understand them are scarce and the documentation is thin. “From the customer’s perspective, modernization is clearly necessary, but cost, timeline, and quality risks make it difficult to initiate,” explained Hyosup Bae, Director and Head of Build Center at LG CNS.

One engagement made the bind concrete. A Korean construction company ran its projects on a 20-year-old project management system covering everything from winning an order through final settlement. The company needed to move onto a modern stack, with a fixed deadline and a tightly constrained budget.

Conventional delivery would have taken at least twice the available time and money, at an estimated cost of several billion Korean won. Offshore development did not change the math: dozens of developers writing in parallel against a poorly documented codebase makes consistency harder, not easier. Without a different approach, the project was not going to start.

Claude on Amazon Bedrock
Claude on Amazon Bedrock

Build innovative AI applications with safer systems from Anthropic, supported by secure infrastructure from AWS.

The solution

A software factory built around Claude Code

LG CNS tested multiple models, starting from the position that public benchmarks are useful only as a reference point. The criterion that mattered most was task completion: does the model finish what it was asked to do? The team evaluated planning capability, to-do sequencing, tool-calling behavior, and what happened when a model hit an error. Could it find an alternative path, or did it stall?

Claude stood out for understanding intent, not just instructions. “While other models were able to execute given tasks reasonably well, Claude often interpreted what was not explicitly stated and proposed outputs that were more closely aligned with the underlying objective of the problem,” Bae said. The difference was clearest in architecture design for large projects, where Claude behaved “less like a code generator and more like a consultant that could understand the problem and propose a direction for solving it.”

Access mattered as much as capability. LG CNS reaches Claude through Amazon Bedrock, which lets the team run Claude inside the AWS security configurations its enterprise customers already have in place. For clients in regulated industries such as financial services, that changed the nature of the adoption discussion. “The conversation shifts from ‘Can we trust this model?’ to ‘How can we use a technology that is already within our security boundary?’” Bae noted.

Selecting the model was only half the equation. Enterprise customers need far more than generated code: they expect security, compliance, testing, and uniform quality across thousands of APIs and screens.

To deliver that, the Build Center, LG CNS’s 200-engineer technology delivery organization, built an engineering orchestration layer around Claude Code. The harness connects legacy analysis, business logic extraction, code generation, testing, verification, and quality management.

A typical project runs in pods of five to seven people: a Solution Owner, Architect, Engineers, and DevOps. Work starts with planning, where the team presents the project objective and intent to Claude and asks it to propose an approach.

Once the direction is set, work is decomposed into small, clearly scoped tasks defined in YAML. Context is chained through the local file system, with each stage’s output stored as files and passed to the next. The team relies on Claude Opus 4.6 for core work: architecture design, legacy analysis, complex code generation, and multi-step workflow execution.

The file-mediated approach began as a workaround. Before the 1M-token context window and memory features arrived, preventing quality degradation as context accumulated was the team’s hardest engineering problem. The patterns LG CNS designed to solve it, persistent file-based memory and multi-agent coordination through file handoffs, anticipated capabilities Anthropic later shipped natively.

The team still treats decomposition and context chaining as core strategy. At enterprise scale, maintaining context taxonomy and output consistency matters more than raw context length.

The design philosophy is deliberately restrained. “Trust the model,” Bae advised. “Building an overly thick harness to prevent every possible failure constrains the model’s performance and increases token consumption.” Instead, LG CNS uses a thin, multi-layered harness, with lightweight layers for validation, context scoping, and quality checks that preserve Claude’s ability to reason while providing the stability enterprise projects require.

Claude Code

Anthropic's agentic coding tool. Claude Code understands your codebase, edits files, runs commands, and helps you ship faster.

Read more
“The ROI is not simply that we did it faster. The ROI is that we made a previously difficult-to-start project possible.”
Hyosup Bae Director and Head of Build Center, LG CNS

The outcome

Proof on a real customer system

The approach was validated on the construction PMS itself: a multi-billion-won, next-generation rebuild delivered between November 2025 and June 2026, at roughly 50% of the cost of a conventional rebuild. The system successfully went live in June 2026.

The project achieved a 99.1% API mapping completion rate, with 2,888 of 2,913 APIs converted. On the frontend, 1,340 screens moved from MiPlatform to React across a main portal and a partner portal. Backend and frontend conversion ran simultaneously through 24/7 parallel-track operations.

“The ROI is not simply that we did it faster,” Bae said. “The ROI is that we made a previously difficult-to-start project possible.”

The work itself has shifted for senior engineers. Their role now centers on setting direction: defining the tasks a large-scale project requires, decomposing them along the right boundaries, and establishing the work sequence and chaining strategy between them. “Once the strategy and direction are set correctly, the details are then refined to fit the on-site situation and the nature of each individual task,” Bae explained.

For customers, the most meaningful change is not speed. Migrations they had deferred for years are now realistic options, discussed not as open-ended risks but as executable transformation roadmaps. “The most memorable customer reaction has been the realization that this is now possible,” Bae said.

LG CNS plans to develop LG CNS Build Factory into a rigorous, verifiable modernization discipline, investing in deterministic validation through decision-making, automated quality measurement against golden datasets, and a harness that improves itself over time. As the team sees it, the two layers compound.

“The model gets more capable, the harness becomes more sophisticated, and as the two evolve together, the quality and scale of modernization outcomes we can deliver to customers will continue to improve,” Bae said.

“The model gets more capable, the harness becomes more sophisticated, and as the two evolve together, the quality and scale of modernization outcomes we can deliver to customers will continue to improve.”
Hyosup Bae Director and Head of Build Center, LG CNS