Case study | Claude Platform

Lokalise improves translation quality with Claude

Industry:
Software
Company size:
Small
Product:
Claude Platform
Location:
Europe

82.6% acceptance rate

for AI translation suggestions with Claude

80% cost savings

compared to traditional translation methods

Lokalise, a localization platform that helps global software teams deliver content in multiple languages, uses Claude to power their AI translation engine, delivering higher quality translations with less need for manual editing.

With Claude, Lokalise:

  • Achieves 82.6% AI suggestion acceptance rate with Claude 3.5 Sonnet, outperforming other frontier models
  • Delivers translations that are ready to publish without post-editing for over 80% of content
  • Provides customers with 80% cost savings compared to traditional translation methods
  • Demonstrates superior performance across key language pairs, including English to Portuguese and Japanese to English

Transforming localization with AI orchestration

Lokalise helps businesses expand globally through their intuitive localization platform that combines automation, AI orchestration, and collaboration. Founded in Europe, they have evolved from serving developers and product managers to supporting enterprises across technology, financial services, and healthcare, as well as startups entering new markets.

As companies expand globally, they need high-quality localized content delivered efficiently. Etgar Bonar, CMO at Lokalise, said, “Our journey with AI started with helping customers get translations faster and more cost-effectively, but we soon realized that quality matters just as much.” This insight led them to build an AI-driven localization process that bridges the gap between machine and human translation without compromising efficiency.

Choosing Claude for superior translation quality

After evaluating multiple AI models, Lokalise selected Claude as one of their five engines based on its exceptional performance in testing across language pairs—combinations of source and target languages such as English to Portuguese or Japanese to English. “Claude ranked number one of the models that we tested, consistently delivering the best results across all benchmark metrics,” said Bonar.

In a recent A/B test comparing Claude 3.5 Sonnet with GPT-4o, Claude achieved a higher AI suggestion acceptance rate and consistently outperformed competing models across key language pairs, particularly English to Portuguese and Japanese to English.

Beyond raw performance metrics, Lokalise found that Claude delivered more natural and context-aware outputs, leading to higher acceptance rates and less post-editing effort for translators. “When we tested Claude 3.5 Sonnet, the results were clear—it was the most accurate model we’d evaluated, particularly for handling nuanced content and maintaining proper context for several language pairs,” said Bonar.

How Claude powers Lokalise’s intelligent translation platform

Lokalise has integrated Claude 3.5 Sonnet into their AI orchestration platform. This platform compares translations from multiple large language models and selects the best one based on factors like language pair, content type, and additional context provided.

Claude’s role in this ecosystem includes:

  • Generating AI suggestions in Lokalise’s Expert Editor, which translators can accept, modify, or reject
  • Serving as the default engine for several high-impact language pairs due to its superior performance
  • Processing longer, more nuanced content segments, which is particularly valuable for product UI localization and in-app messaging

Integrating Claude into Lokalise’s existing tools was straightforward thanks to Anthropic’s clear documentation and stable API performance. “Claude integrated seamlessly with our existing model infrastructure, requiring minimal adaptation and allowing us to rapidly deploy and iterate,” noted Bonar. This smooth integration enabled Lokalise to quickly stand up an A/B test framework, evaluate results across numerous language pairs, and begin deployment without major backend rework.

Empowering global businesses with faster, higher-quality localization

Lokalise has improved translation quality and efficiency by incorporating Claude into their suite of AI models. Currently, over 80% of Lokalise AI translations do not need post-editing, meeting human translation quality standards while driving cost savings of over 80% by reducing the need for manual review.

This means faster time to market for their global content strategies for Lokalise’s customers. “Our customers can now enter new markets faster using AI translations because they trust that with proper context provided to our AI engine, they’ll see human-like quality for at least 80% of their translations,” explained Bonar.

Most importantly, Lokalise saw up to a 5% increase in translations ready to publish without post-editing for selected language pairs. This is an improvement over their baseline using other models. This performance improvement translates directly to time and cost savings for their customers.

Building the future of AI-powered localization

Lokalise envisions a future where AI transforms the localization industry, making high-quality localization accessible to all. Their next steps include leveraging retrieval augmented generation (RAG) to tailor translations to individual customers’ styles and context, further enhancing the personalization and accuracy of their AI translations.

Additionally, Lokalise plans to use Claude to evaluate translation quality through the Multidimensional Quality Metrics (MQM) framework. This will help customers decide which translations need review and which are ready for immediate publication.

As AI technology evolves, Lokalise remains committed to advancing localization technology, empowering global businesses to connect with their audiences in every language and culture. They continue to enhance their AI capabilities through their work with Anthropic, ensuring customers can deliver exceptional multilingual content with unprecedented efficiency and quality.