Case study | Claude Platform

L’Oréal advances conversational analytics with Claude

Industry:
Ecommerce
Company size:
Large
Product:
Claude Platform
Location:
Europe

44,000 monthly users

across L’Oréal’s AI platform with 2.5 million messages per month

15+ specialized agents

orchestrated by Claude for data insights

L’Oréal is the world’s largest cosmetics and beauty company, operating in over 150 countries with a portfolio of 37+ international brands across skincare, haircare, makeup, and fragrance. The company is positioning itself as a Beauty Tech leader, combining cutting-edge research and innovation with AI, data, and digital capabilities.

With Claude, L’Oréal has:

  • Achieved 99.9% accuracy on conversational analytics applications, compared to 90% with previous GenAI approaches
  • Built a multi-agent system that transforms natural language questions into data insights and visualizations
  • Enabled employees to query data directly rather than building custom dashboards for each question
  • Deployed Claude across its internal AI platform, serving 15,000 daily users and 44,000 monthly users

The problem

After years of developing and deploying traditional AI applications, L’Oréal began its generative AI journey in 2023. The company needed to democratize AI capabilities across its global workforce while maintaining security, governance, and business value. A key challenge was enabling employees to access and analyze data without requiring technical expertise or custom dashboard development for each inquiry.

L’Oréal required sophisticated reasoning capabilities for complex analytical and financial tasks involving math, coding, and SQL generation—particularly for conversational analytics where employees could ask questions in natural language and receive accurate insights. The company also sought to boost productivity by eliminating repetitive tasks and allowing employees to focus on higher-value work, while accelerating time-to-market, gaining market share, and speeding formulation research.

Claude orchestrates multiple specialized agents for complex workflows

L’Oréal selected Claude through rigorous testing across their use cases.. “Our auto evaluation capabilities, such as LLM as a judge, have proven many times the superiority of Claude models for a various number of use cases, particularly for the most complex ones,” said Thomas Menard, Head of Agentic Platform and LAB at L’Oréal.

For conversational analytics specifically, L’Oréal conducted extensive hands-on testing to validate Claude’s performance. Claude’s advanced reasoning capabilities proved essential for the company’s most demanding applications, especially in conversational analytics where accuracy and reliability are critical for building user trust.

L’Oréal deploys Claude as an intelligent orchestrator

L’Oréal uses Claude in two primary ways: within AI assistants that require high-quality reasoning capabilities, and across their software development lifecycle through tools like GitHub Copilot and Claude Code.

For conversational analytics, Claude serves as the main orchestrator of multiple specialized agents that work together to transform user questions into insights and visualizations. When an employee asks a question in natural language, Claude coordinates with semantic API agents, data retrieval systems, and specialized agents for calculations, product master data, and geography master data.

This orchestration approach allows Claude to determine which specialized agents to engage based on the user’s question, coordinate their work, and synthesize results into clear answers with supporting data visualizations. Rather than relying on a single model for all tasks, L’Oréal built specialized agents for specific functions. For calculations, Claude routes to a dedicated calculator agent. For product dimensions, Claude delegates to a product master data agent. Geography queries are handled by a geography master data agent.

The architecture helps mitigate potential accuracy issues. “Risk of hallucination has been tracked by the team and mitigated,” Menard explained. By routing specific types of queries to purpose-built agents, the system maintains high accuracy across diverse analytical tasks while Claude manages the overall workflow and synthesizes results. The system queries L’Oréal’s Beauty Tech Data Platform in natural language while managing user identity and access controls.

Testing has validated the architecture’s effectiveness. “Through our tests, it’s been proven that Claude 3.7, then 4 and now 4.5 Sonnet are by far the most capable and advanced models when it comes to drive sub-agents to fulfill the user needs,” said Menard.

The outcome

The impact on accuracy has been substantial. L’Oréal now reaches 99% accuracy scores on conversational analytics applications, compared to 90% with previous GenAI approaches. This improvement is building trust and confidence among employees to adopt these new capabilities at scale.

The shift in how employees can work with data is equally significant. Rather than building custom dashboards for each ad-hoc question, employees can now simply ask their questions in natural language. This represents a fundamental change in how L’Oréal’s workforce can access and analyze information.

L’Oréal’s internal AI platform has achieved broad adoption, with 15,000 daily unique users, 33,000 weekly unique users, and 44,000 monthly unique users generating 2.5 million messages per month across multiple models. Early testing of Claude Code with 30 to 50 developers is also showing promising results for engineering productivity.

Looking ahead, L’Oréal sees agentic AI as still in early stages within the company. “The rise of Agentic is starting to be built and we count on Anthropic models to put us at the forefront of Beauty Tech,” said Menard. The company plans to expand its agentic capabilities and deepen its partnership with Anthropic to maintain its position as a Beauty Tech leader in the competitive cosmetics industry.

The rise of Agentic is starting to be built and we count on Anthropic models to put us at the forefront of Beauty Tech
Thomas Menard Head of Agentic Platform and LAB, L’Oréal