Case study | Claude Platform

Lotte Homeshopping improves QA efficiency and partner satisfaction with Claude and Sendbird

Industry:
Ecommerce
Company size:
Large
Product:
Claude Platform
Location:
Asia Pacific

53 questions

processed daily through Moni

30-40%

reduction in partner inquiries to QA staff

Lotte Homeshopping uses Claude to power Moni, their AI assistant that streamlines quality assurance processes and provides 24/7 support to partners, reducing response times and improving satisfaction across their retail network.

With Claude, Lotte Homeshopping:

  • Processes an average of 53 partner questions daily through Moni
  • Reduced partner inquiries to QA staff by 30-40%
  • Successfully expanded from fashion to multiple product categories

Meeting the challenges of complex QA processes

As one of Korea’s top home shopping operators, Lotte Homeshopping specializes in quickly sourcing trendy merchandise and delivering it to customers. However, they faced significant delays in their product launch process due to communication bottlenecks between QA teams and product partners. Before any product could go live, partners needed to verify test reports, documentation, and regulatory compliance markings, creating a time-consuming back-and-forth through multiple channels.

“The communication between our QA team and partners was delaying our launch timeline,” explained Oh Ju-young from Lotte Homeshopping. “We conducted tests and POCs with several chatbot providers and were quite disappointed. Sendbird’s accuracy and flexibility, paired with Claude, solved the problems others couldn’t.”

Why Lotte Homeshopping chose Claude through Sendbird

After evaluating numerous solutions over several months, including testing various platforms and AI providers, Lotte Homeshopping selected a combined solution: Claude, Anthropic’s powerful AI model, deployed through Sendbird, a messaging platform that provides the necessary infrastructure and security. This integration allows Claude’s intelligence to power their conversational experiences while Sendbird handles the messaging infrastructure, security, and delivery mechanisms. The combination offered three key strengths:

  • Superior accuracy and judgment: QA work demands a high level of judgment and accuracy when reviewing documentation and product specifications. Claude consistently demonstrated the precision Lotte Homeshopping required for their detailed quality assessment processes.
  • Comprehensive access management: The solution effectively handled partner access controls while ensuring complete data validation for each product, a critical requirement for their security framework.
  • Future-proof scalability: The platform provided clear pathways to support expanding AI services as Lotte Homeshopping grew its implementation across departments.

“Unlike other AI services, Sendbird comes with built-in features like two-factor authentication and message filtering by default, allowing us to seamlessly implement the service while meeting the high-security standards required by a large enterprise like ours,” said Oh Ju-young.

How Claude powers Moni for partner support

In October 2024, Lotte Homeshopping launched its AI assistant Moni, which initially focused on fashion partners before expanding to other product categories. The system leverages Claude to:

  • Automatically analyze and interpret guidance documents and test reports
  • Deliver consistent QA guidelines and responses across all partner interactions
  • Handle routine inquiries that previously required human specialists
  • Provide 24/7 support, eliminating delays in partner communications

Transforming partner experiences and operational efficiency

The implementation of Claude through Moni has improved Lotte Homeshopping’s operations and partner relationships. A comprehensive survey of fashion partners revealed reduced product launch timelines and increased partner satisfaction.

“Claude gives us the accuracy and judgment our QA demands, and Sendbird makes it easy to integrate and deploy as an enterprise-ready AI application. Together, they’re an ideal solution,” shared Oh Ju-young.

This automation has freed the QA team to focus on complex cases while ensuring partners receive accurate, consistent information without delays.

Building on this success, Lotte Homeshopping has expanded Moni to additional product categories, including home appliances and discretionary items, as of January 2025. The company is also integrating automated verification systems for regulatory requirements like KC certification (Korea’s product safety standard).

Building the future of AI-enhanced retail operations

Lotte Homeshopping is moving beyond traditional retail automation with an expansive vision for AI integration. While Moni currently handles partner inquiries and test validation, the company is creating a future where AI drives complete quality processes from beginning to end.

“We’re transforming AI from a support tool to the primary engine of our quality systems,” explained Oh Ju-young. “What begins in QA will soon enhance everything from broadcast production to customer service.”

This bold expansion leverages Claude’s intelligence and Sendbird’s infrastructure to reimagine retail operations across the enterprise. Oh Ju-young concluded, “We’re just beginning to explore the possibilities. The combination of Claude and Sendbird is opening doors we hadn’t even considered before.”