Case study | Claude Platform

Lovable helps anyone create software 20x faster with Claude

Industry:
Software
Company size:
Startup
Product:
Claude Platform
Location:
EMEA

$200M ARR

in a year after launch

50M+ projects built

on the platform, 200,000+ per day

Lovable turns a plain-language description of an app into production-grade software. Users shape it through a back-and-forth conversation, refining until it matches what they had in mind. Since its launch in November 2024, people have built more than 50 million projects on Lovable.

With Claude, Lovable:

  • Reached $200 million in annualized recurring revenue 12 months after launch, now at $400m ARR
  • Powers more than 50 million projects built on the platform, over 200,000 per day
  • Serves non-technical founders, teams of all sizes, and large enterprises including Microsoft, Uber, HubSpot, and Zendesk

The challenge

“Claude has a strong combination of great coding abilities and conversational abilities.” —Anton Osika, Lovable CEO and co-founder

A capable model for building software

Before Lovable, Anton Osika, Lovable’s CEO and co-founder, says he kept having the same conversation. “There’s been so many people coming to me saying, ‘I’d love to build something. I have a great idea that I want to turn into reality, but I can’t code,’” he said.

In early 2023, he built a weekend side project to help developers move faster with AI and posted it to GitHub as an open-source experiment. It went viral, but the people showing up to use it weren’t the developers he had built it for. A few days later, he woke up certain. “I realized the world is not going into a future where just us engineers look at code to build software,” he said. “It’s going to be a completely new type of interface.” That morning and his co-founder Fabian Hedin mapped out what would soon become Lovable.

Anton says he pictured far more people building software and running whole businesses on it: founders, teams driving change inside companies and government, and domain experts who knew exactly what their work needed. The team needed a capable model at the core of its product.

Problem Solvers landing page

The most driven founders are problem solvers. Watch their unscripted conversations with the Anthropic engineers.

Read more

The solution

“Something that I think is very, very rare in AI is a trusted brand that people love and keep coming back to. To have that trusted brand, that’s not something that you magically achieve.” —Anton Osika, Lovable CEO and co-founder

A thought partner, not a code generator

Anton is precise about what Lovable is. “We’re not in the business of code generation,” he says. “We’re in the business of unlocking new economies and empowering every human out there who wants to create something. We take something that’s super complex, and we try to make it seem very, very simple.”

That planning capability is core to the experience. Lovable’s first version took instructions and carried them out. Then came chat-based planning, where people work through what to build and how to structure it before any code is written. As that layer matured, the product began to feel like a partner. “We start seeing Lovable more as a co-founder than an AI software engineer,” Osika said. It decides how to act on the user’s behalf, sometimes working quickly and sometimes taking longer, then telling the user it’s done and asking what to change.

Alexandre Pesant, who leads product at Lovable, has watched that capability deepen with each model. “We’ve followed each model update because each model is better than the previous one,” he said. “Claude has a strong combination of great coding abilities and conversational abilities.”

Under the surface, Lovable runs on an agentic architecture. “We have a harness around a main agent that can use subagents to orchestrate tasks effectively, with the right models at each step,” said Pesant. The main agent reasons about a build and hands smaller pieces of work to subagents, matching each task to the model best suited to it.

Specific Claude releases marked turning points in what users could build. “Claude Sonnet 3.5 was the first model that made agents work,” said Pesant. “Claude Opus 4.5 was the next big step change in reliability on long-horizon tasks, unlocking a new class of projects.”

Every new Claude release goes through the same evaluation Lovable has run from the start, measuring how often the system hits a wall and produces an app that’s broken or isn’t what the user asked for. That gate matters because Lovable’s users often can’t read the code themselves, so they’re trusting the output to work. For Osika, earning that trust is the harder, more durable goal. “Something that I think is very, very rare in AI is a trusted brand that people love and keep coming back to,” he said. “To have that trusted brand, that’s not something that you magically achieve.”

Choosing the right Claude model
Choosing the right Claude model

Learn when to use Haiku, Sonnet, or Opus to get better results and stay inside your rate limit. A practical guide to picking the right Claude model.

“We’re in the business of unlocking new economies and empowering every human out there who wants to create something.”
Anton OsikaCEO and co-founder, Lovable

The outcome

“Claude Opus 4.5 was the next big step change in reliability on long-horizon tasks, unlocking a new class of projects.” —Alexandre Pesant, Lovable product lead

From idea to $200 million in a year

Within a year of launch, Lovable reached $200 million in annualized recurring revenue. More than 50 million projects have been built on the platform, over 200,000 a day, and the apps people build there draw more than 600 million visits a month.

What those numbers represent matters to Osika as much as their size. “Fundamentally, I think software should be about human emotions and the way to create products that really delight,” he said, which is where the company’s name comes from.

That belief shows in what people build. The people closest to a problem can now create the software to solve it. Alan, a non-technical founder, set out to fix healthcare staffing and built an AI-powered staffing platform on Lovable in five months that was generating a million dollars in revenue. A team in Portugal stood up a coordination platform to respond quickly to multiple weather emergencies. Doctors Without Borders staff working in the Amazon jungle run scheduling and inventory on software they built and adjust themselves as they use it. Large enterprises build on Lovable too, among them Uber, HubSpot, and Zendesk.

Osika expects that to widen as the friction keeps falling. “There is fundamentally more human agency that’s unlocked when frictions for starting a company and building your product start disappearing,” he said. “We’re entering an era where there are more societal problems that are getting solved. We’re seeing that live with millions of people building on top of our platform.”

“Claude Opus 4.5 was the next big step change in reliability on long-horizon tasks, unlocking a new class of projects.”
Alexandre PesantProduct lead, Lovable

Enterprise

Security, compliance and admin controls for your whole team.

US$20 + tax

Per seat / month, billed annually.
Usage is billed as you go at API rates, based on what your team uses. Annual commitment required. Minimum 20 seats.

Need help with your rollout? Contact sales

Usage limits (opens in new tab) apply. Prices shown don’t include applicable tax. Price and plans are subject to change at Anthropic's discretion.