Case study | Claude Platform

Lyft reduces customer support time by 87% with Claude

Industry:
Transportation
Company size:
Large
Product:
Claude Platform
Location:
North America

87% faster resolution

Customer support time reduced by over 87%

30% more accurate

Decision-making accuracy improved by over 30%

Customer support
Customer support

Build AI support agents with a more human touch and transform your customer experience.

Read more
Introducing Agent Skills

Claude can now use Skills—folders with instructions, scripts, and resources—to become a specialist at specific tasks when you need it.

Read more

Lyft, a global mobility platform across six continents and thousands of cities, handles customer support interactions that range from simple fare questions to complex issues. The company’s support team is one of the only teams at Lyft that directly interface with customers, a critically important task to the company’s mission of serving and connecting riders and drivers.

With Claude, Lyft:

  • Enabled agents to focus on complex issues requiring human care and empathy
  • Built an AI assistant that maintains Lyft’s brand personality while resolving issues in seconds
  • Reduced customer support resolution time by over 87%
  • Improved decision-making accuracy by over 30%
“Claude’s personality is really what stuck out to me,” said Elyse Hovanesian, Product Lead for AI in Support. “It felt organic.”

The challenge

In 2023, Lyft faced a critical inflection point. Customer contacts to support were at an all-time high, expectations were rising, and the support experience wasn’t keeping pace.

“We were in a really tough spot,” said Elyse Hovanesian, Product Lead for AI in Support at Lyft. “Our customers were frustrated. We were pouring a lot of time and energy into creating new products, but they weren’t moving the needle.”

The problems compounded on both sides of the interaction. Riders and drivers waited 30 to 40 minutes to connect with an agent. When they finally got through, agents in some instances were juggling three or four customers simultaneously, buried in volume and unable to give any single person their full attention. The experience also felt robotic—customers navigated rigid workflows and received copy-pasted responses that didn’t address their actual situations.

Lyft was beginning to see signs of agent burnout, and were so buried in volume that they couldn’t put a face and name to those interactions. They didn’t have time to actually understand the issue because they were trying to respond and close chats quickly. What got lost was the connection they really wanted to build.

Lyft needed to find a path that would let them both grow the business and improve customer experience.

Choosing Claude through comprehensive testing

The team ran comprehensive tests across multiple models, evaluating both quantitative performance, and qualitative factors that mattered for customer experience.

“We tested accuracy of the response and the ability of the AI models to have the tone and persona that represented our brand,” Hovanesian said. “In both of those cases, we found that Claude models were best for Lyft’s needs.”

The personality dimension proved decisive. Lyft needed an AI that felt like Lyft: confident and capable, but warm and genuine. The team was determined to avoid creating what Hovanesian called “a dreadful chatbot that no one wants to interact with.”

The team started with drivers, whose needs are complex and varied. Driver onboarding involves region-specific requirements layered on top of platform-wide policies—exactly the kind of nuanced, educational task where Claude excelled. From there, Lyft expanded to rider support, moving beyond simple Q&A to handling charge disputes, ride experiences, and other issues that previously required human investigation.

“Claude’s personality is really what stuck out to me,” said Hovanesian. “It felt organic. Our customers were conversing more and opening up about the issues they were having, which then enabled us to solve them better.”

Lyft reinvested its savings in programs like Lyft Silver that give older riders dedicated one-on-one support.

The outcome

Claude now powers Lyft’s AI assistant, handling customer support interactions for both riders and drivers. The assistant greets customers by name, investigates their specific situation, and resolves issues in seconds rather than minutes. When cases require human judgment—safety concerns, complex disputes, or situations needing empathy—the system routes customers to human agents who are able to understand issues even faster with AI-generated summaries of the conversation.

The results transformed how Lyft thinks about customer support. Resolution times dropped by over 87%. What once required a 5-to-10-minute wait followed by extended back-and-forth now happens in seconds. The company has saved millions of dollars—funds they reinvested in their support agents.

“Through using Claude, we’ve saved millions, which we have reinvested in upskilling our customer support agents,” said Hovanesian. “We’ve empowered our agents to focus on those more complex issues that really require human care.”

That shows up in programs like Lyft Silver, a service for older riders that pairs a simplified app experience with dedicated human support. Before Claude, the resources for such a program would have been consumed by routine tickets. Now, trained agents can provide high-touch onboarding and a direct phone line, the kind of service this customer segment needs but that wouldn’t have been possible at the previous volume.

The shift also changed what it means to be a support agent at Lyft. Agents now handle one customer at a time instead of juggling multiple chats. They have room to understand the full context of an issue, think critically about solutions, and anticipate what else a customer might need.

Support agents now say they can see a real career path at Lyft, signaling a meaningful shift away from burnout that often characterizes support teams.

Looking ahead, Lyft sees Claude handling increasingly complex issues to give their customers time back, while human agents will stay focused on issues requiring human empathy and understanding. The goal is a support experience that feels personal whether interacting with AI or a human. That means responding fast when speed matters, and deeply attentive when connection matters.

“Using Claude has completely changed my perspective for what we can create in support at Lyft,” said Hovanesian. “There is so much more that we can do to create a better experience for our customers.”

“We’ve empowered our agents to focus on those more complex issues that really require human care.”
Elyse Hovanesian Product Lead for AI in Support, Lyft