Case study | Claude Platform

MagicSchool transforms K-12 education for 7 million educators and their students with Claude

Try Claude
Contact sales
Industry:
Education
Beneficial Deployments
Company size:
Small
Product:
Claude Platform
Location:
North America
7 million
educators actively using platform
13,000+
schools and districts

Read more
Next

Video caption
Next

Read more
Next

Video caption
Next

Prev
Next

MagicSchool, an AI copilot for educators and students, transforms education with Claude by streamlining lesson planning, providing personalized student feedback, and creating engaging content for students.

With Claude, MagicSchool supports:

  • 7 million educators actively using the platform
  • Over 100 million AI-powered engagements
  • 13,000+ schools and districts
  • Millions of students reached through teacher-guided AI interactions

Tackling teacher burnout with AI assistance

MagicSchool uses AI to help teachers save time on administrative tasks and prep work so they can focus on student interaction. "Educators experience burnout at higher rates than any other profession," says Adeel Khan, a career teacher and founder of MagicSchool. This burnout not only affects teachers, but also the quality of education students receive.

With simple prompting from teachers, MagicSchool’s platform can generate over a dozen artifacts – from curriculum plans and quizzes to behavior support plans and report card comments.

MagicSchool also helps teachers build responsible AI experiences for students. Instead of using AI to do their thinking for them, students turn to MagicSchool to get early feedback on their assignments or generate images and thought partnership that add depth to their work. These guardrails help kids build AI habits grounded in integrity under the guidance of their teachers.

Choosing Claude for security, accuracy, and educational alignment

MagicSchool transitioned many of its tools from OpenAI to Claude due to its alignment with their core values around responsible AI use in education. Anthropic’s “minimal risk” rating from Common Sense Media—in contrast to OpenAI’s “moderate risk” rating—was particularly compelling.

“When Anthropic came on the scene, the responsibility narrative and commitment to constitutional AI got us really excited,” Khan recalls. “Especially because our core audience places enormous value on privacy, safety, and responsible AI use.” For example, their Individual Education Plan (IEP) generator drafts comprehensive plans based on teacher observations while protecting student privacy. "If you accidentally include the student's name, the AI removes it in the background," explains Khan.

MagicSchool also saw the difference Claude could make for their business. In A/B testing, they found Claude consistently produced more challenging and creative worksheets, along with more reliable answer keys. According to Khan, "Claude stood out for its accuracy, speed, and ability to understand complex educational concepts.”

How Claude powers personalized learning experiences

With Claude, MagicSchool is transforming how teachers work, allowing them to reclaim nights and weekends that had previously been consumed by background tasks. For instance, MagicSchool's spiral review tool uses Claude to generate pedagogically sound and intellectually stimulating math problems. "Claude is almost always accurate for K-12 math, and creates the types of problems teachers actually want to use with students,” said Khan.

For students, the platform’s writing feedback tool exemplifies responsible AI-assisted learning. Teachers can customize assessment criteria for each assignment. Students then upload their drafts and receive instant, constructive feedback aligned with teacher expectations. "The student gets a low-stakes opportunity to improve their essay before turning it in," Khan explains. "The teacher gets higher quality essays to grade." Students can also engage with the AI about the feedback, deepening their understanding.

MagicSchool's commitment to "human-in-the-loop" AI assistance is reflected in these tools. By handling administrative tasks, MagicSchool's Claude-powered platform frees educators to focus on meaningful student interactions.

AI will never replace a teacher. It's the teacher's expertise that makes a difference, and AI is the assistant.

— Adeel Khan, founder of Magic School

Measurable impact on education and business growth

MagicSchool's impact on education is both immediate and far-reaching. Khan says, "We're the fastest growing technology platform for schools ever," with over 7 million educators and millions of students actively using the platform. Their reach extends to every school and district in America, and many more worldwide.

The platform's ability to save teachers time has improved student outcomes. Aurora Public Schools in Colorado reported significant advancements in state performance ratings, with schools showing the greatest improvements having high concentrations of MagicSchool users. As Khan explains, "When teachers get their time back, we trust teachers to repurpose it effectively." Whether it's calling a family about a struggling student or providing extra emotional support, teachers use their reclaimed time to enhance student experiences.

Another large district partner in South Carolina declared MagicSchool "the single most powerful tool that’s ever been launched in our district." This enthusiasm is reflected in the platform's usage statistics—over 100 million AI-powered engagements to date. Khan notes that outside of coding assistant tools, MagicSchool may be "the most used domain-specific AI tool in the world," indicating that "when you think about professions that have embraced AI, it probably goes: programmers, engineers, and then educators – which is remarkable and largely unreported."

MagicSchool's impact on special education has also been profound. At a conference, one teacher approached Khan, sharing that when her colleague quit, leaving her with numerous IEPs to complete in two weeks, MagicSchool's IEP generator prevented her from quitting too. Khan notes, "While sad for the students to have one teacher, and the burden falling on an educator at that moment, is not an uncommon story in public schools. When we provide teachers this kind of support, it is life-changing for that teacher, but also for their students."

The platform's commitment to privacy and responsible AI use has earned them unprecedented recognition in education technology. Their 93% privacy rating from Common Sense Media significantly outperforms other AI platforms. Khan emphasized, "We take this very, very seriously."

A bright future for AI-enhanced education

MagicSchool envisions a future where AI increases efficiency and fundamentally transforms the educational experience. Khan believes AI can help solve the "intractable problem" of teacher burnout while also empowering students to pursue their passions in unprecedented ways.

Khan believes we're on the verge of a creative revolution in education. He envisions a shift from traditional standardized experiences to more meaningful project-based learning: "What if we asked students to do things that were more tangible and relatable so they build a portfolio of real-world achievements in school?" His team is building for a future where students can use AI to explore complex topics, create ambitious projects, and even produce professional-quality work while still in school.

With Anthropic, MagicSchool is pushing the boundaries of what's possible in education. Their goal is to create a more authentic, efficient, and personalized learning environment that benefits both educators and students. As Khan says, "School can be so much more inspiring when kids have access to these tools."

Next

Video caption
Next

Prev
Next