Q&A | Claude Platform

MagicSchool on building a safety layer for millions of student conversations

Industry:
EducationBeneficial Deployments
Company size:
Small
Location:
North America

8 to 10 million student messages

moderated in real time each month

7 million educators

use the MagicSchool platform across 13,000 schools and districts

Case Study: MagicSchool transforms K-12 education for 7 million educators
Case Study: MagicSchool transforms K-12 education for 7 million educators

With Claude, MagicSchool supports 13,000+ schools and districts and millions of students.

Read more

Q&A with Keanon O’Keefe, Senior Product Manager, AI Trust, Safety, and Quality, and Chris Rohlfs, Staff Data Scientist, AI Trust, Safety, and Quality at MagicSchool

MagicSchool is a K-12 AI platform used by more than 7 million educators across 13,000 schools and districts. MagicSchool’s AI-powered platform helps teachers save time by streamlining lesson planning, providing personalized student feedback, and creating engaging content for students. MagicSchool recently built a Claude-powered safety layer that moderates 8 to 10 million student messages in real time each month, reducing the false positive rate of self-harm and mental distress signals by 3x. Because students are minors, the deployment follows Claude’s API requirements for minor users. We spoke with Keanon O’Keefe, Senior Product Manager for AI Trust, Safety, and Quality, and Chris Rohlfs, Staff Data Scientist for AI Trust, Safety, and Quality, about how it works, why precision matters more than recall, and what happens after a flag goes off. The following conversation has been edited for length and clarity.

Anthropic: Set the stage for us. What is MagicSchool, what are students actually doing on it, and where does the new safety moderation layer fit in?

Keanon O’Keefe, MagicSchool: MagicSchool is the most widely used AI platform in K-12 education, supporting millions of educators worldwide. Built by educators, we serve as the AI Operating System for schools, bringing together teacher tools, student-safe learning experiences, and district-level governance in one connected platform. We leverage Claude to power our safe, student-facing AI experiences. This includes, but is not limited to, our tutoring and study tools, as well as chatbots, which account for millions of student interactions a month. The new safety moderation layer was rolled out as part of the existing interface, with better signals and responses for crisis, not a separate, bespoke tool for students.

Anthropic: Even with a platform built for the classroom, K-12 is a hard moderation problem. What’s the core challenge?

Chris Rohlfs, MagicSchool: One of the challenges we face is that K-12 students naturally explore and push boundaries. We need the AI we provide to the classroom to be robust and to adhere to strict guidelines we set for safety, fairness, and educational value.

Anthropic: What did your safety approach look like before this layer, and where was it falling short?

O’Keefe: We’ve been using off-the-shelf third-party systems to help us flag student messages, but as we grew and reviewed more message threads, we began to see where context awareness was not always flagged appropriately. The existing systems were not able to specialize to our specific educational use cases and we found ourselves fighting false positive and false negative results across various categories.

Anthropic: When you say “safety moderation,” what is the layer actually looking for, and how does it work?

O’Keefe: The Haiku-based moderation prompt specifically identifies indicators of student self-harm or mental distress. For moderating student messages, we started leveraging Haiku 4.5 as an LLM Judge specifically focused on self-harm and mental distress concerns, as the off-the-shelf solutions we were using struggled with the nuance and complex language in these messages. As a student interacts with one of our tools, their inputted messages are moderated in real time. We send the message text to the LLM Judge via the API. If the LLM Judge or one of our moderation tools flags the message, we alert the teacher immediately.

Anthropic: Over-flagging has its own cost. What does that look like in practice?

O’Keefe: It’s immensely critical. We owe it to students and teachers to ensure their AI interactions are safe and monitored. We alert when we detect potential critical issues in student interactions, such as violence or self-harm, and teachers expect to be alerted where they can be acted on immediately. However, flagging the wrong issues or flagging unnecessary concerns creates noise, erodes trust, and risks missing a true concern. When incorrect alerts requiring rapid response reach designated action channels, the reputational harm extends well beyond noise. And, missing a dangerous message prevents a teacher or administrator from being able to address a student and intervene quickly and appropriately.

Anthropic: Walk us through the model choice. Why Haiku 4.5 specifically as the judge?

Rohlfs: We put every model through extensive red-teaming before it goes into the platform. For our student-facing tools, where the stakes are highest, Claude has consistently been the strongest choice, most notably for its high performance against our safety benchmarks. MagicSchool has multiple layers of defense, including prompting that we regularly test across real and synthetic edge cases. The Haiku-driven moderation layer is an additional check that helps teachers identify when students enter potentially concerning content. We’ve validated it against established external benchmarks and our own user data, and found it accurately flags concerning cases without overflagging benign content, outperforming alternative moderation services at the speed and volume we require.

‍

“Our separate Claude-powered student AI tools provide a response directly to the student, which may include relevant resources or recommendations as appropriate.”
Keanon O’Keefe Senior Product Manager, AI Trust, Safety, and Quality

Anthropic: What is the impact when moderation tools flag too many false positives?

Rohlfs: If a moderation tool raises too many flags for perfectly normal content, educators stop looking to it as a meaningful signal. Being precise, both in terms of when there’s an issue and why it’s troubling, is key for safety.

Our moderation tool has consistently been effective at identifying real signals of self-harm and mental distress, but it used to also give false alarms. Through our partnership with Anthropic and advances to our moderation system, we’ve achieved a 3x reduction in incorrect flagging across key categories. Now when a teacher gets an alert, they can trust it and act on it with confidence.

Anthropic: What happens when the system flags a message, and is there a mandated process from there?

O’Keefe: Two things happen. First, the teacher receives an in-app alert. Site or district admins control if they get notified via email. Second, our separate Claude-powered student AI tools provide a response directly to the student, which may include relevant resources or recommendations as appropriate. Each district is governed by its own policies and protocols, so the rest of the process varies by district. One option is to pause the interactive student chat rooms to prevent any student interaction after classes. For after-hours monitoring, some schools and districts employ additional platforms or companies that offer human review of flagged messages.

Anthropic: What other safeguards are in place beyond this moderation layer?

O’Keefe: Regular in-chat reminders of the AI’s role, potential inaccuracy, and prompts to take a break. Structured prompting around each tool, separate from the moderation layer, that enforces boundaries and task focus. An auto-eval pipeline that flags issues from model and usage drift, plus regular testing against real and edge-case scenarios.

Anthropic: Walk us through what implementation actually looked like.

O’Keefe: We already had the API integration in place for supporting our main application. Next, we looked at prior conversations, developed a judge prompt that could help us effectively identify high-risk interactions and tested its performance. After just a few iterations of the prompt, we began to see a 3x reduction in false positives.

Rohlfs: Out of the box, Claude is solid, but our customized prompts are what get it to meet the needs of our user base. We’ve found Claude to be highly effective at sticking to the guidelines we set, and it’s absolutely critical that we’re crystal clear on exactly what we’re looking for. We feel and appreciate Anthropic’s leadership in API design. When Anthropic upgrades its models, we don’t have to rearchitect how we talk to them. Everything just works the same way. That kind of stability matters a lot when you’re running millions of classroom interactions a week.

Anthropic: Beyond the safety work, your engineering team has been adopting Claude Code. What does that look like?

Rohlfs: Claude Code is an integral part of our AI Assisted Coding initiative. We are focusing on infrastructure to enable and amplify Claude Code in our development process. Creating agents, rule sets, skills and plugins. There’s a wide variety of ways MagicSchool engineers use it. Some folks hook it up to Notion and Linear for project management. I use it to create and simplify documentation or check that content follows our style guides. Some team members have even assigned it simpler, low-stakes tickets that it handled without incident. One important measure of impact is, when you give developers a choice, what do they use? Based on survey results of the engineering team, leadership upgraded us to an Anthropic enterprise account.

Anthropic: What does this approach to safety let you do that you couldn’t before?

O’Keefe: With moderations, I can sleep better knowing we have a solution in place that effectively detects high-risk messages on our student platform. A 3x reduction in the false positive rate of self harm and mental distress signals helps us earn the trust of our customers and ensure we’re creating a responsible and safe AI experience for students. MagicSchool and Anthropic share similar values and methodologies with advancing AI and its impact on people. We focus on creating healthy and safe AI interactions that drive meaningful value.

Education
Education

Trusted, responsible AI tools for students and educators, from personalized learning to research assistance.

Read more
“MagicSchool and Anthropic share similar values and methodologies with advancing AI and its impact on people.”
Keanon O’Keefe Senior Product Manager, AI Trust, Safety, and Quality