Case Study

Magnific moves creative production from tools to agents with Claude

Industry:
Software
Company size:
Small
Product:
Claude Platform
Location:
Europe

2.5x more

creative tasks completed end to end

+22.6 points

in blind human evaluations of the enterprise agent

A 15-second launch video starts as a brief, then becomes a storyboard, images, video clips and a soundtrack, each from a different kind of generative model. Magnific, the AI creative platform that relaunched from Freepik in April 2026, pairs those models with professional collaborative workflows and a library of more than 250 million assets, serving over a million paying subscribers. Its Magnific Agent, built on Claude, now takes enterprise teams from that brief to finished assets in one conversation.

With Claude, Magnific:

  • Raised the share of creative tasks its agent finishes fully end to end from 18% to 45%
  • Lifted the agent’s blind human-evaluation score from 66.3 to 88.9, ahead of other creative agents at 76.7
  • Raised the share of tasks where users got what they wanted from 68% to 82%
  • Puts new Claude models in front of every product team in days, through Magnific’s own AI gateway

The challenge

Agents that stalled halfway through the brief

Magnific, based in Málaga, Spain, began with standalone generative tools, then grew into a platform that integrates image, video, audio and 3D models from many providers, wraps them in collaborative workflows and puts custom agents on top. Its users’ expectations moved faster than the models orchestrating its tools did. Professionals now describe an outcome and expect the system to plan the steps, pick the models and see the job through.

Those models broke down in predictable ways. “Earlier orchestration models were fine for single-step prompt rewriting but struggled with long, multi-step creative tasks,” said Francisco Castro, VP of Engineering at Magnific. “They lost track of the brief across turns, called the wrong tool, or stopped before the job was done.”

Each failure landed on a paying customer. In Magnific’s evaluations, the previous setup finished only 18% of multi-step tasks fully end to end, so studios lost time and credits and fell back on chaining tools by hand. Hand-written guardrails and retries made every addition to the agent more expensive without fixing the failure. Until that gap closed, Magnific couldn’t confidently offer end-to-end agentic work to enterprise customers.

The solution

A reasoning model chosen in blind evaluations

Magnific, multi-model by design, tested frontier and open models side by side for the center of its agent. Human evaluators score a fixed set of creative tasks blind, comparing Magnific’s agent on different models with other creative agents on the market.

The agent needed a model that could reason and call tools reliably across a long session while respecting the brand constraints enterprise customers set for every asset. “The latest shift is from tools to agents,” Castro noted. “That needs a strong reasoning and tool-use model at the centre, and that’s where Claude came in.” Where earlier orchestrators slipped on those constraints, “newer Claude models changed that with reliable tool use over long sessions and much stronger instruction following,” Castro added.

The blind evaluations bore that out. In the first round, the Claude-powered agent scored 88.9 out of 100, up from 66.3 for Magnific’s previous setup and ahead of other market agents at 76.7. A stricter panel in the latest round still put it ahead, at 83.7 against 81.9 and 77.1. Claude Opus led on complex creative tasks, and in production it called tools more reliably and held closer to briefs, so in July 2026 Magnific made it the default for enterprise users of its main agents. Claude Opus 5.5 and Sonnet 5.5 now power the agent and Spaces, Magnific’s node-based creative canvas.

Zero data retention and the option to run Claude through Magnific’s existing Google Cloud agreement on Vertex AI cleared Legal, the data protection officer and Finance.

A creative agent that finishes the job

Say a user asks for a launch video for their brand. The agent, with Claude doing the reasoning, plans the steps, chooses the right generation models, calls Magnific’s image, video, audio and upscaling tools, reviews the results and iterates. Approval and cost cards appear before any credits are spent, and spending limits and hard-stop guards keep long runs inside budget.

Because every Magnific team calls models through an internal AI gateway, making Opus the default was a configuration change. “Claude sits behind our existing AI gateway, so a new integration takes days, not weeks,” Castro explained.

Magnific also exposed its tools as an MCP server, so anyone working in Claude can create Magnific assets without opening the app. Asked in one test to build a 3D scene with no text primitives available, “Opus decided on its own to generate ten textured 3D models and upload them through the MCP to compose the scene,” Castro noted.

“The latest shift is from tools to agents. That needs a strong reasoning and tool-use model at the centre, and that’s where Claude came in.”
Francisco Castro VP of Engineering, Magnific

The outcome

An agent that sees the brief through

In the first evaluation round after the switch, the share of multi-step tasks completed fully end to end rose from 18% to 45%, the average share of steps completed rose from 77% to 91%, and the share of tasks where the user got what they wanted rose from 68% to 82%. More briefs now come back as finished work, without manual rescue.

Creators are connecting the Magnific MCP on their own, some producing complete videos without leaving Claude, and the gateway keeps every team on the latest Claude models. “Enabling a new Claude model for every team is now an infrastructure-as-code change,” Castro said.

Next, the brief comes with a budget. Magnific is working with Stripe to add agentic payments to its MCP server through the Machine Payments Protocol, an open standard Stripe co-authored so agents can pay for services themselves. Given “a launch campaign for the new collection, no more than $50,” Claude would price each step, generate the assets and pay as it goes. “Agents arrive with a brief and a budget,” said Nacho Marcos, Head of Enterprise Platform and Monetization at Magnific. “We want Magnific to be among the first creative platforms they pay for directly, with a plan ready for whoever comes back every day.”

“Agents arrive with a brief and a budget. We want Magnific to be among the first creative platforms they pay for directly, with a plan ready for whoever comes back every day.”
Nacho Marcos Head of Enterprise Platform and Monetization, Magnific