Case study | Claude Code

Matillion reduces data pipeline creation from 40 hours to 1 with Claude-powered AI assistant

Industry:
Software
Company size:
Large
Product:
Claude Code
Location:
Europe

41% faster pull request completion with Claude Code

80% of Matillion’s developers use Claude Code, reporting an average 41% reduction in time spent on pull requests

40x faster pipeline creation

Sophisticated data transformations that took a customer 40 hours now take 1 hour with Maia

Claude Code

Anthropic's agentic coding tool. Claude Code understands your codebase, edits files, runs commands, and helps you ship faster.

Read more (opens in new tab)

Matillion is a data integration platform that helps data teams build and manage pipelines for AI and analytics. Thousands of enterprises including Cisco, London Stock Exchange Group, and Slack use Matillion for insights, operational analytics, and machine learning applications.

With Claude, Matillion:

  • Creates data pipelines through natural language: users describe what they need in plain English, and Maia builds production-ready pipelines
  • Translates legacy codebases automatically: migrates existing ETL processes without manual recreation
  • Performs autonomous data operations: handles everything from sampling data to optimizing transformations at machine speed
  • Enables self-service for non-engineers: business analysts can now build data infrastructure that previously required specialized expertise
  • Maintains and optimizes existing pipelines: continuously improves performance and adapts to changing requirements

Selecting the right foundation model

Matillion chose Claude after 18 months of testing across multiple model providers. Their evaluation framework measured three critical capabilities: understanding proprietary domain-specific languages, multi-step reasoning for complex data operations, and reliable tool-calling decisions.Claude consistently outperformed other models across all metrics. Specifically:

• Strong reasoning and tool-calling: Claude demonstrated sophisticated ability to select the right tools and sequence complex operations—critical for autonomous data pipeline management
• Reliability: Stable performance across model versions meant Matillion could upgrade to newer Claude releases without re-engineering their entire prompt architecture
• No training required: Claude understood Matillion’s proprietary YAML-based Data Pipeline Language (DPL) immediately, despite having no public training data
• Consistent behavior: The team found they never had to “fight” the model to achieve desired outcomes

“The decision to choose Claude was entirely data-driven,” explains Julian Wiffen, Chief of AI and Data Science at Matillion. “We tested multiple models side by side, and Claude consistently delivered the best results for both accuracy and reliability.”

The challenge: Data teams drowning in backlogs

Data engineering teams struggle to keep up with demand. Executives requesting dashboards and analysts needing new data sources often wait weeks or months for simple requests. This problem is about to get worse—generative AI adoption is significantly increasing the load on already stretched data teams who must build pipelines feeding AI processes while handling the flood of data these systems generate.

Data engineering had become a critical bottleneck. Even simple requests needed to climb months-long backlogs, creating friction across entire organizations. Matillion recognized that traditional approaches couldn’t scale to meet the exploding demand for data pipeline creation and maintenance.

Building Maia: From concept to production

The transformation began when Matillion found that their proprietary Data Pipeline Language, designed to be human-readable, was also machine-readable. While they initially assumed LLMs couldn’t understand a language with no public training data, Claude proved them wrong. The model demonstrated sophisticated understanding of their YAML-based format, respecting instructions and generating valid pipeline definitions consistently.

Matillion built a sophisticated testing framework using three LLMs in concert—one running Maia, another playing the role of tester, and a third acting as judge to verify outcomes. This framework let them measure performance tangibly: tracking time taken, tool selection accuracy, and token consumption across scenario sets.

The evolution from simple auto-documentation to full agentic capabilities took two years, but the results justify the investment. Maia can now access almost the complete functionality of the Data Productivity Cloud through tool calls, performing operations that challenge even expert data engineers.

“Maia handles everything from legacy ETL migrations to building production-ready pipelines at machine speed, with logic quality we can trust,” said Ammad Baig, Director of Enterprise Data & AI Services at Precision Medicine Group. “It’s fundamentally accelerating our workflow while reducing manual overhead.”

The outcome: Redefining data team productivity

Since Maia’s general availability in June, customers are seeing significant changes in how they operate. Teams are delivering more with their existing resources, with analysts now able to self-serve data infrastructure that previously required specialized engineering expertise.

The impact extends beyond external customers. Eighty percent of Matillion’s developers adopted Claude Code, reporting an average 41% reduction in time spent on pull requests based on internal surveys. This creates a multiplier effect—junior developers handle tasks that would previously go to seniors, while senior developers tackle work that only veteran technical leads could manage before.

Looking ahead, Matillion plans to expand Maia’s capabilities to capture semantic information from data catalogs, existing pipelines, and documentation. The goal is to give Maia domain expertise about each customer’s unique data landscape and business terminology—understanding not just that there are revenue fields in a database, but which ones represent the true source of truth for specific business contexts.

“Capturing these types of semantic detail and having Maia use them efficiently is our next challenge,” Julian explains. “Anthropic’s models will be key to that.”

“We tested multiple models side by side, and Claude consistently delivered the best results for both accuracy and reliability.”
Julian Wiffen Chief of AI and Data Science, Matillion