Case study | Claude Code

Medgate accelerates healthcare innovation with Claude Code

Industry:
Healthcare
Company size:
Medium
Product:
Claude Code
Location:
Europe

90% faster bug resolution

Automated root cause analysis gets critical systems back online faster

50% improvement in code quality

Smarter, more consistent PR reviews catch issues before they reach patients

Advancing Claude in healthcare and the life sciences
Advancing Claude in healthcare and the life sciences

Transform healthcare from insight to action

Read more
Claude Code

Anthropic's agentic coding tool. Claude Code understands your codebase, edits files, runs commands, and helps you ship faster.

Read more (opens in new tab)

Medgate, one of Europe’s largest telemedicine providers, connects 2.5 million patients to doctors remotely across Switzerland and Germany—handling approximately 3,000 consultations daily during peak winter periods. The company operates critical healthcare infrastructure that requires both agility and absolute dependability. Working with OWT—a Swisscom company and Switzerland’s leading technology consultancy—Medgate deployed Claude Code in a three-month pilot with four teams and approximately 15 engineers, and has since decided to roll it out across the organization.

With Claude Code during the pilot phase, Medgate achieved:

  • Up to 80% faster test case development
  • 50-99% reduction in delivery time for some development features
  • 90% faster bug resolution through automated root cause analysis
  • 50% improvement in code quality with AI-enhanced PR reviews

The challenge

Millions of patients across Switzerland and Germany rely on Medgate to connect them with doctors—through mobile apps, phone consultations, and integrations with healthcare systems. That infrastructure has to work every time.

Medgate’s engineering team faced mounting pressure to accelerate development while maintaining the reliability that healthcare demands. The feature backlog kept growing. Regulatory requirements kept evolving.

“Our development cycles were becoming bottlenecks to healthcare innovation,” explained Stefan Vogel, Head of Product Development. “We needed to deliver faster while ensuring our existing systems remained bulletproof.”

Medgate uses Claude Code to accelerate healthcare product development

Medgate partnered with consulting firm OWT, which has more than 200 experts across Switzerland, to test Claude Code across their development workflow. The solution is built on OWT’s development framework, which integrates AI at every stage from requirements definition through testing and deployment. Claude Code delivered the technical capabilities to transform how Medgate’s engineers work.

“We evaluated multiple AI coding solutions, but Claude Code’s ability to understand complex healthcare domain logic while maintaining code quality standards was exceptional,” said Marc Lecoultre, OWT’s CTO.

How Claude Code transforms the development workflow

OWT integrated Claude Code into Medgate’s development workflows, focusing on core implementation processes. Using Claude Code, the team translated detailed healthcare specifications into working features, reducing development time from weeks to days.

“Claude Code understands our healthcare domain complexity,” noted a senior developer. “It generates compliant code, handles medical data validation, and even suggests appropriate error handling for patient-critical scenarios.”

The pilot extended beyond coding to project management. Claude Code analyzed Azure DevOps issues and Jira tickets, automatically generating implementation plans and breaking down complex healthcare features into manageable tasks. Business analysts used Claude to create comprehensive technical specifications from stakeholder requirements, ensuring nothing is lost in translation between healthcare professionals, compliance teams, and developers.

“Claude helps us bridge the gap between medical requirements and technical implementation,” explained a business analyst. “It suggests edge cases we might miss and ensures our specs account for all regulatory scenarios.”

With AI accelerating code generation, the bottleneck in development shifts to review and testing. For pilot projects, OWT required all pull requests to undergo AI-enhanced review before merging. Claude Code analyzed every PR for healthcare-specific concerns: data privacy compliance, medical device regulations, security vulnerabilities, and code quality. The system caught potential issues before they reached production, from data protection violations to performance problems that could affect system reliability.

The outcome

The three-month pilot delivered results across multiple technology areas: analytics platforms processing patient interactions, backend systems, and complex integrations with external healthcare systems.

Claude Code dramatically accelerated test development: writing test cases became 80% faster, API testing improved by 50%, UI testing by 30%, and refactoring tests by 70%. This ensured test coverage met medical device standards while significantly reducing manual effort.

Code quality improved across the board. AI-enhanced reviews caught more potential issues before they reached production, and refactored systems performed more reliably under the demanding conditions of healthcare operations. Refactoring cycles that once took days now complete in hours.

“We’re developing at startup speed with enterprise reliability,” noted Paul de La Rochefoucauld, Medgate’s CTO. “Our ability to respond to changing healthcare needs has been completely transformed.”

Following the pilot’s success, Medgate has decided to roll out Claude Code and OWT’s methodology across their entire engineering organization. The partnership demonstrates how healthcare organizations can accelerate innovation without compromising on the reliability and compliance essential to patient care.

‍

“Claude Code’s ability to understand complex healthcare domain logic while maintaining code quality standards was exceptional.”
Marc Lecoultre Chief Technology Officer, OWT