Case Study

Transforming e-commerce in Latin America

Results

  • 100%: Merged code up year over year
  • 500,000+: Code submissions reviewed autonomously over the past year
  • 78%: Non-tech teams active in Cowork weekly

Background

Mercado Libre is the leading e-commerce and financial technology company in Latin America, with operations in 18 countries. It made its developers more productive by rolling out Claude Code across its engineering organization. The goal was to help the team ship faster by shifting the upkeep of its infrastructure—version migrations, dependency patches, and test coverage across 40,000 microservices—onto Claude.

Impact

Mercado Libre evaluated multiple AI providers to find one that could autonomously handle more of its operational burden and make its engineering team more effective. It uses Claude Code for its most demanding workloads—codebase migrations, automated code review, and test generation—and for individual developer productivity. Mercado Libre became one of the earliest adopters in 2025; today 23,000+ developers across the organization use it. Claude also runs the company’s wide-scale autonomous changes: over the past year, agents with human oversight have reviewed more than half a million code submissions and migrated roughly 9,000 services to newer platforms.

The productivity gains are already significant: in Q2 2026, code submissions rose 110% year over year, merged code more than 100%, and deployments nearly 75%. Quality improved at the same time, with rollbacks down year over year. In 2025, about 40% of the code Mercado Libre shipped to production was written by Claude and reviewed by a human engineer before release. By 2026, human-written code has become the exception. The change reshaped the company’s development team, with 30% of managerial roles now contributing code again. Mercado Libre’s near-term goal is for 90% of its coding to run autonomously, including the full pull-request review process. It also plans to fold its separate backend, frontend, and database roles into a single builder role, with agents filling the gaps.

Mercado Libre then extended Claude to non-engineering teams. Finance went first: within a month, most of the team had adopted Claude Cowork, using shared skills to generate branded presentations in minutes—work that used to take several people hours a week. Cowork also shortened the monthly financial close by a third and improved internal reporting. Finance can now preview the close on demand instead of waiting for month end, so the team spots shifts like rising costs sooner and reacts faster. Because Claude is grounded in Mercado Libre’s business context, it also drafts the first explanations for why results moved, which the business and finance teams then validate. From there it spread across marketing, HR, legal, compliance, and the business and commercial teams, reaching more than 26,500 people across these teams—78% of them now active every week. Some procurement teams even built their own Claude-powered agents to field supplier questions, without involving IT. “I’d almost say we no longer use spreadsheets—everything’s automated, and we have dashboards built on Claude all over the place. Now we’re redesigning core processes from scratch, AI-first—things people always dreamed of but thought were impossible,” said Maria Pia Garcia, Strategic Transformation Director at Mercado Libre.

“Productivity gains with AI have put our most senior engineers back to building code, not just reviewing it. Claude Cowork now reaches 31,000 employees—one of the largest enterprise deployments globally.”

Enterprise

Security, compliance and admin controls for your whole team.

US$20 + tax

Per seat / month, billed annually.
Usage is billed as you go at API rates, based on what your team uses. Annual commitment required. Minimum 20 seats.

Need help with your rollout? Contact sales

Usage limits (opens in new tab) apply. Prices shown don’t include applicable tax. Price and plans are subject to change at Anthropic's discretion.