Case study | Claude Platform

Mintlify ships 3x faster automating developer documentation with Claude

Industry:
Software
Company size:
Small
Product:
Claude Platform
Location:
North America

3-4x

Increase in engineering code output per engineer

50% faster

Time-to-market for new features

Claude Code

Anthropic's agentic coding tool. Claude Code understands your codebase, edits files, runs commands, and helps you ship faster.

Read more (opens in new tab)
Introducing Claude Opus 4.6
Introducing Claude Opus 4.6

We’re upgrading our smartest model. The new Claude Opus 4.6 improves on its predecessor’s coding skills. It plans more carefully, sustains agentic tasks for longer, and features a 1M token context window.

Mintlify, a developer documentation platform serving companies like Coinbase, HubSpot, and Perplexity, uses Claude to power an AI assistant that resolves 67% of documentation queries without human intervention—while an automated agent keeps their customers’ docs synchronized with code changes. Internally, their engineering team ships features 3-4x faster using Claude Code. Mintlify documentation sites receive as many requests from AI agents as from human developers.

With Claude, Mintlify achieved:

  • 67% of documentation queries resolved by AI assistant without human intervention
  • 3-4x increase in engineering code output per engineer
  • 40% reduction in documentation bugs and outdated content
  • 50% faster time-to-market for new features

The challenge

Mintlify’s customers faced two persistent problems: developer relations teams overwhelmed by repetitive documentation questions, and documentation that couldn’t keep pace with rapidly evolving codebases. For enterprise customers with thousands of API developers, this meant dedicating significant support resources to answering questions that were already covered in documentation.

Meanwhile, API endpoints would change, code examples would become outdated, and parameter names would drift—often going unnoticed for weeks or months. Technical writers manually reviewing commits couldn’t keep pace with the volume of changes, and the resulting documentation gaps eroded developer trust.

Mintlify wanted to solve these problems not just for their customers, but also for their own engineering team. They needed to accelerate feature development while maintaining quality—shipping customer-requested improvements faster.

Selecting Claude

Mintlify evaluated multiple AI providers, measuring resolution rate for their AI assistant and merge rate for their documentation agent. Claude consistently outperformed alternatives on both metrics. The extended 200k context window in Opus 4.5 proved essential—documentation sites often span hundreds of pages covering APIs, SDKs, tutorials, and reference materials. Being able to process entire documentation codebases in a single request, rather than chunking content and losing context, meant the AI assistant could provide more accurate, contextually relevant answers.

ā€œEveryone on our team is writing far more code using Claude than they are manually,ā€ explains Nick Khami, an engineering manager at Mintlify. ā€œOur engineers find Claude the best for programming—everyone prefers it relative to all other models we have tried.ā€

Implementing Claude

The AI assistant went from prototype to production in two weeks. Most of that time was spent on prompt engineering and designing the context pipeline—the Claude API integration itself was straightforward. Building the documentation maintenance agent took 3-4 weeks, instead of the typical 7-8 weeks, reflecting the complexity of analyzing codebases and handling git operations rather than any friction with Claude. Claude Code required no implementation—engineers installed it and started using it the same day, with minimal learning curve since it integrates directly into existing development workflows.

Mintlify deploys Claude from customer docs to internal dev

AI-powered documentation assistant: Every Mintlify documentation site now includes an assistant built on Opus 4.5 that answers natural language questions using documentation, code examples, and live API schemas. It handles complex, multi-step queries—breaking down compound questions like ā€œHow do I set up authentication with SSO and then customize the user profile page?ā€, pulling from multiple documentation sections, and delivering coherent step-by-step answers. The assistant uses tool use to fetch live API schemas, ensuring responses reflect the current state of each customer’s product.

Automated documentation maintenance: An agentic system monitors code repositories and automatically generates pull requests when it detects drift between code and docs—such as an API endpoint that has changed while documentation still references the old version. One enterprise customer reported 43 outdated code examples identified and fixed in the first month alone, issues that would have otherwise gone unnoticed and potentially generated support tickets.

Internal engineering with Claude Code: The team uses Claude Code for daily development—implementing features, refactoring legacy code, debugging complex issues, and writing tests. The tool has proven particularly valuable for framework migrations and helping engineers understand unfamiliar parts of the codebase. A recent authentication system refactor, estimated at 3-4 days of work, was completed in 6 hours.

The outcome

Developer satisfaction scores at one enterprise customer increased from 3.8 to 4.6 out of 5 after implementing the assistant—developers particularly appreciated getting instant answers during off-hours. For customers with thousands of API developers, the AI assistant translates to hundreds of support hours saved monthly.

Documentation quality improved substantially. Customers report saving 8-12 hours per week on documentation maintenance. Engineering velocity accelerated dramatically—Mintlify’s team now ships features at 3-4x their previous rate, and time from feature request to deployment dropped from 3-4 weeks to 1-2 weeks.

Customer retention improved by 15%, with the AI assistant becoming a competitive differentiator that prospects specifically cite when choosing Mintlify. Looking ahead, Mintlify is building multi-repository documentation orchestration to maintain consistency across related codebases, and exploring proactive documentation intelligence to identify gaps before they become support issues.

ā€œEveryone on our team is writing far more code using Claude than they are manually.ā€
Nick KhamiEngineering Manager, Mintlify