Q&A | Claude Cowork
How Miro’s champions run their week with Claude Cowork

Give Claude access to your local files and let it complete tasks autonomously. Agentic capabilities for non-technical knowledge work.
Read moreClaude Cowork spread across Miro, the company building a collaborative workspace where agents and teams converge, on the strength of what its champions are building with it. That includes an influencer content reviewer, an automated project tracker, and a thought partner that pressure-tests half-formed problems before there’s anything to draft. We spoke with three of those champions about the workflows they run, how they keep quality high as more colleagues build, and where the value has surprised them.
Anthropic: What’s surprised you most about how Claude Cowork gets used?
Kate Hostetler, Senior Product Marketing Manager at Miro: I wasn’t surprised how quickly Claude Cowork spread. What surprised me was where the value turned up. I expected an output machine: something to churn out drafts, dashboards, and briefs faster. And it does all of that. What I didn’t see coming is how much of the real use is thinking, not producing.
I started talking through half-formed problems with Cowork and having it pressure-test my logic, flag what I’m missing, and push back instead of just agreeing. It’s become a thought partner for the messy, upstream part of the work: figuring out how to approach an ambiguous project before there’s anything to draft. That’s changed where the team reaches for it: less the last step in a process, cleaning up and formatting, and more the first step, when you’re still figuring out what you’re trying to do.
Anthropic: How were you handling that work before Claude Cowork?
Hostetler: On any given project, the context I need is scattered across multiple teams and tools: Slack threads, meeting notes, emails, docs, and Miro boards. I spent more time gathering, reconciling, and distributing information than actually doing the thinking. Claude Code’s learning curve is steeper, and the terminal is intimidating, so what I initially automated mostly stayed locked to me. I couldn’t easily hand things off or bring my team along, which meant I was running fast on my own, and that only gets you so far.
Claude Cowork closed that gap. The superpowers are there, but it’s collaborative and far more approachable. The time back is real, too. Between triaging Slack and email, prepping for meetings, and keeping projects documented, my automations easily save me several hours a day.
How did you evaluate Claude models?
I’ve personally cross-tested every frontier model, and what separates Claude, and Claude Opus 5 specifically, is judgment. Claude is strongest in long-running, multi-step work where other models lose the thread, holding the full picture without dropping standards or details. Claude also challenges me when my logic is loose and flags when the strategy is off. It disagrees, it has taste, it knows when to push. It tells me what I need to hear, not just what I want to hear. That’s what I want in a strategic partner.
“Claude is strongest in long-running, multi-step work where other models lose the thread, holding the full picture without dropping standards or details.”
Anthropic: Nicole, what first led you to try Claude Cowork?
Nicole Judson, Influencer Marketing Manager at Miro: For Miro’s global event series, I managed nearly 90 influencers across three events with the goal of treating each one as a tentpole moment. That translated into having all influencer content live within 48 hours. The bottleneck was specific: the errors I’d catch were often small (capitalize “Sidekicks,” use “Canvas 26” not “2026 Miro Canvas” to name the event), but multiply those across nearly 90 creators in a compressed timeline and you’re spending an enormous amount of time on things that don’t require creative judgment. I saw a LinkedIn post from a creator marketing leader using Claude Cowork to take a first pass on influencer scripts against a brief, and it clicked immediately.
Anthropic: What specifically did you build?
Judson: The Influencer Content Reviewer became the backbone of our review process. An influencer would submit their script or caption, and I’d run it through as a first pass alongside the event brief: what they were supposed to cover, how to reference products, naming conventions, and what was off-limits before the announcement. The output cut review time in half. It was reliably clean on brand consistency and brief adherence.
Where I still stepped in was anything requiring creative judgment: does this sound authentic to the creator’s voice, does the story land, and is the framing on-brand without being stiff? Those aren’t things you can fully brief into a system, but the mechanical layer came back solid every time.
Anthropic: What did the results look like once the events wrapped?
Judson: At each event, I wasn’t just behind a screen reviewing content. I was on the ground with influencers and managing logistics. Without Cowork, keeping up with review volume at that pace would have been a serious lift.
The numbers tell the story: at our Canvas 2025 event, we hit 64% of influencer content live within 48 hours. Across our three Canvas 2026 events, after implementing Cowork, we averaged 99%. Cowork was central to making review fast enough to hit that window.
Anthropic: Betty, what’s a Claude Cowork workflow that’s become part of your regular routine?
Betty Woods, Scaled Success Lead for Global Programs at Miro: I built a workflow to manage and track all of the different projects my team is working on. It used to be a highly manual process where I had to update a Miro table line by line. I was spending my Friday mornings acting as a historian, just documenting things that had already happened. It was an administrative drain that took over 90 minutes.
I started wondering if Cowork could read through all of my messages across channels to summarize that information for me. Because Cowork integrates directly with Miro, I took it a step further and automated it. Now a scheduled task runs every Friday morning: Cowork pulls context from my Slack DMs, emails, calendar, and chat sessions throughout the week and suggests updates for the table. I spend a few minutes reviewing the suggestions, and then it pushes the updates directly to the board.
Now that Cowork handles the documentation in about 10 minutes, I use the saved hours to draft briefs for the next phase of a project, identify our key wins, and proactively solve blockers. Cowork took over the busywork of documenting the past so I can focus entirely on strategizing for the future.
Anthropic: Beyond the automations, how do you actually work with Cowork day to day?
Woods: I use Cowork as a thought partner about 80% of the time. My typical input is just a brain dump: “Here’s the problem I’m trying to solve, and here’s what I’m thinking. What do you recommend?”
The magic is in the Cowork project I’ve set up, which acts as the main holder of “who Betty is.” I’ve loaded in our entire team’s strategy, how our work connects to specific OKRs, and my exact communication styles for Slack versus email versus LinkedIn. Because of that baseline, I don’t have to constantly remind Claude why I care about talking to an IT leader or why an upcoming product launch matters. It even acts as my career coach: I’ve built skills that pull coaching themes and wins from my internal and external meetings to track for performance reviews. Because it has all that deep context, what comes back is usable right out of the gate. I only really spend time refining when I’m crafting specific messages.

Claude Opus 5 provides greatly improved performance for the same cost as its predecessor, Opus 4.8.
Read more“Cowork took over the busywork of documenting the past so I can focus entirely on strategizing for the future.”
Anthropic: As more people across Miro build their own workflows and connect more tools, how do you keep quality and trust high?
Hostetler: Once a whole team is building, you can’t personally check every output, so the standards can’t live in your head or in a review step at the end. They have to live in the skills themselves, so they travel with the work no matter who runs it. Our shared skills have become a critical piece of team infrastructure. Before a skill rolls out team-wide, it gets a quality pass: does it cite sources, does it respect data boundaries, does it conflict with another skill? Anything that makes a factual claim has to trace back to a real source. For my team, Claude is required to add a link to where each claim came from, whether that’s a Slack message, a doc, or a webpage. Making everything checkable matters more the more people are building. A human still owns the final call on anything external.
Judson: The trust I have in the output comes from knowing I’ve built in a high level of specificity, and humans never leave the loop. Cowork handles the volume, but every high-stakes call still comes to me.
Anthropic: What patterns do you notice in how teams across Miro adopt AI?
Hostetler: What teams get right is starting with a real problem, usually the repetitive one that eats their day. That’s where the payoff is obvious and adoption sticks.
What they get wrong tends to be one of two extremes. Some overbuild. It’s tempting to pile on skills and automations, but the trap is not maintaining them: skills that contradict each other, ones so long or detailed you don’t actually know what’s in them. That clutter makes Claude less reliable, not more. Others go the opposite way and never really customize Claude to their team. They use it as a personal chatbot, without the shared skills, projects, scheduled tasks, and artifacts that make it powerful, so they only ever see a fraction of the value.
The best version starts by zooming out: you keep each piece clean and simple, then chain them, automating the thing that triggers the automation that triggers your deliverables.
Anthropic: That’s a lot to build toward. What’s the right starting point for a team new to Cowork?
Judson: Start with the task you dread most, not the one that sounds most impressive. For me, that was content review: high-volume, tedious, low creative reward (and that’s exactly where Cowork delivered). The other thing I’d say: involve the people who will actually use the workflow in the setup. I recorded a Miro talktrack walking my team through the project and had them test it with mock content before we went live. Adoption happens when people see a tool solving a real problem from someone they trust. The pitfall to avoid is thinking you can set it and forget it. The output is only as good as the context you give it, and that takes some iteration to get right.
Woods: My number one piece of advice is to nominate a few champions within your team to lead the charge. Having dedicated people who stay on top of updates, filter down what the team actually needs to know, and act as a first line of defense for questions makes adopting a powerful new tool feel a lot less overwhelming.
And don’t let a lack of control paralyze you. Early on, I was actually afraid to connect my Google Drive or Gmail because I was worried about accidentally deleting something or sending an email I didn’t mean to. That fear definitely delayed some of the workflows I could have built sooner. Once I took the time to read into how the permissions were structured, those concerns completely vanished. You pick which folders and tools Claude can reach, and it can’t touch anything outside that.