Case study | Claude Code
Money Forward builds an AI-native engineering organization with Claude Code
Money Forward, one of Japan’s largest cloud-based financial software companies, serves more than 17 million individual users and 400,000 businesses with products spanning personal finance, accounting, payroll, and invoicing. Founded in 2012, the company is evolving from digital transformation to AI transformation, with the goal of becoming Japan’s leading back-office AI company.
With Claude Code, Money Forward:
- Achieved 80% engineer adoption with over 70% using it as their daily driver
- Reduced API endpoint implementation by 70%, from 2 days to 5 hours
- Saved on average 7 hours per week per engineer according to an internal survey for early adopters
- Compressed new developer onboarding from a week to a single day
- Built internal tools including Sherlock for incident response and Lumos for automated Kubernetes fixes
- Enabled a single engineer to build the entire Money Forward Cloud MCP Server in 3 months
The problem
Money Forward’s engineering team had experience with AI coding tools, but encountered limitations. The challenge went deeper than IDE compatibility. When the team needed to migrate code, existing tools hit a wall because they only understood single projects within one IDE. Claude Code, by contrast, understood and navigated the full context across languages and repositories.
Money Forward launched MEPAR—Money Forward Engineering Productivity AI Research—with a clear mission: ensure every engineer gets a productivity boost.
Choosing Claude through rigorous evaluation
Money Forward built a disciplined evaluation process within MEPAR, running trials with small groups of engineers and only rolling out tools that received strong feedback. For each trial, the team created a public channel where members could exchange thoughts and share how they were using the tools.
The team built an internal template to integrate Claude Code into PR workflows based on their style guide, then tested several options side by side. Teams consistently found Claude Code’s reviews to be the most useful. Developers could fix issues before human review, which elevated overall PR quality and made reviewers’ jobs significantly easier.
The trial’s visibility across the company meant any employee could follow along. When trial members shared their results, more than 200 engineers from teams outside the trial requested access. The adoption became bottom-up instead of top-down—engineers pulled Claude Code into their workflows because they saw their peers getting real productivity gains.
After rolling out organization-wide in July and hosting a training workshop with Anthropic in August, Claude Code became essential infrastructure. The original trial channel became the official Claude Code channel and the most active AI-related channel in the company.
The outcome: Money Forward uses Claude Code for development and automation
More than 80% of engineers have adopted Claude Code, with over 70% using it daily. The code acceptance rate exceeds 90%—engineers trust Claude Code’s output enough to integrate it without extensive review. Engineers report they are saving on average 7 hours per week per engineer, according to an internal survey.
Claude Code now serves as the foundation for Money Forward’s engineering productivity across complex project development, automation tooling, and developer experience. Engineers use it for full feature implementations, large-scale refactoring, PR review automation, and an automated onboarding system that handles frontend, backend, and end-to-end repository setup with a simple /onboarding command.
The CLI-based architecture proved essential for Money Forward’s diverse IDE ecosystem. Engineers can use Claude Code with WebStorm, JetBrains IDEs, RubyMine, and VS Code without changing their preferred tools.
For the Public API Initiative, API endpoint implementation dropped from 2 days to 5 hours. Claude Code generated approximately 80% of the implementation code. Developers shifted from writing code to directing it—planning architecture, reviewing output, and making the judgment calls that matter.
The transformation in onboarding proved equally significant. Cloud Accounting Plus, one of Money Forward’s fastest-growing products, expanded its development team from Tokyo and Kansai to include teams in India and Vietnam. Previously, onboarding meant hours of troubleshooting and senior engineers getting pulled away from their work. Now, a simple /onboarding command guides new members through the process interactively.
“Claude Code’s agentic capability transformed onboarding from frustration to enjoyment,” said Aaron Li, Staff Engineer. “What used to take a week now takes a day. And we’ve saved countless hours for existing team members who used to get pulled away from their other work to help someone get their environment running. From a developer experience perspective, the difference is profound.”
Another Staff Software Engineer, Tamai Ayumi, built Money Forward’s entire MCP Server—solo. “I built Money Forward’s entire MCP Server in three months using Claude Code. It implemented my plans and reviewed code—essentially acting as my only colleague on the project. I couldn’t have done it without Claude Code.”
The team also built two internal tools: Sherlock, which helps investigate incidents by searching logs and surfacing past cases, and Lumos, an AI agent that automatically fixes Kubernetes issues and submits a PR within five minutes.
Looking ahead
Money Forward plans to extend Claude Code across the full software development lifecycle—from product discovery and test generation to SRE operations and multilingual code explanations for distributed teams in Japan, India, and Vietnam.
“Speed is our core value and moat,” said Tran Ba Vinh Son, Group Company CTO and Manager of MEPAR. “Developer productivity is therefore a business strategy: the faster we turn ideas into reliable products, the stronger our competitive position. Claude Code compresses cycle times, elevates code quality, and lets small teams ship bigger features with confidence. Our vision is an AI-assisted development model where Claude is an integral teammate across planning, implementation, testing, and operations. That’s how we scale innovation across Money Forward.”
“I built Money Forward’s entire MCP Server in three months using Claude Code. It implemented my plans and reviewed code—essentially acting as my only colleague on the project.”

