Case Study

Montgomery County Food Bank extends a small team’s reach across the county with Claude

Industry:
Nonprofit
Company size:
Large
Product:
Claude for Nonprofits
Location:
North America

99 to 11 hours

of biweekly driver/warehouse associate overtime after Claude helped analyze work shifts

40% lower food costs

for the first partner agency to buy through the food bank

Montgomery County Food Bank supplies food across Montgomery County, Texas, where roughly 120,000 neighbors face food insecurity. In the last 12 months, a staff of 46 and more than 10,000 unique volunteers distributed over 12 million meals through partner agencies, mobile distributions and pantries. Claude supports that work across the organization, from sourcing and fleet scheduling to donor stewardship and strategic planning, with Claude Opus 5.5 handling most daily tasks and Claude Fable 5.1 taking on the hardest strategy and data problems.

With Claude, Montgomery County Food Bank:

  • Cut biweekly driver/warehouse associate overtime from 99 hours to 11 after analyzing shifts and delivery requirements
  • Lowered food costs by 40% for a large partner agency that buys through the food bank, using Claude in Excel to compare agency purchases with the food bank’s at-cost prices
  • Benchmarked fundraising and operations against peer food banks using public Form 990 filings, replacing work that would have gone to outside consultants
  • Flagged non-food items in the roughly 25% of inbound pounds that are non-nutritious, so other agencies can sort them and staff and volunteers stay on food
  • Automated donor stewardship, using Claude skills to reduce email composition time while still personalizing messaging to key large donors
  • Aligned records across donor, email and volunteer platforms with Claude Fable, which reduced email bounces
  • Cut a monthly reporting spreadsheet from a week of work to 30 seconds with Claude Fable and Claude in Excel

The challenge

A growing county, a lean budget and work that pulled staff away from food

Montgomery County is the fourth-fastest-growing county in the United States, and its master-planned communities sit beside rural food deserts. About one in six residents and one in four children experience food insecurity. During a government shutdown, the food bank served its neighbors more than 115,000 times in one month.

With 96% of donations going directly to programs, the food bank has little room for anything that isn’t food, yet non-food tasks kept stacking up. About 25% of the pounds entering the warehouse were non-nutritious, from paper goods to bicycles to pool floats, and staff and volunteers spent hours sorting them. Drivers and operations personnel serving 96 partner agencies built up overtime because the food bank accepted every requested delivery time. Donor, email and volunteer records sat in separate platforms with gaps between them.

“Our default was to sort everything, so we were spending a lot of volunteer and employee time on things that aren’t value add for our primary mission, which is food,” said Scott Burns, President and CEO.

The solution

Putting every dollar and hour back into food

Jay Martin, Marketing and Communications Manager, was an early adopter of Claude. When Claude Opus 4 landed on the scene, he saw capability climbing quickly, told Burns, and the food bank signed up for a nonprofit license. “It felt like having a coworker I could explain the mission of the food bank to and not have to re-explain,” Martin said.

The Montgomery County team now uses Claude to extend its impact. About 14 staff hold paid seats, which Martin reserves for people who will use tools such as Claude Cowork in depth, and he shows each team how to build a Claude project that holds its own documents. Martin tells staff to use Claude Opus 5.5 when they don’t know the answer to what they’re asking, and Claude Sonnet 5.5 when they already know how they want the result to look and want Claude to be the workhorse. He uses Claude in Chrome daily for form building and website editing, while the Programs, Sourcing and Operations teams use Claude in the food bank’s Microsoft apps to build slide decks, dashboards and one-pagers. Their work falls into three areas, which are lowering the cost of getting food to neighbors, using data to decide where to invest, and caring for donors.

Every dollar and hour saved on logistics goes back into food, so the team started where those costs accumulate. The sourcing team noticed that many partner agencies still bought supplemental food from grocery stores at retail margins. The team walked one agency through Claude in Excel to see what it bought, where, and at what price, and compared those prices with the at-cost rates the food bank gets from retail partners. That agency now buys all of its food through the food bank and spends 40% less.

The same thinking applies inside the warehouse and the fleet. Claude parses exports from the food bank’s older inventory system to show which mixed-load items are worth sorting in house, and the food bank now sends pallet-size cartons of the rest to other agencies. For the fleet, Claude analyzed routing and shift patterns, which led the food bank to stagger start times so overtime no longer fell on the same few drivers.

Claude gives the leadership team evidence for deciding where to invest staff time and fundraising effort. Burns downloaded Form 990 filings, the financial statements nonprofits publish, from local peers and similarly sized food banks across the country. Claude compared government funding against donor funding, pounds distributed, meals and fundraising efficiency, which gives the board a view beyond year-over-year growth. Burns now runs the same comparison event by event to decide where staff time returns the most. “Nonprofit is a lot of ‘this feels like the right thing to do,’” Burns said. “The great thing about what Claude is doing is that it makes it very data driven.”

Donor stewardship is a big part of Burns’s job as CEO, so the development office looks to Claude for ways to keep each gift personal. Burns built a donor thank-you skill in Claude for Outlook. He enters a donor’s name, gift amount and first gift date, and Claude drafts a personalized message in about a minute, which he reads once and sends. Martin left a Claude Cowork session running one evening and returned to a finished workflow in which a first gift triggers a thank-you, a one-week survey, a three-month invitation to give monthly and a one-year anniversary note. He estimates building it by hand would have taken about a day. “Claude lowers the barrier between a good idea and not enough time,” Martin said.

Personal outreach depends on clean data, and the food bank’s records sat in separate donor, email and volunteer platforms. Martin and Stephanie Arend, Data Analytics Manager, wanted a past volunteer to appear in the right email and donor lists for targeted campaigns, but third-party import tools never closed the gaps. With Claude Fable, they began to match records across the three platforms and email bounces fell. “Data cleanliness for us was always a faraway, ‘one day we’ll figure it out’ goal, but Fable helped us finally turn the corner on finding solutions and getting every database clean and cohesive,” Arend said. The team keeps donor records, which hold personal information, out of Claude.

“If you want your team of five to feel like a team of 15, use Claude. It allows more focused and precise work.”
Jay MartinMarketing and Communications Manager, Montgomery County Food Bank

The outcome

More capacity for the neighbors the food bank serves

Claude has given the food bank’s lean team more capacity for the neighbors it serves, and the effect shows up in the fleet, in sourcing and in how staff spend their days.

The fleet and operations costs offer the clearest measure so far. Biweekly driver and warehouse associate overtime fell from 99 hours to 11, which Burns credits in large part to the shift analysis Claude supported. Lower operating costs let the food bank deliver more food while holding overhead near 4%. These savings extend to partner agencies as well. The first agency to buy through the food bank now spends 40% less to serve the same neighbors. Reporting sped up as well. A monthly spreadsheet that took Arend a week to put together now takes 30 seconds with Claude Fable and Claude in Excel.

The largest effect so far, Burns says, is work the team would not have attempted before, such as the 990 benchmarking, which would otherwise have required a consulting firm. “We’re doing things we wouldn’t have done but for Claude,” Burns said. “If you want your team of five to feel like a team of 15, use Claude,” Martin adds. “It allows more focused and precise work.” “What surprised me most about the leap forward with Fable was it felt like the first model that didn’t just respond to a question or task with an answer but gave me a runway to bigger ideas and angles I hadn’t even considered,” Arend said.

The team plans to extend this work in the coming months. The food bank is adding a GPS routing system this year, and Burns plans to use Claude Fable on the strategic plan he aims to finish by year end. He wants an estimated return for every fundraising and program effort so he can direct resources to where they reach the most neighbors.

“The biggest impact will be the ability to do new and impactful things that I wouldn’t have been able to do otherwise,” Burns said. “I’m going to be a much better steward of dollars as a result of this capability.”