Case study | Claude Platform

How Mutiny gives every seller a full creative team with Claude

Industry:
Software
Company size:
Startup
Product:
Claude Platform
Location:
North America

3x improvement in design satisfaction

since making Claude Opus the default model

4.5x faster asset creation

for sales teams compared to previous workflows

Mutiny helps GTM teams create the customer-facing assets they need to generate pipeline and close deals: personalized pitch decks, deal rooms, and business cases, generated in the customer’s own brand. Instead of waiting on marketing or design, sales reps describe what they need and Mutiny’s AI agents build it.

With Claude, Mutiny:

  • Measured a 3x improvement in design satisfaction since making Claude Opus the default model, based on in-app user feedback
  • Cut asset creation time by 4.5x for sales teams using Mutiny, compared to previous workflows
  • Saw 9 out of 10 sales reps using Mutiny report the product gives them an edge in competitive deals
  • Generates fully branded assets in a single shot from just a website URL
  • Re-architected its entire creation experience from constrained, task-specific AI to an agent-first platform

The challenge

Isolated AI capabilities with no way to combine them

Mutiny began integrating large language models in 2022. But those early implementations were constrained. AI could pull styling from a website, generate text variations for different target companies, and conduct basic research. But each task needed well-defined guardrails, and combining them in new ways wasn’t possible.

The arrival of Claude Opus 4 changed what Mutiny decided to build. “We really saw an opportunity to re-architect the whole system and make this a very agent-first experience,” said Nikhil Mathew, Co-founder and CTO of Mutiny. “The agent is now multimodal and has tool-based access to do research, build the brand, and design the entire experience.”

Introducing Claude Opus 4.7
Introducing Claude Opus 4.7

Opus 4.7 is a notable improvement on Opus 4.6 in advanced software engineering, with particular gains on the most difficult tasks.

Read more

The solution

Quantifying taste: How Mutiny evaluated Claude

Choosing the right model for creative output meant solving an unusual evaluation problem: how do you quantify design taste? Mutiny built a two-part internal benchmark. The first part measured tool-call accuracy. The second, and more important, was a creative evaluation. “We take screenshots of the output and provide those to a different LLM to judge how well the user’s original intent was captured and whether the output embodied the brand,” Mathew explained.

The team scored outputs across multiple axes: brand alignment, typography, color usage, imagery, layout, and whether the output avoided common design tropes. They use vision capabilities to objectively measure brand quality across those axes, a process they still rely on as they iterate. The tipping point came during a weekend of testing. Mutiny had been refining its system prompt with Anthropic’s team, drawing on techniques from Anthropic’s frontend design research to steer Claude past its default design patterns toward more varied, distinctive output.

“It was the highest benchmark we had achieved on our internal design eval,” Mathew said. “That was a visceral moment where not only are we seeing high-quality outputs, but a much wider range of those outputs as well, which made it a very valuable part of our product experience.”

The result was an agent that could, as Mathew described it, “produce a wide range of well designed outputs on the first try.” Reaching that point required more than a model swap. The team rebuilt its core creation experience around an LLM-native data model, aligning to coding principles and frameworks like Tailwind that Claude performs well on, so the agent could make visual decisions independently.

For Jaleh Rezaei, CEO and Co-founder of Mutiny, the upgrade was an inflection point. “Once we put in Opus, the product worked,” she said. “It enabled us to have a public launch.”

Three agents, one brand

Mutiny’s architecture splits the work across three specialized agents, each powered by Claude Opus 4.7. The Brand Agent operates against a live browser to understand a customer’s website and build a taxonomy of their visual identity: fonts, button styles, color palettes, spacing, and what Mathew called “the feel of the brand.” The team’s goal was “to make it so anybody could onboard to Mutiny and within minutes create something in their brand,” he said.

The Research Agent and Creative Agent work in tandem. When a sales rep wants to build a pitch deck for a specific prospect, the Creative Agent dispatches the Research Agent to pull context from CRM data, past call transcripts, and previous interactions. That research flows back into the Creative Agent’s context alongside the brand taxonomy, and the result is an asset that is visually on-brand and tailored to the prospect’s specific priorities.

Customer feedback reflects the difference. “When they see our product, they’re like, this is something I’m proud to put in front of my customer,” Rezaei said.

The architecture also emphasizes human-agent collaboration. “Everything the agent generates is a hundred percent editable in the browser. It can stream in real time, and it’s fully multiplayer,” Mathew noted. “You can have multiple people and agents working together in the same workspace.”

“Being able to one-shot assets in your visual language is what opens up the next level of automation.”
Nikhil Mathew Co-founder and CTO, Mutiny

The outcome

3x design satisfaction

Since making Claude Opus the default model in late January 2026, Mutiny has measured a 3x improvement in design satisfaction through in-app asset quality ratings. In early customer surveys, users say the product is 4.5x faster for creating sales assets. Nine out of 10 sales reps also said Mutiny gives them an edge in competitive deals. Every respondent rated Mutiny’s design quality as meeting or exceeding the bar set by their own designers.

The product quality translated directly into business traction: since launch, Mutiny’s monthly recurring revenue (MRR) has grown 120% week over week. “Opus is what allowed us to connect all of those dots,” Mathew added. “Being able to one-shot assets in your visual language is what opens up the next level of automation.”

That next step is proactive preparation: generating the right materials before the rep even opens the app. “The next piece is to actually create those for you automatically,” Mathew added, “so that they’re just prepared for you when you need them.”

“Once we put in Opus, the product worked. It enabled us to have a public launch.”
Jaleh Rezaei CEO and Co-founder, Mutiny