Case Study

MVB Bank gives its teams 87,000 hours back with Claude

Industry:
Financial services
Company size:
Small
Location:
North America

87,000

annualized hours saved across 37 digital workers

30 min

for a loan operations task, human review included, down from 6 hrs

Founded in 1999, MVB Bank powers fintech solutions in payments, card issuance, sponsorship lending and online gaming programs for fintech companies nationwide, while providing traditional retail and commercial banking services in its established markets. With Claude, it builds reusable “digital workers” that take on the bank’s routine manual work.

With Claude, MVB Bank achieves:

  • 87,000 annualized hours saved across 37 digital workers, 30 of them built on Claude
  • A loan operations workflow cut from 6 hours to 30 minutes with a 99% accuracy rate
  • Process improvement reviews cut from 40 hours to 2

The challenge

Manual work behind every process

MVB operates in a highly regulated industry where nearly every process requires extensive documentation that someone must read, check and record. In loan operations, staff worked through loan files by hand, pulling out the figures each process needs and keying them into the bank’s systems. Every hour spent doing data entry was one an experienced banker wasn’t spending on customers or harder problems. Every figure had to be right or the bank risked questions from regulators.

Third-party tools could automate the work, but they’d force business lines to adapt to the tool and add another vendor for a regulated bank to govern. MVB built in-house instead, so it could shape each solution around its own workflows and keep governance under its direct control.

The solution

Governance first, then Claude

Building in-house meant MVB had to trust the results, so Joel Hawks, SVP of AI, Automation, and Data, started by rebuilding the bank’s cloud and data infrastructure. AI is only as reliable as the data behind it, and clean, monitored data lets the bank catch errors early and add automation without adding risk.

The team then worked with Information Security to put governance in place before the first build. A person is always in the loop when AI is involved. Each digital worker has a confidence threshold, set through testing, and any result that falls short goes to a person for review. Those safeguards cover the model’s output, but the team also built protections for what goes in. “We take protecting our customers’ data very seriously, which is why information is anonymized before it ever reaches the model,” said Hawks.

The model had to fit those controls. MVB chose Claude because Anthropic’s approach to safety matches the oversight a regulated bank works under. “We were confident we could use Claude to deliver a return while keeping compliance and stewardship of our clients’ information at the center of everything we build,” Hawks explained.

MVB tested several AI models on that work. “Claude handles natural language remarkably well, far better than the other models we tested,” Hawks noted. “Banks work with complex documents every day, from loan files to regulations and policies, and Claude breaks them down into relevant summaries our teams can act on.”

Digital workers, built once and reused

MVB’s first digital worker, built for loan operations, was a standalone tool for a single process. The team found that about 80% of the technical work is the same from one process to the next, so it rebuilt its document-reading digital worker on Claude to be reused and governed the same way wherever it runs.

Given a loan file in any digital format, the digital worker finds the information the process needs, even when the document labels it differently. If its confidence falls below the threshold, a person checks the result before anything moves. A robotic process automation (RPA) worker then enters the data into the bank’s system, and a person reviews the output. Because the hardest step, reading the document, is already built and governed, each new process starts from a worker the bank trusts.

That reuse depends on knowing where an existing worker fits, so MVB built a second digital worker to find it. It guides a team through mapping its process, spots where the process can improve and recommends solutions from the technology and digital workers MVB already has. Claude handles only the steps that call for judgment, such as working out what a document means, while RPA and other established tools carry out the routine steps, so AI is used only where it is needed.

“We take protecting our customers’ data very seriously, which is why information is anonymized before it ever reaches the model,”
Joel Hawks SVP of AI, Automation, and Data, MVB Bank

The outcome

87,000 hours back to the business

MVB’s 37 digital workers now save 87,000 hours a year. In loan operations, a task that took 6 hours takes 30 minutes, with a person still reviewing the result. Process reviews that took 40 hours take 2, so each new automation starts sooner and builds on assets the bank already governs. Those hours go back to employees for more complex work and for the customers they serve.

Teams have identified more than 130 use cases, from an internal knowledge assistant to further operational automations. “We think like a technology company that happens to be a bank,” said Mike Giorgio, COO and CIO at MVB Bank. “AI is how we build for what’s next, and our teams are already shaping it.” Larry F. Mazza, MVB’s CEO and President, ties the work to the bank’s values. “At MVB, one of our core values is being adaptive,” he said. “We see a lot of future upside from an operating leverage and cost management perspective going forward, given where we are in our AI journey.”

“Claude handles natural language remarkably well, far better than the other models we tested,”
Joel Hawks SVP of AI, Automation, and Data, MVB Bank