Case study | Claude Platform

n8n turns natural language into workflow automations with Claude

Industry:
Software
Company size:
Medium
Product:
Claude Platform
Location:
EMEA

2 months

From concept to first production of the AI Workflow Builder, powered by Claude

Cuts 80% of the work

out of building a workflow, leaving engineers to handle the final refinements

Claude Code

Anthropic's agentic coding tool. Claude Code understands your codebase, edits files, runs commands, and helps you ship faster.

Read more
Claude Platform
Claude Platform

Use the Claude API to create new user experiences, products, and ways to work with the most advanced AI models on the market.

Read more

n8n empowers technical teams to build, orchestrate, and deploy reliable AI workflows and agents, combining the speed of a visual builder with the flexibility of custom code. Their platform has earned more than 170,000 GitHub stars, putting it in the top 50 projects of all time, and customers span from solo founders to Fortune 100 companies.

With Claude, n8n:

  • Built its AI Workflow Builder product on Claude in two months from concept to production, with the architecture since evolving into a multi-agent system with specialized agents managing different tasks
  • Developed a chat-based workflow creator and debugger that replaces the two-tab workflow of switching between an LLM and the n8n interface
  • Cuts 80% of the work out of building a workflow, leaving engineers to handle the final refinements
  • Built reliable function calling for complex multi-step workflow assembly, with Claude performing best among other models for precise instruction following

The challenge: Getting a model to generate a precise structured format

Before n8n built its AI Workflow Builder, many users had a familiar two-tab setup: n8n on one side, a chat-based LLM on the other. They’d describe what they wanted to automate, copy a suggested workflow, paste it into n8n, hit an error, and repeat. It worked, but the external model lacked context about what was actually happening inside the tool.

n8n had been shipping AI features since 2023. But the next step was more ambitious: what if building a workflow felt like having a conversation?

The challenge was structural. An n8n workflow is a precise object: nodes that need to be found, connected in a specific order, and configured with the right parameters. The team’s first approach was to have the model generate the workflow’s underlying JSON directly. ā€œThat turned out to be quite a big challenge for models,ā€ said JP van Oosten, Engineering Manager of n8n’s AI team. Generating a complete workflow in one shot required the model to understand the full schema, all node definitions, and all connection logic simultaneously. ā€œThese models haven’t seen more than maybe 10,000 n8n workflows, compared toĀ millions of TypeScript code files,ā€ van Oosten said.

Selecting Claude for precise instruction following

To solve the JSON generation problem, the team shifted to a tool-based architecture where Claude adds nodes one at a time, connects them, and configures them through discrete function calls. This played to the model’s strengths and made the process, as van Oosten described it, ā€œmuch more digestible for the model.ā€

The team evaluated multiple models. Claude stood out in particular for instruction following. Other models either over-relied on function calls or ignored them entirely. Claude sat in what the team called a ā€œsweet spotā€: consistently following instructions while using tools as intended.

ā€œLatency and quality were really good,ā€ said Oleg Ivaniv, Lead Engineer on the AI Workflow Builder. ā€œWorkflows can be a bit of a challenge to understand.ā€

Claude’s documentation also helped with specifics like prompt caching, and Anthropic’s team reviewed n8n’s implementation to ensure the launch went smoothly from a rate-limiting perspective. The first iteration of the AI Workflow Builder took roughly two months from concept to production.

The results: How n8n assembles workflows through conversation

The AI Workflow Builder gives n8n users something familiar, a chat interface, to do something that used to require understanding node types, connection logic, and configuration options. Users describe what they want to automate, and Claude figures out which pieces to assemble and how. The first generation of a workflow typically takes three minutes instead of the usual 10-30 minutes it takes to build one manually.

ā€œTool calling is top-notch in Claude, as well as its coding capabilities,ā€ van Oosten said. ā€œThese are essential to our approach in the AI Workflow Builder.ā€

The clearest before-and-after is the two-tab experience. Users who previously moved back and forth between n8n and an external LLM now have that conversation inside the product. The AI Workflow Builder has context about what’s actually happening in their workflow, which makes errors more diagnosable and suggestions more relevant. ā€œClaude has enabled us to provide a familiar chat-based interface to go from idea to fully functional workflows,ā€ van Oosten said.

Since launch, the architecture has evolved into a multi-agent system where specialized agents manage different parts of the workflow creation process. The team’s prompts are now heavily tailored to Claude Sonnet 4.5, and early experiments with a code-based approach, where Claude generates code rather than making tool calls, have shown promising results with more capable models.

For experienced users, the value is speed. The AI Workflow Builder delivers roughly 80% of a target workflow without manual assembly, so engineers can focus on refinement rather than construction. For first-time users, the value is different. n8n has thousands of templates, but its strength is flexibility, and many users choose the platform for unique use cases that templates don’t cover. The AI Workflow Builder gives them a starting point. ā€œIt helps first-time users get over that initial mental hump of ā€˜I don’t know what I don’t know,ā€™ā€ said Ophir Prusak, from the Product Marketing team.

The same interface also helps users debug: when a workflow breaks, they can describe the problem and get help fixing it, rather than relying purely on documentation or community forums. The team recently saw this play out internally when the AI Workflow Builder assembled a complex workflow for tracking engineering progress. It correctly used multiple form nodes on the first attempt, a result van Oosten attributed to the team’s ongoing work on optimizing prompts for specific node types.

Future use cases

Looking ahead, the team is exploring whether building node-by-node or subgraph-by-subgraph, mirroring how experienced users actually construct automations, might offer a tighter feedback loop during the creation process. The current version presents a completed workflow at the end; a more incremental approach could let users shape it as it takes form.

n8n is continuing to expand the AI Workflow Builder’s capabilities and deepen its work with Claude. The multi-agent architecture opens up new possibilities for handling increasingly complex automation requests, and the team’s experiments with code-based generation suggest further quality improvements ahead.

ā€œThe AI Workflow Builder allows us to lower the bar to entry for users to start building with n8n,ā€ van Oosten said, ā€œbut also allows more technical users to iterate faster on their ideas.ā€

ā€

ā€

ā€

ā€œTool calling is top-notch in Claude, as well as its coding capabilities.ā€
JP van OostenAI Engineering Manager, n8n