Case study | Claude

National Domestic Workers Alliance helps domestic workers advocate for better pay with Claude

Industry:
Beneficial Deployments
Company size:
Small
Product:
Claude for Nonprofits
Location:
North America

93% of beta testers took action

on Ask Aya’s advice

25% of beta testers negotiated

a pay increase

Founded 19 years ago, the National Domestic Workers Alliance works for the respect, recognition, and rights of nannies, house cleaners, and home care workers. The organization has built a community of roughly 400,000 workers within a workforce the Economic Policy Institute estimates at 2.2 million people, most of them women and many of them immigrants. Ask Aya, its AI support tool built on Claude, helps to bring the collective wisdom of that movement to a worker facing a hard workplace moment alone.

With Claude, the National Domestic Workers Alliance equipped domestic workers to:

  • Act on real-time guidance: 93% of beta testers applied Ask Aya’s advice
  • Negotiate higher pay: 25% secured a pay increase during the beta
  • Feel more in control: 61% reported more influence over their pay
  • Approach conflict prepared: 50% felt more ready to resolve disputes with employers
  • Get help in English or Spanish, at any hour
  • Reach a trusted human expert for high-stakes questions through a built-in handoff

The challenge

Advocating alone, behind closed doors

A domestic worker is usually the only worker in their workplace. There is no HR department, no manager to escalate to, and no coworkers to compare notes with. “You’re really on your own to negotiate,” said Ai-jen Poo, president and co-founder of the National Domestic Workers Alliance. For decades, domestic work sat outside many of the basic labor protections most workers take for granted, like minimum wage and social security. Some of this has changed, but enforcing those protections, or negotiating for anything beyond the legal minimum, still falls to each individual worker.

The stakes are high and personal. “Every time you’re asking for something, you are risking potentially losing your job,” Poo said, describing a “wild west” with no clear work agreements and little job security. The cost is paid quietly: workers go in sick rather than ask for paid time off, or miss a child’s school event rather than risk the conversation. NDWA had spent decades building a response to this: know-your-rights trainings, sample contracts, one-on-one guidance. But that collective wisdom can’t always reach a worker at the moment they need it most, alone and unsure, often late at night.

Q&A: National Domestic Workers Alliance
Q&A: National Domestic Workers Alliance

Read the interview with co-founder Ai-jen Poo to see how they use Claude for Nonprofits.

Read more

The solution

An AI platform chosen by workers

Chief Strategy and Impact Officer Alistair Stephenson says that Ask Aya, “turns the collective wisdom of thousands of domestic workers into something a worker can access and hold in her hand.” Getting there started not with technology but with the workers. NDWA asked 1,000 of them what problem to solve, and whether AI should be involved at all. “We weren’t even sure it was going to be AI in the beginning,” Poo said. In 2024, members from the organization’s home care council traveled to San Francisco to meet with technology companies, then brought their findings back to a national assembly that ratified a set of core principles. “One principle was simply: AI must enhance and not degrade the quality of work,” Stephenson said. “Human-centered care must be at the heart of everything.” The principles also required that the tool protect worker privacy, stay opt-in, and remain worker-governed.

Worker governance runs through the whole organization. NDWA runs elected leadership councils for its three main sectors: nannies, cleaners, and home care workers, plus an AI working group that meets with the product team monthly to weigh in on design decisions and content accuracy. The team stresses that the councils are not a feedback afterthought. “My bosses are all domestic workers, and elected from our affiliates,” Poo said. “If they say no AI, it’s no AI.” Workers chose the name and the logo and helped design and vet the product through the same board and council structures NDWA uses for its policy work. Stephenson has a name for the approach: “Dignity-driven AI is the type of AI that serves the people most affected by technology, and where those people aren’t treated as an afterthought or a focus group,” he said.

Why Claude: An emphasis on privacy

Anthropic’s public emphasis on safety, Stephenson said, was “our entryway into the conversation.” From there, the deciding factor was privacy. For a workforce that includes vulnerable communities, the security of user data was the first thing the team evaluated in choosing a model.

NDWA used Claude to create privacy-conscious features when designing Ask Aya. This included a zero-data retention agreement with Anthropic and NDWA building systems to anonymize and aggregate conversations, allowing NDWA to track themes while respecting its users’ privacy. For Poo, the tradeoff was obvious. Worker organizations are “one of the last institutions that working people actually do trust,” she said, “and so it’s worth not having that data, because it’s worth more than anything.”

Beyond privacy, the team evaluated each candidate model provider continuously for accuracy, for a tone that sounds like NDWA’s own organizers, and for cultural fluency across English and Spanish. Ask Aya routes queries, evaluations, and monitoring across Claude Opus, Sonnet, and Haiku depending on the complexity of the question, keeping the architecture model-agnostic while managing cost.

The hardest evaluation work is the tool’s behavior in high-stakes moments. The NDWA team built guardrails so Ask Aya does not stray into the unauthorized practice of law or sensitive immigration questions, referring workers instead to attorneys, local affiliates, or NDWA’s fully staffed worker experience team. “Ask Aya knows the nuances of these cases,” Liibbe said. “We are legitimately getting in contact with people based on those referrals.” A tool like this can look simple, she said, but “building a durable digital product that’s embedded in an organization, connected to the rest of the human-centered ecosystem, and verifiably providing accurate and helpful information is much harder.”

Nonprofits
Nonprofits

Turn limited resources into lasting impact. Generate grant proposals, track program outcomes, and free your team to focus on serving your community.

Read more
“Almost half of our beta testers came into testing very skeptical of AI, and 50% left feeling more comfortable using Ask Aya than any other chatbot.”
Laura LiibbeSenior Director of Product, National Domestic Workers Alliance

The outcome

Negotiated raises and confident requests

In a beta with 35 English and Spanish-speaking domestic workers, 93% applied the advice Ask Aya gave them and 25% negotiated an increase in their pay. Another 61% said they felt more influence over their pay, and 50% felt more prepared to resolve conflicts with an employer. Workers come to Ask Aya with concrete asks: how to request time off for a daughter’s birthday, how to draft a raise request, or how to write a message to an employer in English when their first language is Spanish.

Trust shows up in the numbers too. “Almost half of our beta testers came into testing very skeptical of AI,” Liibbe said, “and 50% left feeling more comfortable using Ask Aya than any other chatbot. Out of the participants who expressed low trust in AI, 93% took concrete workplace action after using Ask Aya.” Ask Aya launched in March 2026 and now has about 2,200 users, with a larger rollout planned. The goal for NDWA is reaching 10% of the 2.2 million domestic workers with Ask Aya.

For NDWA, Ask Aya is a door into something larger than any single negotiation. “There is a level of empowerment that can be achieved individually and supported by technology,” Poo said. “But there is a different level of impact that can be achieved in community.” According to Poo, “that is the promise of dignity-driven AI: technology built with workers, governed by workers, and connected to the trusted support systems that help some of the most vulnerable workers in our economy build dignity, security, and voice.”

“That is the promise of dignity-driven AI: technology built with workers, governed by workers, and connected to the trusted support systems that help some of the most vulnerable workers.”
Ai-jen Poo Co-founder and President, National Domestic Workers Alliance