Q&A | Claude

Building dignity-driven AI: A conversation with the National Domestic Workers Alliance

Try Claude
Contact sales
Industry:
Beneficial Deployments
Company size:
Small
Location:
North America
93% of beta testers acted on Ask Aya's advice
and 25% negotiated increases in compensation
Worker-governed by design
Elected councils of nannies, cleaners, and home care workers shape product decisions monthly
Case Study

National Domestic Workers Alliance helps domestic workers advocate for better pay with Claude

Read more
Case Study
Next

National Domestic Workers Alliance helps domestic workers advocate for better pay with Claude

Video caption
Next
Case Study

National Domestic Workers Alliance helps domestic workers advocate for better pay with Claude

Prev
Next

The National Domestic Workers Alliance represents nannies, house cleaners, and home care workers. The workforce is an estimated 2.2 million people who often work in isolation, with no HR department and few of the protections other workers take for granted. To bring decades of organizing and rights knowledge to workers at the moment they need it, NDWA built Ask Aya, an AI support tool built on Claude and governed by the workers it serves. Anthropic spoke with Co-founder and President Ai-jen Poo, Chief Strategy and Impact Officer Alistair Stephenson, and senior director of product Laura Liibbe about worker governance, designing for privacy, and what NDWA has defined as dignity-driven AI.

Anthropic: Domestic work is often described as invisible. What makes this workforce so hard to reach, and what is Ask Aya built to do for them?

Ai-jen Poo, National Domestic Workers Alliance: Our organization was founded to uplift the dignity and value of the workforce that works inside our homes, providing caregiving and cleaning as nannies, house cleaners, and home care workers. It's the work that makes all other work possible, and it's also some of the most undervalued and insecure work in our entire economy. You could go into any neighborhood and not know which homes are also workplaces. There's no list, no registry. So much happens behind closed doors in isolation, and nobody knows you're working there except you and your boss. That level of invisibility really defines the workforce, and it defines the challenge of improving working conditions and organizing, which is why technology has been such a powerful tool for us. Against the backdrop of crushing care worker shortages across the United States, good quality jobs really matter. 

Alistair Stephenson, National Domestic Workers Alliance:  Ask Aya is NDWA's AI support system, built by and for domestic workers. It exists to help a nanny, a cleaner, or a home care worker navigate a hard workplace moment and self-advocate when they are alone, unsure, or afraid to ask someone else.

AI raises real risks for a community already worried about surveillance. How did you decide it was the right tool rather than the wrong one?

Stephenson: We gathered a cohort of members from our home care council and visited San Francisco nearly two years ago to meet with technology leaders. We came prepared with questions about the intersection of AI and domestic work. What are the opportunities? What are the harms? We went through a robust process of research, worker organizing, and governance just to get to the question, let alone presuppose AI as some kind of silver bullet. What came out of it was a set of core principles we ratified at our national assembly: AI must enhance and not degrade the quality of work; human-centered care has to stay at the heart of everything. It must protect worker privacy, it has to be opt-in, and it has to be worker-governed.

"My bosses are all domestic workers, elected from our affiliates. If they say no AI, it's no AI. "
Ai-jen Poo
Co-founder and President, National Domestic Workers Alliance

You say Ask Aya is worker-governed. What does that look like day to day?

Stephenson: We have leadership across each of the three main sectors that make up the domestic workforce: a council for nannies, a council for cleaners, and a council for home care workers, each made up of elected representatives from our workers across the country. All of them participate in an AI working group. Those leadership spaces are incredibly alive. It's not a feedback afterthought, and it's not a group we send the PDF off to. They're baked into our working cycles to create an AI product that supports their needs. 

Poo: My bosses are all domestic workers, elected from our affiliates. If they say no AI, it's no AI. The council members are elected from our membership, so you actually have to run to represent the broader group of workers. And our board of directors is also elected from our membership. We went through a discovery process with a thousand workers to hone in on the problem we wanted to solve. We weren't even sure our solution was going to even be AI in the beginning. Workers helped shape the questions we tested, picked the logo and name, and trained the AI from the beginning. 

Privacy was your first design constraint. Walk us through the choices, and the tradeoffs.

Laura Liibbe, National Domestic Workers Alliance: Once our governance said yes to exploring AI, we first explored the privacy and security of user data. We have a zero data retention policy with Anthropic. As an organization, we delete user conversation data after seven days. We also practice data minimization, so we're not collecting information like legal status that we don't need, and we built admin role limitations into the foundation of our platform for Ask Aya. As a nonprofit, losing that data after seven days can be significant for any kind of impact analysis. We've had to get creative by anonymizing and aggregating conversations, as well as doing weekly monitoring to pull out themes and key impact indicators. But it's worth it to protect workers’ data.

Poo: A big problem in our country right now is trust: trust of institutions, of government, of politics. Worker organizations like ours are one of the last institutions that working people actually do trust, and that trust is everything to us. So it's worth not having that data, because that trust is worth more than anything.

You've coined a phrase for your approach, "dignity-driven AI." What do you mean by it?

Stephenson: For us, dignity-driven AI starts with a different question: not “What can this technology automate?” but “Whose life and work can this improve, and who gets to decide?”

Domestic work and care work are not usually the first jobs people think about when they talk about AI disruption. But they should be. Care is one of the fastest-growing and most essential sectors of our economy, and it depends on the human relationships, trust, judgment, and dignity that AI cannot replace. So dignity-driven AI means using technology to strengthen workers, support human connection, expand worker voice, and improve the quality of work.

That is why worker governance is central to Ask Aya. Workers help set the red lines, test the responses, shape the tone, and decide whether the tool is useful in the real moments they face on the job. This is part of a bigger question about the social contract in the AI era: whether technology will concentrate power and devalue human labor, or help us build more dignity, security, and voice into the jobs of the future. Ask Aya is our answer: AI that helps a worker feel more prepared, less alone, and more connected to a broader community that has her back.

How does Ask Aya handle questions that shouldn't be answered by AI at all?

Liibbe: This is where guardrails come in, and it's one of the biggest topics we discuss with our council from the product side: what can we address with really solid information, and where does it need to be a human? For example, we make sure Ask Aya isn't giving significant input when someone might need an attorney. On immigration, we've carefully guard-railed what Ask Aya answers and instead refer people to human entities we trust. We have a fully staffed worker experience team. So when someone reaches a point in a high-stakes situation, Ask Aya can say in the chat, ‘this is a referral, but also contact our team for 1:1 help.’ We connect with the individuals based on those referrals.

You talk with a lot of nonprofits deploying AI. What do they underestimate?

Liibbe: It can look easy to scale this kind of impact work, like you just use AI to solve the problem. But building a durable digital product that's embedded in an organization, connected to the rest of a human-centered ecosystem, and verifiably providing accurate and helpful information is much harder. It's a deep process that involves human capacity, subject matter expertise, trust, and building in real internal processes. There's so much work to make it verifiably trustworthy. Evaluating your AI platform’s quality is so important. It can feel like an afterthought, and it needs to be central.

Nonprofits

Turn limited resources into lasting impact. Generate grant proposals, track program outcomes, and free your team to focus on serving your community.

Read more
Nonprofits
Next

Turn limited resources into lasting impact. Generate grant proposals, track program outcomes, and free your team to focus on serving your community.

Video caption
Next
Nonprofits

Turn limited resources into lasting impact. Generate grant proposals, track program outcomes, and free your team to focus on serving your community.

"On immigration, we've carefully guard-railed what Ask Aya answers and instead refer people to human entities we trust."
Laura Liibbe
Senior Director of Product, National Domestic Workers Alliance

What's next for Ask Aya?

Stephenson: Our immediate focus is growing toward our goal of bringing 10% of the 2.2 million domestic workers in the U.S. into Ask Aya in the next 36 months.

We are exploring a broader set of features that directly benefit care workers in the day-to-day reality of their work, including tools for documenting hours, understanding pay, preparing for hard conversations, contracts, benefits navigation, career growth, and on-the-job decision support. Done safely and responsibly, Ask Aya can also help us understand the patterns workers are facing across the economy in ways that strengthen our campaigns, policy work, and standards-setting without compromising individual worker privacy. The future of Ask Aya is both individual and collective: helping one worker in one hard moment, and helping the workforce as a whole build more power. 

Looking beyond domestic workers, Ask Aya is increasingly being recognized as a pilot for what's possible when AI is built to serve working people. We are already being approached by other industries and workforce communities asking us to help replicate this model for their workers. 

You talk about wanting to help workers beyond negotiating. What's the bigger goal?

Poo: There's a different level of impact that can be achieved in community. Being connected to a collective voice for your workforce leads to a different outcome for you individually and for the whole workforce than what you can negotiate on your own. Anybody can get information. It's about what that information leads you to, and what we're trying to lead people to is each other.

Next

Video caption
Next

Prev
Next