Q & A | Claude Platform

A conversation with Puneet Mehta and Justin Wexler about how Netomi is enabling the agentic web with Claude

Industry:
Software
Company size:
Medium
Product:
Claude Platform
Location:
North America

Sub-second adaptation

of the digital experience to each customer’s activity as they browse

Less than 10% of the cost

to adapt a full website in real time, compared with running every interaction through a frontier model live

Netomi builds the AI that large enterprises use to help their customers online. For years that meant the chat assistant on an airline’s or a retailer’s website, which reaches only a small share of the people who visit. With ADX Studio, its new Agentic Digital Experience product, Netomi enables the whole site to adapt to each customer as they browse while staying inside the brand’s policies. Claude powers Cortex, the interface digital teams use to set their objectives, and enables it to reason through much of each brand’s context in advance, which is what makes this practical at the scale of the web.

We spoke with Puneet Mehta, Founder and CEO of Netomi, and Justin Wexler, President of Netomi, about why the chat window falls short, how Netomi made frontier reasoning fast and affordable enough to run across a whole website, and what changes for the teams that run a brand’s digital experience.

Let’s start with the basics. What does Netomi do, and how has that changed?

Puneet Mehta: Our ambition is to make a brand’s entire digital presence intelligent. A global enterprise knows a great deal about its customers and its business, yet most websites are still built around pages and journeys that someone decided long before the customer arrived.

We’ve spent years bringing customer-facing AI into some of the world’s largest enterprises, and conversation was the first place customers met it. Our recent technical breakthroughs make it possible for frontier reasoning to run continuously across the whole digital experience, at the speed and scale of the web. We call this new category Agentic Digital Experience, or ADX. With ADX Studio, the enterprise sets the direction, and the experience takes shape around each customer as they explore.

Before we get into how it works, why did you build on Claude, and which models are you using?

Puneet Mehta: When a brand’s digital experience can reason, the way its teams manage it has to change. They can’t design every variation in advance, and they also can’t give frontier AI unlimited discretion over a global brand. So we built Cortex, the Claude-powered interface in ADX Studio.

In Cortex, teams describe their business objectives in natural language, and Claude reasons through them against the brand’s products, policies, and competing priorities. Teams can then simulate how the experience would unfold for customers in different circumstances before anything goes live.

That takes sophisticated reasoning, which is why we chose Claude. We evaluated five frontier models in Cortex, and Claude Fable 5.2 came out ahead on the measures we care about most, which are reliability, accuracy, safety, and quality. Claude Opus 5.5 also performed strongly, with attractive speed and economics compared with our existing models. We’re working toward making Fable the default for Cortex’s most demanding reasoning.

Can you make that concrete? What does a digital team actually do in Cortex?

Justin Wexler: Imagine a retailer that wants more repeat purchases without driving up returns or hurting customer satisfaction. Those goals can pull against each other. In Cortex, the team describes its priorities in natural language, and Claude reasons through the trade-offs using everything we know about the brand’s products, policies, and customers.

A returning customer might see an easy way to reorder something they buy regularly, while someone who just bought that product wouldn’t be prompted to buy it again. As the visit unfolds, ADX uses multi-objective optimization to balance the chance of an immediate purchase against its effect on returns, customer satisfaction, and the longer-term relationship.

In our Experience Simulator, teams can watch how ADX responds to synthetic customers with different histories, goals, and circumstances. They refine their objectives and policies before deployment, then measure the live experience against them. The team directs the outcomes it cares about without having to script every possible customer journey.

You’ve spent years building chat assistants. What’s wrong with the chat window?

Justin Wexler: Most of the industry has pointed frontier intelligence at the chatbot. You can call it a concierge or an AI agent, but it’s still a small part of the digital experience. A traveler can spend twenty minutes comparing flights, connections, and seats, then open a chatbot and get asked, “How can I help?” They’ve been showing the airline what matters to them the whole time, and the chatbot starts the conversation as though none of that happened.

That’s the limit of turn-based AI. It waits for a question and tries to complete a task, but a digital experience is a scene that keeps changing, with many signals and decisions happening at once. Our stream-based agentic system follows the experience as it unfolds and adapts it in real time. Turn-based AI is task-oriented. Stream-based AI is scene-aware.

We work with the two largest airlines in the world. For one of them, we handle about 6.4 million chat visits a year, compared with more than 2.2 billion visits across its digital experiences. Why limit frontier intelligence to a corner of the website when it could shape the whole experience?

If the customer isn’t typing anything, how does the site know what they need?

Puneet Mehta: Customers show a lot about what they’re trying to do without typing a word. We draw on three sources of context, which are what’s happening in the world, what the brand already knows about the customer, and how they behave during the visit. Is a traveler comparing the same two itineraries again and again? Are they spending more time on seat availability than on ticket prices? Those signals tell us something about what matters to them.

Working within each brand’s privacy and consent policies, we bring those signals together and keep refining our picture of the customer’s circumstances as the visit goes on.

When something is genuinely ambiguous, the AI can ask a quick question right there in the experience. Conversation is very powerful in those moments. It just shouldn’t require the customer to leave the experience and explain everything from scratch.

“Much of what a model needs to understand about a brand stays the same from one customer to the next, so why reason through it billions of times?”
Puneet Mehta Founder and CEO, Netomi

Why not just run a frontier model on every page view?

Puneet Mehta: Because the latency and economics of frontier models weren’t designed for continuous reasoning at the speed and scale of the web. We’re bringing ADX to one of the largest banks in the world, and its website alone receives more than 10 billion visits a year. Every visit produces a steady stream of signals as customers explore and compare options. To keep the experience fast and efficient at that scale, we optimized when and how a frontier model reasons, so it isn’t working through the bank’s entire business context every time something changes.

That meant rethinking the architecture, and three new technologies work together.

The first is our stream-based agentic runtime, which keeps interpreting the scene, including what the customer is doing, which elements are on screen, and how they relate to one another. That lets it adapt content, offers, and layout together as circumstances change.

The second is our digital world model, a structured graph of the brand’s products, content, policies, and actions and the relationships between them, so every page and interaction is understood in the context of the whole brand.

The third is primed reasoning. Much of what a model needs to understand about a brand stays the same from one customer to the next, so why reason through it billions of times? Claude Fable 5.2 is among the models we use to work through much of that complexity in advance, and the conclusions are kept in the digital world model. One brand we work with has about 4,000 products, for example, and that reasoning happens once, then again when a new product comes in. The runtime draws on that prepared work as customers browse and saves live reasoning for what’s actually changing.

These three together deliver sub-second adaptations of the digital experience at less than 10% of the cost of running the full website through a frontier model live.

How does this change the job of the people who run a brand’s website?

Justin Wexler: Today, digital teams spend much of their time designing pages, mapping customer journeys, and optimizing individual conversion points. They decide how customers should experience the brand long before those customers arrive.

When the experience itself can reason, that role changes. Teams define what the brand stands for, what it wants to achieve, and the trade-offs it’s willing to make. In Cortex, they direct that intelligence, explore how it behaves in different circumstances, and refine their priorities over time. As customers explore, ADX weighs competing priorities across marketing, commerce, and service and adapts the experience around them.

It might seem counterintuitive, but sometimes a sale is a bad thing. You win the moment, but if the customer returns the product and calls support, they might swear off the whole brand. Digital teams can now direct how the enterprise’s collective judgment shapes millions of individual customer relationships, with customer lifetime value as the main objective.

Last question. What does a brand’s website look like a few years from now?

Justin Wexler: I think the very idea of a website is going to change. For thirty years, the internet has been organized around pages, menus, and journeys that someone designed in advance. Why should every customer have to navigate the same experience?

Imagine something closer to stepping into a video game, a digital world that responds to what you’re doing, remembers what’s happened, and keeps evolving as you explore. Every customer has a unique experience, but they’re all interacting with the same brand, grounded in its knowledge, values, and policies. That’s what excites me about the agentic web. You’re entering a digital world that responds to you and draws on the knowledge and judgment of the entire enterprise.


“Every customer has a unique experience, but they’re all interacting with the same brand, grounded in its knowledge, values, and policies.”
Justin Wexler President, Netomi