Case study | Claude Platform

Nevis accelerates advisor productivity with Claude

Industry:
Financial services
Company size:
Small
Product:
Claude Platform
Location:
Europe

5+ hours per week

saved per advisor on administrative tasks

$50B+ in client assets

managed by wealth management firms using Nevis

Claude Code

Anthropic's agentic coding tool. Claude Code understands your codebase, edits files, runs commands, and helps you ship faster.

Read more (opens in new tab)

Nevis is an AI platform for wealth management that helps financial advisors automate administrative tasks end-to-end. The company serves some of the fastest-growing wealth management firms in the US, supporting Registered Independent Advisors who collectively manage more than $50 billion in client assets.

With Claude, Nevis Wealth:

  • Saves advisors 5+ hours per week on routine tasks, allowing them to potentially double their client capacity
  • Generates AI-powered meeting notes, follow-up tasks, and context-aware client emails automatically
  • Powers intelligent document search and analysis across client data and communications
  • Implemented production systems in days, with minimal engineering friction
  • Enables wealth management firms to scale operations while their teams focus on higher-value client service

The problem

It’s estimated financial advisors today spend up to 80% of their time on administrative work. Client data is scattered across multiple, siloed, outdated technology systems. Advisors spend hundreds of hours pulling data from one platform to another, managing CRM entries, drafting follow-up emails, and documenting meeting notes. This slows advisors down, limits firm growth, and ultimately restricts access to expert financial advice for millions of families.

“Each of our advisors spends 1-2 hours each day managing data input into our CRM. Then each member of our ops team spends 2-3 hours each day inputting that information into our custodial platform,” says Michael Dodds, President and Financial Advisor at Dodds Wealth. “Nevis is fixing that. It’s a strategic step forward for our growth.”

The founding team at Nevis saw this problem firsthand. Mark Swan (CEO), Philipp Burda (CPO), and Ivan Chalov (COO) were former executives at Revolut, where Burda led AI initiatives and observed the transformative potential for large language models to automate middle- and back-office operations in financial services. They left to build Nevis around a simple belief: AI will transform the part of financial services with the heaviest administrative burden and the greatest upside potential for automation.

Why Nevis chose Claude for mission-critical operations

Nevis selected Opus 4.5 and Haiku 4.5 because the models consistently deliver the best combination of accuracy, speed, and reliability for financial services. In testing, Claude demonstrated materially lower hallucination rates and tighter adherence to complex, multi-step instructions than comparable models. Claude’s ability to process entire meeting transcripts in a single request eliminated the error-prone chunking required with other models they evaluated. For a platform that handles sensitive client data and produces work that advisors rely on to manage millions of dollars, these qualities are non-negotiable.

“The type of work our AI agents perform requires a combination of strong logical reasoning capabilities and deep finance domain expertise,” says Burda “Anthropic’s models excel at both, so we were not surprised to see them outperform other models on our internal, tailor-made evaluations. We have developed and are using a targeted set of synthetic evaluation datasets that closely approximate financial advisers’ day-to-day tasks and processes. We use Claude models in our production agentic pipelines and are very satisfied with the quality of work they deliver for our users.”

Building an AI-first platform for wealth management

Claude powers several core workflows within the Nevis platform. AI Meeting Agents create transcripts, correct speech-to-text errors, and generate client meeting summaries and notes. Smart Tasks automatically creates complete task items with titles, subtasks, descriptions, and assignees. Smart Emails drafts context-aware communications that understand meeting history and adapt to each advisor’s writing style.

Implementation was remarkably fast. Nevis had Claude powering real operations within days. The team uses Pydantic AI for their meeting intelligence products, which made integration straightforward. For search and document analysis, they work directly with the Anthropic API through the Python module.

The impact on day-to-day work is immediate. “Wrapping up a meeting at 7pm used to mean I’d not be home before 8pm, as my wife will testify,” says a financial advisor at United Capital. “Now, I can close my laptop and know that Nevis has my back: all my notes are there, my to-do list is up to date and there’s a recap email ready for me to review and send to my client.”

Nevis is also an AI-first company internally. The team uses Claude Code for rapid code generation, refactoring, and first-pass PR reviews. Claude models power internal meeting intelligence, RAG-based search across documentation and customer call notes, product spec drafting, and customer call preparation. With quasi-no-code tools like n8n, Nevis is now empowering their operations team with the same Claude APIs that developers use.

The outcome

Nevis expects the average advisor using the platform to save more than five hours per week. Over time, this should enable advisors to double the number of clients they can serve, going from 100 to more than 200 clients while maintaining the highest levels of service. For wealth management firms, this translates to the ability to grow assets under management while their operations teams focus on higher-value client service rather than routine data entry.

“We expect Nevis to eliminate thousands of hours of manual work across the firm,” says Dave Breslin, Executive Vice President at GC Wealth. “That will free up advisors to spend more time with clients and less time on routine operational tasks.”

Nevis’s implementation demonstrates that AI can address wealth management’s fundamental capacity challenge by eliminating the administrative burden that prevents advisors from doing what they do best. Their approach of starting with back-office automation and progressively moving toward client-facing applications offers a practical roadmap for firms navigating AI adoption.

Looking ahead, Nevis plans to bring AI closer to their end clients. The company started with back-office applications and has moved to the middle-office, where advisors and relationship managers interact with AI-powered tools for internal purposes. As they continue this journey, Nevis may soon expose end consumers to AI-powered experiences directly.

“As we scale, we expect Claude to power an increasing share of our platform, from meeting intelligence to agentic processes,” says Swan. “We see Claude powering some of our most advanced AI agents, enabling fully autonomous operational pipelines that support thousands of financial advisors across the US.”

“We see Claude powering some of our most advanced AI agents, enabling fully autonomous operational pipelines that support thousands of financial advisors across the US.”
Mark Swan CEO and Co-Founder, Nevis Wealth