Q&A | Claude Platform

How Notability built a study tool that improves with every Claude release

Industry:
Software
Company size:
Startup
Location:
North America

220 million quiz questions

answered by students in the past year

45% lower rate of user-flagged content issues

after upgrading to newer Claude models

Notability is a digital note-taking app where millions of students and professionals capture ideas through handwriting, typing, and audio recording. Notability Learn, the app’s AI study layer, uses Claude to turn a student’s own notes into flashcards, quizzes, and summaries.

With Claude, Notability:

  • Shipped the first version of Notability Learn in two months
  • Helped students answer 220 million quiz questions in the past year
  • Cut user reports of problem content by 45% by upgrading to newer Claude models
  • Created live Smart Notes that turn audio recordings into summaries, viewed more than 1 million times in the past year

The challenge

Notes that students never opened

When students take notes in a paper notebook, a doc, or an app, most of those notes are written once and never revisited. “Most notes students take are one touch: they create them and never view them again,” said Matt Todd, Senior Engineer at Notability. Studying has traditionally been the student’s own project: flashcards built by hand, or review material found online that may not match what they learned in class, while the notes that cover the exam topics sit untouched.

Students were already searching for a fix, bringing AI tools into their studying, and Notability saw the chance to close that loop where notes already lived. “It’s the perfect context to get ready for exams,” explained Marc Provost, Chief Product Officer at Notability. The goal was exam prep that asks nothing extra of students: nothing to assemble or organize beyond the notes they already had.

Education
Education

Trusted, responsible AI tools for students and educators, from personalized learning to research assistance.

Read more

The solution

Study materials generated from a student’s own notes

Notability designed Learn around a simple promise. “Notability Learn is like a personal trainer,” Provost said. “We wanted to make it easier for students to get ready for exams by removing as much friction as possible.” Delivering on that meant finding a model that could turn a note’s content into trustworthy study materials.

The gap between models showed up in the quiz questions themselves. “Claude performed much better than other models, for example, on generating questions that were accurate, challenging, and varied,” he said. Summarizing mattered just as much, since Learn also condenses long, complex material on a student’s behalf. “Claude’s ability to synthesize information is unmatched, enabling Notability to automatically take notes without missing a beat,” Provost added.

Learn turns those strengths into three kinds of study material, all of it written by Claude. Flashcards answered a years-long user request: ‘Through Claude we were able to finally generate powerful, useful flashcards from a user’s notes,” said Alison Wu, Product Manager at Notability. Multiple-choice quizzes come with an “Explain This” button, with Claude writing both the questions and the explanations behind it. Live Smart Notes allow a student who would rather listen to hit record, and Claude builds a structured summary from the recording in real time. “Students don’t have to worry about whether or not they remembered to write something down,” Wu added. “They can simply be present and listen.”

The first version of Learn shipped in two months, in time to anchor Notability’s back-to-school release in 2024. The integration went smoothly, Provost said, in part because “we used Claude itself to improve our prompts and fix issues.” The rest arrived in updates timed to new Claude releases: live Smart Notes, new quiz types, summaries, and takeaways in addition to steady gains in the quality of the materials.

Learn runs on Claude Haiku 4.5 through the Claude Platform, with quiz questions for Pro subscribers routed to Claude Sonnet 4.6. “We do a lot of qualitative evaluation of model output since there are so many different failure mechanisms,” Todd explained. “Our most important metric when evaluating a new model is user reports via our thumbs up/down buttons.” New models roll out slowly while the team watches perceived performance and builds confidence, and an internal evaluator runs on every release.

User reports have moved steadily in one direction: since Learn’s early releases, they have fallen from 33 per 10,000 questions to roughly 18, a drop of about 45%. “This is a good keystone indicator that user experience is improving with each new model,” Todd said.

Choosing the right Claude model
Choosing the right Claude model

Learn when to use Haiku, Sonnet, or Opus to get better results and stay inside your rate limit. A practical guide to picking the right Claude model.

“Claude performed much better than other models, for example, on generating questions that were accurate, challenging, and varied.”
Marc Provost, Chief Product Officer, Notability

The outcome

220 million questions answered

In the past year, students answered 220 million of Learn’s quiz questions, about 600,000 a day, and viewed its Smart Notes summaries more than 1 million times. Every question came directly from a student’s own notes. In April 2026 alone, roughly 273,000 students answered a study question, and the experiment is now a core part of how students use the app.

Notability’s analysis points to a deeper pattern: students who use Learn, viewing summaries and answering questions, stay with the app longer, and their quiz accuracy climbs the more they study with it. Learn users also spend 90% more time in Notability. In an April 2026 cohort, 85% of Learn users returned the following week against a 58% baseline, and 57% were still active at week eight versus 37% across all Notability users. “Students who reach for Learn are already more motivated than the average note-opener,” Todd added.

Beyond the student-facing product, Notability has put Claude to work internally with Claude Code and Claude Enterprise: shipping projects faster, creating advanced UX flows, and building internal dashboards to measure the impact of a campaign or release. “What used to live in one person’s head or a buried Slack thread now lives in one place that Claude reads and writes as naturally as we do,” Provost said.

Notability plans to continue investing in ways to make a student’s own material work harder for them. The team is building a study flow built on three pillars: memorizing with spaced-repetition flashcard decks, practicing with multiple-choice quizzes, and testing with an exam mode that mixes multiple-choice, fill-in-the-blank, true or false, and mix and match questions into one exam. “Imagine being able to ask a question and get an answer grounded in everything you’ve ever written or saved,” Wu said of a note-library chat the team is exploring. Provost’s longer-term vision is a fully agentic version of Learn: “We want to look at notes and previous quizzes to generate the most personalized next step, whether it’s a visualization to better explain a specific concept, a burst quiz to go over weaknesses, a quick two-minute explainer to review something on the go.”

Claude Enterprise
Claude Enterprise

Put Claude to work across your organization. Help everyone think deeper, do more, and build securely.

Read more
“What used to live in one person’s head or a buried Slack thread now lives in one place that Claude reads and writes as naturally as we do.”
Marc Provost, Chief Product Officer, Notability