Case study | Claude Managed Agents

Notion builds agent orchestration where teams and Claude collaborate on real work

Industry:
Software
Company size:
Large
Product:
Claude Managed Agents
Location:
North America

30+ concurrent agent tasks from a single task board

with Claude handling coding, artifact creation, and client deliverables

90% cost reduction with prompt caching

while cutting latency by up to 85%

Notion is a collaborative AI workspace where teams and agents work together, used by millions of people from individuals to Fortune 100 companies. Claude powers AI features across the product, helping users write, search, and automate data entry. Now Notion is also building agent orchestration with Claude Managed Agents, letting teams delegate real work, from coding to client deliverables, directly from their task boards.

With Claude, Notion:

  • Helps large enterprises like Osaka Gas reduce time spent searching for information by 35%
  • Reduced costs by 90% and latency by up to 85% with prompt caching
  • Saves customers like Remote an estimated 10 minutes per search across 300 daily queries
  • Helps companies like dbt Labs save over $35k annually by eliminating the need for additional AI tools
  • Teams can kick off 30+ concurrent agent tasks from a single task board, with results routed to the right people for review
  • Supports artifact creation across formats, including code, PowerPoints, PDFs, and websites, for both technical and non-technical teams

The challenge

From finding information to doing the work

Notion users generate enormous amounts of knowledge: meeting notes, project docs, process guides, product specs. The first challenge was making it all findable. Customer support teams need troubleshooting steps. New sales reps need Salesforce processes. Product designers need brand guidelines. Before Claude, answering these questions meant searching across pages manually or waiting for a colleague who knew where to look.

“We want to automate busy work out of knowledge work and free up humans so they can do more high-value activities,” said Simon Last, co-founder at Notion leading its AI efforts.

But as AI agents became capable of producing real work, a second challenge emerged: most agent interactions are one-to-one, a single person working with a single agent on a single machine. There’s no visibility into what agents produce, no approval workflows, no way for colleagues to step in and iterate together. “People are building super powerful agents for every vertical slice of work, from customer support to coding,” said Eric Liu, Product Manager at Notion. “Why don’t we bring it all into Notion?”

Q&A: Notion Product Manager Eric Liu
Q&A: Notion Product Manager Eric Liu

Notion product manager Eric Liu explains how his team built agent orchestration with Claude managed agents.

Read more

The solution

Selection Claude for agent workflows

When evaluating models for its AI features, Notion looked for quality that matched the product’s standards. Last’s team tested multiple providers and found Claude Opus consistently ahead on the criteria that mattered most: reasoning, instruction-following, and tone.

“Claude powers many use cases where we really care about the response’s feel and vibe,” Last said. “Claude’s model quality really impressed us, especially as we wanted to expand to one-click skills where certain tasks like writing and editing were better served by Anthropic’s models. Ultimately, we found Claude to be the best across the board.”

As Notion expanded into agent workflows, Claude’s strengths proved equally relevant. “We’ve found that Opus 4.6 excels at interpreting what users actually want, producing shareable content on the first try,” said Sarah Sachs, AI Lead Engineer at Notion. “Combined with its speed, token efficiency, and surprisingly low cost, it’s the first time we’re making Opus available in Notion Agent.”

Claude Managed Agents: Get to production 10x faster

We're launching Claude Managed Agents, a suite of composable APIs for building and deploying cloud-hosted agents at scale.

Read more
“We integrated Claude Managed Agents, which can handle long-running sessions, manage memory, and deliver high-quality outputs over time, to make that possible.”
Eric Liu Product Manager, Notion

The outcome

Notion builds agent orchestration on Claude Managed Agents

Notion’s customers made the case for natively building agents within Notion’s workspace. After a demo showing agents working on a kanban board went viral, customers began building their own integrations, rigging together webhooks and custom servers to get Claude running inside Notion. “We saw that customers were willing to jump through hoops to have a native experience of agents within Notion,” Liu said, “and Claude was the one people wanted most.”

Claude Managed Agents gave Notion a way to offer that experience natively. “We want Notion to be the best place for teams to work with agents and get things done,” Liu said. “We integrated Claude Managed Agents, which can handle long-running sessions, manage memory, and deliver high-quality outputs over time, to make that possible. Our users can now delegate open-ended, complex tasks, everything from coding to generating slides and spreadsheets, without ever leaving Notion.”

The result is a workflow where teams create a task, move it to “ready to start,” and Notion invokes a Claude session. Claude picks up context from connected pages, design systems, API docs, and product requirements documents, then gets to work. For engineering teams, this means prototyping: a product manager records a meeting note, Notion transcribes it into action items, and Claude writes the code. For non-technical teams, Claude generates client deliverables: presentations, brand strategy decks, sample websites.

“Our agent is good at using Notion, but it’s not the best at coding, and Claude is very good at that,” Liu explained. “And there’s a whole world of files beyond Notion pages. Claude is really good at generating that long tail of artifacts.”

The workflow isn’t one task at a time. Liu described kicking off 30 prototype tasks at once, leaving, and returning to find them all completed. “We turned what used to be solo work into a collaborative moment,” he said. The completed work also feeds back into Notion’s shared skills database: Claude identifies lessons from finished tasks and updates the skills that future sessions draw from, so agent performance improves over time without manual maintenance.

Claude powers AI features for millions of users

Alongside agent workflows, Claude continues to power the AI features Notion’s users rely on daily. AI Writer helps users create and refine content. Autofill populates database fields automatically. And Enterprise Search lets users ask questions about anything in their workspace and get answers drawn from their entire knowledge base and connected apps.

“We’ve integrated our retrieval system throughout the platform, including in our writing assistance,” Last explained. “This allows users to instantly access relevant information from their entire workspace, whether drafting a document or asking a specific question.”

The results at enterprise scale have been significant. Osaka Gas estimates a 35% reduction in time spent searching for information. Remote saves an estimated 10 minutes per search across 300 daily queries. For companies like dbt Labs, the comprehensive functionality has eliminated the need for separate AI tools, saving over $35k annually. On the infrastructure side, prompt caching reduced Notion’s costs by 90% and latency by up to 85%. “Prompt caching makes Notion AI faster and cheaper, all while maintaining quality,” Last said. “This enables us to create a more responsive user experience for our customers.”

The AI assistant has proven especially valuable for onboarding. “When someone new joins the company, they use it 10-20 times daily,” Last shared. “We get consistent feedback that it’s amazingly useful for the first few weeks.”

Looking ahead

Notion is building toward a workspace where the same tools that organize human collaboration, task boards, suggested edits, version history, also serve as the interface for working with agents. “Approval flows, suggested edits, all those things that humans already understand,” Liu said. “We are the translation layer to agents.” As Claude’s capabilities advance, Notion plans to expand with broader data sources, additional connectors, and deeper agent workflows that extend across both technical and non-technical work. Liu added: “We want to be the place where people and agents meet to do work.”

“We saw that customers were willing to jump through hoops to have a native experience of agents within Notion, and Claude was the one people wanted most.”
Eric Liu Product Manager, Notion