Q&A | Claude Managed Agents

How Notion ships and scales agents with Claude Managed Agents

Industry:
Software
Company size:
Large
Product:
Claude Managed Agents
Location:
North America

18,000 Claude agents

created in the first three weeks

90% of agent turns triggered by automations,

not chat

Case Study: Notion
Case Study: Notion

Learn how Notion uses Claude to power enterprise AI search, reduce costs by 90% with prompt caching, and build agent workflows.

Read more

Three weeks after launching External Agents, collaborative AI workspace Notion had 18,000 agents created by customers, and 90% of agent activity running on automated triggers rather than chat. Notion built the feature on Claude Managed Agents, Anthropic’s suite of composable APIs for building and deploying agents at scale. Product manager Eric Liu spoke with Anthropic about what Managed Agents handled and what’s surprised him since launch.

Anthropic: You shipped External Agents on Managed Agents recently. How are people actually using them?

Eric Liu, Notion: We want Notion to be the best collaboration platform for agents and teams. A key part of that mission is bringing the best agents to work natively in Notion, and Claude is at the top of that list: the number one external agent people wanted to use in Notion. So far it’s about 18,000 Claude agents created, and those agents have done about 140,000 steps. We were pleasantly surprised by how quickly it ramped up, with very little marketing. A large percentage of people creating agents in Notion now create Claude agents. We’re seeing strong depth of usage too. 90% of the turns people are doing with Claude are automations in Notion, triggered on a Notion page, a Slack message, or scheduled runs. It’s not directly chatting with Claude; the wrapper we built around it for automations is what’s resonating with our customers. Our top workspaces are really using it for multiplayer workflows: a workspace will have three or four agents running dozens of threads per day, mainly through automations.

Anthropic: How would you explain what you’ve built with Managed Agents?

Liu: You’re creating these software building blocks in Notion and you can construct them into any workflow you want. For example, we created a task board that acts as an orchestrator. You create a task, move it to “ready to start,” and it invokes a Claude session. Claude picks up context from connected pages, our design system, API docs, and product requirements documents. In other words, you’re working with Claude just like a colleague.

The nice thing is that you’re not limited to one task. Customers can kick off 30 or 40 jobs at the same time, and our platform routes them to the right person for approvals. People are automating the busy work: experiment flag cleanup, a lot of different mini tasks around triage.

“Claude is the number one external agent people wanted to use in Notion.”
Eric Liu Product Manager, Notion

Anthropic: Why did you decide to add Managed Agents into Notion?

Liu: Users were asking us for Claude. Our customers don’t want to use one agent to talk to another agent to do a backflip to get things connected. They just want to be in Notion and say, “Claude, help me make this website.” Managed Agents was a great solution because we just pulled in the API and it worked within the product.

We focus on what’s native to Notion: your company knowledge. Our agent is good at using Notion, but it’s not the best at coding, and Claude models are very good at that. There’s a whole world of other files that Claude is really good at generating. Underneath, all agents are basically coding agents. And that’s unlocking a lot of non-coding use cases. If you’re creating a presentation for marketing or sales, you’re taking knowledge and generating an artifact, whether that’s a PDF, slides, or something else. That synthesis of information into an artifact is roughly the same workflow that works really well in coding. We’re seeing that transition into the rest of knowledge work.

Anthropic: Teams can implement Managed Agents three ways: as Claude-branded agents in the product, as an unbranded engine behind their own agent, or as internal agents. Why did Notion go Claude-branded?

Liu: Our vision with Notion is to make it the command center for agents: allowing teams to use their favorite agent and use it natively within Notion. If you are a collaboration product, the idea of being able to use an agent in the product is the core user journey. The benefit of bringing in Claude is people trust the intelligence of the model and the experience.

The session streams from Managed Agents into Notion’s client. But to the user, they don’t know any of that is happening. All they’re seeing is that Claude is writing files, writing Notion pages, updating things, commenting and doing everything that teammates and other agents can do.

Anthropic: What did Managed Agents handle that you didn’t have to build yourselves?

Liu: Having an infrastructure layer that can do long-running tasks was really essential. That ability to continue to run tasks, to manage memory, and to have high quality outputs over time is a layer that’s super critical on top of the model itself.

The best surprise was that we didn’t have to set up any of this. All of the skills, all the different packages we need, it was very easy to go and spin up.

The sandbox is really important if you want coding use cases. Part of our flow for users is the ability to connect their GitHub, and through that they can pull in their repos and then run the code. The GitHub endpoint in Managed Agents was really useful.

Anthropic: You’ve said most agent tools are designed for a single person working with a single agent. What breaks when organizations try to scale that?

Liu: The challenge of deploying agents at scale is really about collaboration. Right now, agents feel very one-to-one. It’s you and an agent in an interface. But what does it look like for your whole team, with all of the approval processes and everything required to actually use agents at scale? That’s fundamentally the same problem we’ve solved before at Notion, which is human collaboration. Now it’s agent and human collaboration, and it turns out a lot of the same patterns around suggested edits, version history, and shared knowledge bases are really critical.

Anthropic: You’ve been using this yourself. What’s that been like?

Liu: The Managed Agents product is like a playground for me. Even with the early prototype, we saw 12 hours of prototyping work collapse into about 20 minutes. Then your whole team can jump in and refine it together.

When I was prototyping new features for Notion using the task board workflow, I had about 30 tasks. I took all of them and just dragged them to start. I went and got a snack, came back, and all the prototypes were made. Then I tagged in somebody on my team, and we jammed on the same output together right in Notion. We’ve turned AI solo work into a collaborative moment. That was the point where I was like, everybody should be doing this.

People now see Claude show up in their Notion task doing work, and they give a thumbs up or thumbs down. That’s an interface they already understand.

Anthropic: You’ve described teams deploying an army of agents: a separate Claude for each stage of work, mostly running on triggers. How do you make sure they act safely?

Liu: We’ve created a Claude agent for each stage: one that investigates, one that plans, and one that builds. What’s useful about that is each agent can have its own permissions, its own contexts, and its own automations. The review agent is managed by a few people, but many people can manage the investigator agent.

Every agent that you create is locked down from a permission standpoint by default, which means it starts private. You have to share it explicitly. Then we have a bunch of different access permissions: some people will only be able to chat with it, some people can trigger it, some people can edit it. When you have 20 or 30 people working on the same shared task board, how do you make sure that at the right point, the right person is brought in? The way that we think about solving the automated workflow is also solving the permissions and collaboration problems. Those go hand in hand.

Claude Managed Agents: Get to production 10x faster

We're launching Claude Managed Agents, a suite of composable APIs for building and deploying cloud-hosted agents at scale.

Read more
“The benefit of bringing in Claude is people trust the intelligence of the model and the experience.”
Eric Liu Product Manager, Notion

Anthropic: You preload Claude’s public skills, run a skills marketplace, and let agents maintain their own skills database. Why are skills such a big part of this?

Liu: Claude has a lot of great skills, so we preloaded the ones that are publicly available for making PowerPoints, PDFs, and docs. Within Notion, we have a whole marketplace of skills, and we’re letting folks bring in their own skills for their own Claude agent.

With skills, it’s more about how you do something, and not so much if it can do it. It’s not about knowing how to make a PowerPoint, but more about “Hey, this is our flavor of PowerPoint. This is how we like it written.”

A lot of these skills are basically auto-maintained. Once there’s a merged pull request or a completed task, Claude identifies the lessons the agent can learn and feeds them back into the skills as updates. Every time you say “this is a great prototype” or “this is a great PDF,” that feeds into the skills. The quality keeps improving without someone manually updating the knowledge base.

Anthropic: How do you think Notion changes over the next six months as a result of this?

Liu: The interface is becoming more about human beings reviewing the work of agents. We are the translation layer to agents. We’ll keep the same primitives around the page and the database, but we’re going to build a lot more around version control and humans in the loop.

The question becomes: how can humans become the reviewers of agentic work rather than directly the doers? I think that paradigm applies to a lot of AI.