Case study | Claude Platform

NRI cuts document review time in half with Claude in Amazon Bedrock

Industry:
Professional services
Company size:
Small
Product:
Claude Platform
Partner:
AWS
Location:
Asia Pacific

50% faster reviews

for complex Japanese business documents

Top performance

in internal benchmarks with Claude 3.5 Sonnet

Nomura Research Institute (NRI), a leading Japanese consulting and IT solutions firm, uses Claude in Amazon Bedrock to automate complex Japanese document analysis for clients across financial, manufacturing, and distribution sectors. This delivers measurable time savings and accuracy improvements across multiple industries.

Key results:

  • 50% reduction in review times for complex Japanese business documents containing specialized terminology
  • Top performance in internal benchmarks using Claude 3.5 Sonnet
  • Significant time savings for clients while expanding AI usage across departments

Meeting Japan’s business challenges with AI

NRI was formed through the merger of Nomura Research Institute, Japan’s first private think tank established in 1965, and Nomura Computer Systems, which introduced Japan’s first commercial computers. With nearly 60 years of history, NRI now provides services and solutions across four business segments: Consulting, Financial IT Solutions, Industrial IT Solutions, and IT Platform Services.

For over 20 years, NRI has been researching and developing natural language processing technologies in Japan for customer-facing services. As the country faces a labor shortage, NRI sees AI as a critical solution for businesses across sectors.

Takahiko Inaba, Head of AI at NRI, explained, “While AI began with basic applications, as we advance to more sophisticated implementations, we believe it can address various challenges faced by our customers. Generative AI can automate routine tasks, enhance productivity of existing workers, and provide 24/7 customer service capabilities—directly supplementing Japan’s workforce needs amid the country’s growing workforce shortage.”

NRI has developed a three-phase approach to AI adoption. The first phase applies AI to individual business operations, the second phase integrates it with enterprise-wide systems, and the third phase develops AI-native applications. This progression has enabled NRI to deliver measurable improvements to their diverse client base, which includes top Japanese companies across various industries with global operations.

Selecting Claude for superior Japanese language comprehension

When building AI solutions for clients, NRI evaluates multiple AI models to determine the best fit for specific tasks. Instead of standard industry benchmarks, NRI develops custom tests based on real Japanese business operations to assess performance in practical settings.

Through this evaluation process, NRI selected Claude in Amazon Bedrock specialized terminology review system for Japanese business documentation.

NRI was also impressed by Claude’s ability to accurately interpret and follow detailed business instructions. Yuki Kitamura, promotion leader in NRI’s AI Center of Excellence (AI-CoE), explained, “What surprised us was how Claude could understand and follow complex instructions where other AI models had more trouble.”

This capability proved valuable for Japanese business documents with distinctive formats and specialized terminology. Claude’s superior comprehension of Japanese language nuances makes it the optimal choice for NRI’s document review system, where accuracy in understanding context and business requirements is essential.

Transforming document review with Claude-powered analysis

NRI implemented their Claude solution in Amazon Bedrock, becoming the first company in Japan to obtain the AWS Generative AI Competency and the only one providing Gen AI-specific consulting and system integration services. Their document review system works by:

  • Using prompts with complex Japanese documents containing specialized terminology (such as financial documents) and checklists to identify issues and suggest corrections
  • Storing past review examples in a database for few-shot examples in prompts
  • Matching human reviewer accuracy in identifying document issues
  • Filtering out common AI mistakes, like suggesting non-substantive changes

Delivering measurable business impact across industries

NRI’s Claude-powered document review system has transformed workflows across various industries, cutting review times by 50% and creating more time for customer engagement. Their client reports significant work-hour savings and plans to expand the system across more departments.

NRI applies their generative AI expertise across securities, banking, distribution, and manufacturing sectors. This wide implementation helps address Japan’s labor shortage while modernizing operations for major clients.

NRI’s internal production innovation has demonstrated AI’s concrete value, achieving up to 85% productivity improvements in testing processes and 40% in development processes. These measurable results support NRI’s continued AI expansion across Japanese businesses.

The company’s AI Center of Excellence coordinates knowledge sharing between industry teams, ensuring efficient solution deployment while maintaining security standards. This organizational approach has established NRI as Japan’s trusted AI implementation partner, uniquely offering both consulting and system integration services.

Building Japan’s AI powered business future

NRI envisions AI adoption progressing through multiple phases, from basic information systems to business analytics and ultimately company-wide productivity innovations.

The company anticipates specialized AI models for specific industries, including fine-tuned models and AI agents as new business tools. This forward-looking strategy aligns with NRI’s philosophy of “creating a sustainable future society” through digital transformation, with AI becoming integral to business operations.

“I personally love Claude. It’s my favorite AI model,” said Kitamura. “I’m excited to show Japanese companies how to use it in their businesses.” Through their partnership with Anthropic and AWS, NRI is transforming Japan’s business landscape, turning AI from a technological novelty into an essential driver of the country’s economic future.