Case study | Claude Agent SDK

OffDeal powers every stage of M&A advisory with one Claude-based agent

Industry:
Financial services
Company size:
Small
Product:
Claude Agent SDKClaude Platform
Location:
North America

25% to 85% internal eval accuracy

after migrating to the Claude Agent SDK and refining MCP design and prompting

5 to 8 concurrent deals managed by each banker,

with AI handling work across every phase of the deal lifecycle

OffDeal is an AI-native investment bank that helps founder-led businesses sell their companies. By pairing bankers with software engineers, the firm brings full-service M&A advisory to businesses making $1 to $20 million in annual profit, the largest segment of the market by deal count but historically the least served.

With Claude, OffDeal:

  • Increased eval accuracy from 25% to 85% after switching to the Claude Agent SDK and iterating on MCP design and prompting
  • Dropped failed API calls from context overflow to zero overnight
  • Consolidated 12+ independent agentic workflows into a single general-purpose agent, Archie
  • Achieved 5 to 8 concurrent deals managed by each banker, with AI handling work across every phase of the deal lifecycle
  • Built a buyer sourcing agent that runs autonomously for up to 4 hours, researching potential acquirers across 10 different sourcing methods
  • Equipped each banker to meet 2 to 3 new potential clients per day, supported by AI-generated prep and materials
  • Closed 8 deals totaling $91M in transaction value in the firm’s first year, with a team of two bankers

The challenge

Context, not intelligence, as the bottleneck

OffDeal uses AI across virtually every stage of a deal, from originating new clients to finding buyers, preparing materials, and running diligence. “I think we’re the only investment bank in the world that has more engineers than bankers,” said Ori Eldarov, CEO and founder at OffDeal. “We have 5 engineers and 4 bankers right now.” Before the Claude Agent SDK, each of these workstreams ran on its own dedicated agentic workflow: one for building seller lists, another for buyer lists, another for creating confidential investment memorandums, and so on.

“Each individual API call was smart,” Eldarov explained. “But because we had to define the best way to solve a certain problem in advance, if we came across a problem outside the predefined instructions, the models did very poorly.” The brittleness compounded with scale: OffDeal was growing fast, and every time a standard operating procedure changed, the corresponding workflow broke.

But the deepest constraint was context. A single deal can involve more than a hundred million tokens of relevant information: buyer profiles, past transactions, financial documents, market data. “The gap was coming not from the model intelligence, but from context, lack of context,” Eldarov said. The team had been using a long-context model from another provider, packing the full context into each call to preserve accuracy over RAG. That approach worked until they hit the million-token limit, at which point API calls simply failed.

Building agents with the Claude Agent SDK

The Claude Agent SDK is a collection of tools that helps developers build powerful agents on top of Claude Code.

Read more

The solution

Claude Agent SDK for subagent orchestration

The team started investigating solutions: custom compaction, auto-summarization, and structured note-taking. Then they came across an early blog post about the Claude Agent SDK. “It seems like this is a solved problem with coding when you’re traversing super large codebases,” Eldarov noted. “How different is really traversing a bunch of files on different buyers from that?”

The Agent SDK’s built-in context management, including subagent orchestration and automatic compaction, meant the team could stop building workarounds and focus on banking workflows.

Archie, OffDeal’s Claude-powered agent, drafts personalized chaser emails to 34 buyers from within the firm’s Deal Portal. All names shown have been modified to preserve client confidentiality.

One agent across the entire deal lifecycle

Since December, OffDeal has consolidated nearly all of its AI workloads into Archie, a single general-purpose agent built on the Claude Agent SDK. Archie is connected to more than 20 data sources and handles work across every phase of a deal.

Instead of hardcoding each workflow, the team now builds modular capabilities they call “skills,” self-contained instructions that Archie can combine and apply flexibly. Take buyer sourcing: finding the right 300 to 400 potential acquirers out of millions of companies and tens of thousands of private equity firms. An experienced banker would typically use roughly 10 different approaches, from checking past deal activity to scanning company websites for active acquisition mandates and current portfolio investments and works across all of them simultaneously, using findings from one to refine another.

OffDeal encoded that expertise into a buyer sourcing skill. A long-running agent now handles the work autonomously for up to 4 hours, researching buyers across all 10 methods, cross-referencing findings, and recursively refining its search with a level of depth and individual vetting that would be difficult to sustain manually across hundreds of candidates. The same buyer list would traditionally take a team of analysts more than a week to assemble and cost upward of $12,000. The agent produces it for roughly $200 in compute. And because it can programmatically sweep every permutation of sector, geography, and acquisition history, “it surfaces buyers that a human team would be unlikely to find regardless of time or budget,” Eldarov added.

The skill architecture also opened up iteration to non-engineers. When OffDeal needed branded presentation capabilities, it was a banker, not an engineer, who built the skill. The banker taught Claude the firm’s design system: fonts, margins, indentation, and 20 different slide templates. “End-to-end, no engineering was required, and now every banker on the team can use it,” Eldarov said. “We’ve created hundreds of decks since then.” Each deck takes about an hour with Archie, compared to the 30 to 40 hours a traditional team would spend on research, production, and review cycles.

Financial services
Financial services

Accelerate financial due diligence, modeling, and analysis with enterprise-grade AI built for compliance and security.

Read more
“It surfaces buyers that a human team would be unlikely to find regardless of time or budget.”
Ori Eldarov CEO and founder

The outcome

A step change in accuracy and capacity

The impact showed up immediately. Context overflow failures, previously a persistent source of broken workflows, dropped to zero. “We basically never ran out of tokens after that,” Eldarov said. “We just stopped getting that error.”

With reliability solved, the accuracy gains followed. “Just switching to the SDK moved our score on that eval from 25% to 60%,” Eldarov said. “That’s a massive climb on an eval, just from switching a few lines of code.” The eval is an internal benchmark that scores Archie’s accuracy on complex, multi-part M&A queries executed over real production data, often spanning 10 million to more than 100 million tokens of deal context. Each test case is evaluated against actual deal outcomes and human-verified data. He noted that 60% represents a composite score across complex qualitative and quantitative rubrics, not a simple pass/fail rate. Since then, improvements to MCP design and prompting have pushed the score to 85%.

Each OffDeal banker now manages five to eight concurrent deals and meets two to three new potential clients per day, supported by Archie’s ability to rapidly prepare materials and generate analysis. In its first year, the firm closed eight deals totaling $91M in transaction value with a team of two, in a market where a single deal typically takes 9 to 12 months. In 2026, OffDeal’s average deal size climbed from $11M to over $20M. The team can now prototype new capabilities in Claude Code and push them to production almost overnight, because both environments run on the same SDK.

A year in, the new process is working. Businesses that historically couldn’t attract investment banking coverage now get the same rigor of process, from buyer sourcing to deal execution, that was once reserved for much larger transactions. OffDeal plans to expand beyond its current focus on sell-side M&A, adding buy-side advisory, capital raises, and debt origination as it works toward becoming a full-service investment bank. “Effectively, Archie is your deal team,” Eldarov said. “You basically get the hive mind of the firm available to you.”

“Just switching to the SDK moved our score on that eval from 25% to 60%. That’s a massive climb just from switching a few lines of code.”
Ori Eldarov CEO and founder