Case Study

Optiver stays at the technology frontier with Claude

Industry:
Financial services
Company size:
Large
Product:
Claude Code
Location:
EMEA

4x faster

Time to connect Optiver to a new exchange

~90%

Of agent-written connectivity code ready for engineer review

Optiver is a global technology- and research-driven trading firm that provides liquidity across more than 100 exchanges using its own capital. Founded in 1986 on the floor of the European Options Exchange in Amsterdam, the firm now has 2,000 people writing code across engineering, trading and research across APAC, the US and EMEA. Together, they develop the models, systems and strategies behind more than 10 million trades a day. Teams now build with Claude, from exchange connectivity to backtest optimization.

With Claude, Optiver:

  • Connects to a new exchange in about one week instead of four
  • Gets about 90% of agent-written connectivity code ready for review
  • Reduced developer time on certain large scale exchange connectivity projects from about 2 years to 60 – 90 days
  • Completed a C to C++ migration of roughly 10 million line changes in months versus several years
  • Cut the memory its backtests use by 30% in early results
  • Has opened agentic AI tools, including Claude, to every employee

The challenge

Four weeks of near-repeat work per exchange

To trade on an exchange, Optiver’s systems must connect to it, and each exchange has its own version of the protocols that carry orders and prices. Every connection needs a session-management component, the software that handles login, heartbeats, message sequencing and error recovery. Before coding agents, building one took about four weeks of reading the protocol, building, testing, expert review and exchange certification. “Most of it felt like work we’d done before, but never quite identically, so the repetition never fully collapsed into reuse,” said David Gross, Head of Options Technology at Optiver.

Each of those weeks had a cost, because Optiver can’t quote on an exchange until it is connected. An error in the connection can send unintended orders to market, so getting it right matters more than getting it live sooner. In a regulated, competitive market, safety and accuracy come first, so any faster process had to clear the same quality bar.

The solution

Claude Code, held to Optiver’s own bar

Optiver’s engineers had used AI coding tools for 2 years before a step change in late 2025: “Claude Code was an adoption moment that we hadn’t seen before, even with the existing coding agents that we had,” explained Pat Cooney, Head of Platform Engineering.

What set Claude apart was consistency. “Plenty of models can do any individual step in this pipeline,” said Lance Braunstein, CTO at Optiver. “Far fewer will do fifteen steps in sequence and still be right at the end, and that’s what long-horizon engineering work demands.” Optiver also values output that flags uncertainty over a plausible guess, because in exchange connectivity a mistake that slips through review reaches the market.

Engineers reach Claude through Optiver’s model gateway, inside infrastructure the firm already governs, and every new model runs against a fixed evaluation suite before work moves to it.

A new exchange in about a week

Optiver piloted the approach in May on a single exchange connection, using Claude Code with Claude Opus 4.6 and then Opus 4.7 inside a Python framework of its own. Agents got the exchange’s protocol specification and tools to build the component. Their output was checked against captured message traffic and non-production tests and reviewed by engineers before exchange certification.

The first goal was one complete connection at that bar. Early attempts fell short, including an agent that reported success when it hadn’t. Optiver pushed for speed only once the pipeline cleared the bar, so every week saved came at the same standard of accuracy.

In September the team moved to more complex connectivity components, using Claude Code with Claude Fable 5, Fable 5.1 and Opus 5.5 and skills from Agent Workbench, Optiver’s internal AI platform. Claude reduced manual testing, found bugs and read exchanges’ developer documentation. Fable was the clearest step up: it kept going when testing hit infrastructure problems, and it followed the team’s skills without the heavy harness the May pilot needed. Each model generation has let Optiver take on harder work with less scaffolding. Compared with a year ago, building and maintaining exchange connectivity work that would have taken about two years of developer time now takes 60 to 90 days.

A code migration at a scale Optiver had never attempted

Almost all of Optiver’s software is written in C++. One large options trading system was the exception: it was written in C, an older language, so it couldn’t easily share code with the rest of the firm. Optiver decided to rewrite it in C++.

Moving it meant teams across Optiver could build on each other’s work instead of maintaining separate versions of the same code, and engineers joining the firm would find one familiar language everywhere.

Doing that by hand would have meant years of repetitive edits. Instead, engineers used Claude Code to build a tool that rewrote the code automatically, and it made nearly all of the roughly 10 million changes. When tests caught a problem, coding agents fixed it, and agents also did most of the code review while engineers checked their work. One engineer oversaw the whole project, which took several months. Optiver estimates the same job would have taken several years just two years ago.

“Claude Code made this migration possible,” said David Gross, Head of Options Technology. “We would simply never have started such a massive project without it. To this day, this remains by far the largest codebase transformation we’ve undertaken.” Optiver now has a repeatable way to modernize its other large codebases.

From engineering to research

Handling harder work with less scaffolding has carried Claude into Optiver’s research. Backtesting is core to any quantitative trading firm: it replays historical market data through a trading model to see how it would have performed, and the runs are memory-hungry. Finding waste used to start with an engineer’s hunch. Now engineers set the goal, and Claude uses Optiver’s internal profiling tools to measure, trace and fix the inefficiencies itself. In early results, backtests use 30% less memory, so more of them run on the same machines.

“Claude Code was an adoption moment that we hadn’t seen before, even with the existing coding agents that we had,”
Pat Cooney Head of Platform Engineering, Optiver

The outcome

A four-week job done in one week

Connecting to a new exchange now takes about one week instead of four, according to Optiver, a 75% cut in time to market. About 90% of agent output was ready for engineer review, with 10% needing cleanup. Optiver has since improved the process with the latest models, so it can quote on new exchanges even sooner.

Beyond engineering, every Optiver employee now has access to Claude, and AI champions help colleagues find uses and build skills. “It allowed people to adopt the same tooling that developers were using,” added Michael Lepa, Head of Technology Ecosystem and Innovation.

Optiver is building on this through Tech 2030, an internal strategy led by Braunstein that aims to give Optiver reusable platforms and faster research, bring agentic workflows into engineering, research and core operations, and let engineers turn their ideas into live impact in the markets. Claude is one of the technologies helping Optiver work toward that goal.

“Claude Code made this migration possible,”
David Gross Head of Options Technology, Optiver