Case study | Claude Code

OpusClip builds its GTM engine with Claude Code

Industry:
Software
Company size:
Startup
Location:
North America

100% automated sales call review coverage

up from 5–10% manual review

$200K+ in new pipeline

surfaced from a single customer insight

OpusClip is an AI video clipping platform used by more than 16 million creators and media companies to turn long-form content into short-form social video. Six months ago, no one on OpusClip’s B2B revenue team had written production code. Today, using Claude Code, the ten-person team builds and maintains its own call intelligence, renewal automation, and customer dashboards.

With Claude Code, OpusClip:

  • Increased sales call review coverage from 5–10% manual to 100% automated, with structured coaching briefs generated for every conversation
  • Surfaced $200K+ in new pipeline after identifying a customer support routing issue from a single call transcript that had gone undetected
  • Built an ROI calculator in 60 minutes after weeks of failed internal attempts, unblocking 5 enterprise deals in the first month
  • Delivered a customer dashboard prototype in one week with real data, buying the engineering team time to build the production version
  • Reduced renewal brief preparation from hours to minutes per account, now fully automated and visible in HubSpot

The challenge

Sellers stretched thin, context scattered everywhere

OpusClip’s B2B team was growing fast and running into familiar pain. Franz-Josef Schrepf, Head of Enterprise Revenue and Partnerships, managed six sales and customer success reps but had visibility into only a fraction of their work. “I could sit in on maybe two or three calls per week,” Schrepf said. “The rest was invisible unless someone wrote up call notes, which were unreliable and often missed the most important details.”

With so few calls observed, the vast majority of rep performance went unreviewed. Renewal prep meant hours of manual work per account: screenshotting dashboards, downloading contracts, pulling transcripts, copying notes. Context was scattered across five or six tools. Patterns predicting churn existed in the sales data, but no one had the bandwidth to quantify them.

By September 2025, Schrepf had spec’d out a GTM software stack to address these gaps: revenue intelligence, sales engagement, data enrichment, signal providers, CRM middleware. Combined, the tools would have cost six figures and taken months to roll out, with significant overlap between vendors. In October, Schrepf started experimenting with Claude Code.

Claude Code

Anthropic's agentic coding tool. Claude Code understands your codebase, edits files, runs commands, and helps you ship faster.

Read more

The solution

Selecting Claude Code for GTM engineering

OpusClip’s engineering team was already using Claude Code, but no one had brought it to the GTM side of the business. When Schrepf saw what was possible, the software procurement conversation shifted. “Claude Code made more sense for us than buying more software,” said Blake Umlauf, GTM Engineer. “For a small team like ours, it lets us move quickly and build lightweight tools, creating workflows that fit the way we work.”

For Umlauf, what made Claude Code work as a building tool was how it handled existing code. “It actually read my existing scripts before writing new ones,” he said. “It behaved like a teammate who’d read the repo, not a stranger pasting snippets.”

What tipped the decision was what happened when the team started feeding call transcripts into Claude Code. It surfaced a conversation where the customer had tried to upgrade their plan six times in two weeks but kept getting routed incorrectly by OpusClip’s support chatbot. The customer signed a $20K annual plan that same day, and once the routing issue was fixed, the channel generated more than $200K in additional pipeline.

From call transcripts to cross-functional intelligence

The core workflow is call intelligence. The weekly revenue report runs as a two-step process. First, a custom Zoom MCP server the team built with Claude Code pulls all external call transcripts automatically. Claude Code spawns parallel subagents that distill each call into a structured summary. A second session gathers those summaries along with data from HubSpot, Linear, and internal call transcripts, then writes an eight-section executive brief with coaching briefs per rep and sections tailored for product, marketing, and GTM. The whole process takes about 15 minutes.

The move from Claude Opus 4.5 to 4.6 made a practical difference: the larger context window means the team can feed in multiple call transcripts and data exports in a single session. MCP servers connect Claude Code to HubSpot, Mixpanel, Zoom, Linear, Clay, and n8n.

Now, feature requests surface with exact customer quotes and deal sizes attached, automatically mapped to Linear tickets. Competitive intelligence reaches product marketing from calls they were never on. The BDR team gets ICP patterns distilled from conversations they didn’t have.

“Claude will feed back the top 10 decisions I need to make this week, flag topics for my 1-on-1s with team members, and surface cross-functional updates,” Schrepf said. “Suddenly the dots between sales, product, marketing, and CS connected themselves.”

The team also used Claude Code to build an ROI calculator for live sales calls. Schrepf fed the transcripts from internal meetings to Claude Code and asked it to design the calculator. Within 60 minutes, it produced a spreadsheet calculator the sales team now uses daily, detailed enough to build a business case but simple enough for customers to experiment with. It unblocked five deals in the first month.

Every workflow follows the same methodology. Each new use case starts with unstructured data: screenshots, CSVs, text files dragged into Claude Code. Once the output is validated, the process is turned into a Claude Code skill and uploaded to a shared GitHub repo. The skill includes the instructions, so it teaches the process as it runs it. When someone runs /renewal-analysis, Claude Code shows a checklist: upload the contract PDF, admin dashboard screenshot, user export CSV. Minutes later, the team has a structured renewal brief with a health scorecard, risk assessment, pricing options, and call prep scripts. No separate training doc needed.

Introducing Agent Skills

Claude can now use Skills—folders with instructions, scripts, and resources—to become a specialist at specific tasks when you need it.

Read more
“Claude Code behaved like a teammate who’d read the repo, not a stranger pasting snippets.”
Blake Umlauf GTM Engineer, OpusClip

The outcome

Revenue leaders writing production workflows

The tools the GTM team built weren’t handed down from engineering. “I’m a revenue leader, not an engineer,” Schrepf said. “I’ve never written production code. But after a few weeks with Claude Code, I was building workflows that my team uses daily.”

The shift extended across the team. Umlauf went from BDR to GTM Engineer and is now the most engaged person on the team. Revenue Operations manager Patrick Donnelly automated manual renewal prep and now focuses on customer health scoring and pipeline automation. The shared GitHub repo of skills now doubles as onboarding. New team members clone it on day one and immediately have access to /renewal-analysis, /morning-brief, /call-coaching, and every workflow the team has built. The tool teaches the process as it runs it.

What’s next

OpusClip’s next step is moving from on-demand workflows to proactive ones: agents that flag risks and surface insights continuously, rather than waiting for a slash command or a scheduled report. The team is actively building toward three use cases: an agent that triages inbound campaign replies by classifying intent and drafting responses in each AE’s voice; a pre-call research agent that listens for new calendar events and drops a brief into the meeting 12 hours before it happens; and a CSM account-health watcher that monitors usage, support, and CRM data continuously and surfaces churn risk or expansion opportunity before either side has asked. “We’ve already validated the workflows,” Schrepf said. “Now we want them running continuously.”

“Claude will feed back the top 10 decisions I need to make this week. Suddenly the dots between sales, product, marketing, and CS connected themselves.”
Franz-Josef Schrepf Head of Enterprise Revenue and Partnerships, OpusClip