Case study | Claude Platform

Orange localizes manga at an unprecedented scale with Claude

Try Claude
Contact sales
Industry:
Entertainment
Company size:
Small
Product:
Claude Platform
Location:
Asia Pacific
5-7x efficiency
improvements over existing processes
10x improvement
delivery capacity from 5 to 50 books per month

Read more
Next

Video caption
Next

Read more
Next

Video caption
Next

Prev
Next

Orange, a leading manga startup, uses Claude to deliver English-translated digital manga to a global audience by automating complex translation tasks while preserving the natural dialogue and character voices that make manga unique.

With Claude, Orange:

  • Achieves 5-7x efficiency improvements over existing processes
  • Increased delivery capacity from 5 to 50 books per month—a 10x improvement
  • Reduced generation time from over 10 hours to under 2 hours per manga volume
  • Maintains 50-75% adoption rate of Claude-generated translations
  • Successfully translates complex elements like onomatopoeia and specialized expressions
  • Enables translators to focus on creative and nuanced aspects of localization

Meeting global demand for translated manga

The manga industry faces a massive translation bottleneck. Only 2% of Japanese manga gets officially translated, while demand grows with anime's rising popularity. The complexity of manga—combining cultural context, visuals, text, and specialized expressions—makes translation challenging and time-consuming.

"By developing a more efficient translation process, we aim to deliver all manga to everyone, creating a world where all can enjoy manga and ensuring creators receive proper returns for their work," said Rei Kuroda, VP of Studio Localization/Head of International Business at Orange.

Selecting Claude for superior translation capabilities

Orange evaluated various AI models' capabilities with professional translators. Kuroda said, "Our existing model couldn't solve several issues, but Claude 3 Opus solved every issue that we had. Our translators were very surprised and strongly recommended Opus for translation."

"Our Claude-powered agent model creates translations that feel natural and authentically capture the characters' tone and personality, while traditional machine and LLM-based translation struggle with 'mechanical accuracy.'"

The support experience also set Anthropic apart. Kuroda said, "The sales, support, and marketing teams were fantastic. AI companies don't usually offer so much support for startups, but the Anthropic team is unique in that regard."

Transforming manga localization with AI

Orange's technical implementation combines multiple AI technologies with Claude at its core:

  • Translation agent model powered by Claude for core translation tasks
  • Integration with inpainting technology to handle visual elements
  • Direct image input capabilities with Claude 3.5 Sonnet, eliminating the need for intermediate processing steps
  • Quality assurance automation to streamline the review process
  • Uses Claude for coding development and internal tool creation

The migration to Claude 3.5 Sonnet brought significant improvements. Kuroda said, "It's now faster and cheaper, provides more concise expressions, closer to the style of manga." The ability to process images directly has streamlined their workflow by eliminating intermediate steps. Orange streamlines localization by applying translations to images, eliminating the need for multiple design or translation tools. This simplifies workflows by integrating translation into the design process, reducing intermediary steps and making localization more efficient.

Delivering impact for creators and readers

The impact goes beyond efficiency gains to final product quality. Manga artist Yajima said, "I'm comfortable with Orange's localization process. While AI plays a role, professionals polish the dialogue and capture the characters' nuances. It's great to see the care translators, typesetters, and others put into staying true to the story's original intent and world-building. I'm genuinely happy with how the English versions turn out."

Yajima continues, "As an artist, it's always exciting to see my work shared in other languages. It's a chance to connect with readers I never imagined reaching before. For those of us creating stories in niche or unique genres, having more people experience and enjoy our work is really rewarding. Through Orange's process, I'd love to see my manga translated into not just English but as many languages as possible, so readers worldwide can enjoy it."

Building a global future for manga

Orange aims to use AI to break down language barriers in entertainment. They plan to make manga accessible to global readers while ensuring proper compensation for creators. They also plan to expand their use of Claude beyond manga to anime and other entertainment forms.

Kuroda concludes, "We hope to continue being partners who engage in open communication while exploring how this new technology can enrich us creatively. We aspire to collaborate beyond the boundaries of countries like Japan and the United States, creating global value together."

Next

Video caption
Next

Prev
Next