Case study | Claude Platform

Otter transforms meetings into lasting organizational knowledge with Claude

Industry:
Software
Company size:
Small
Product:
Claude Platform
Location:
North America

50 million

meetings summarized annually

200K context

window improved transcript processing

Otter, a leading AI Meeting Assistant, is redefining how organizations unlock value from their conversations. By combining Claude with its proprietary AI models, Otter provides advanced tools to summarize discussions, identify action items, and extract meaningful insights automatically. Collaboration is enhanced through AI-powered Chat, including the innovative Channel Chat, which enables teams to engage in targeted, topic-specific discussions with both colleagues and AI, ensuring seamless and focused communication.

Last year, Otter announced it used its own model to summarize over 50 million meetings. Now with the help of Claude, Otter can extract more valuable insights from the millions of meetings it processes every day.

Capturing institutional knowledge

Organizations worldwide face a critical challenge: how to transform the flood of daily conversations into lasting institutional knowledge. Richard Tasker, Director of Product Management at Otter, explained, “Otter is no longer just a transcriber. While being a system of record for conversations is great, it’s evolving into an assistant that helps you do your job better and get work done faster.”

Why Otter chose Claude

After careful evaluation of performance, cost and security, Otter decided to switch from another large language model provider to Claude.

Claude’s 200k context window dramatically improved Otter’s ability to process long meeting transcripts. Tasker explained that while testing with other models, the team “had to make compromises in our solution.” Claude’s larger context window eliminated these constraints.

Privacy and security requirements were also equally crucial. Tasker said, “The Anthropic team was really accommodating in working with us. One of our requirements was zero data retention with Anthropic, which they agreed to—that was key for us.”

The combination of technical capabilities and competitive pricing made enterprise-wide deployment feasible. Despite the logistics of switching platforms, Otter completed the integration without delaying their launch. Otter leverages Claude for many new features as it allows for quick experimentation and offers us an easy way to gain customer feedback on whether a feature may be useful or not.

How Claude delivers organizational impact

Claude powers features that transform how organizations capture and utilize their collective knowledge. It delivers value from individual users to enterprise teams.

For individual users, Otter saves significant time in information retrieval and meeting follow-up. Product managers, researchers, and consultants can instantly surface insights from information-dense meetings through natural language queries. “Having meetings summarized and actions identified removes that legwork. You don’t have to have that next meeting to recap what you discussed last time,” explained Tasker.

For sales teams, Otter automatically analyzes sales calls according to established methodologies and syncs insights directly to CRMs like Salesforce and HubSpot. This automation keeps revenue teams aligned without requiring manual documentation. “That’s a huge time saver and also just the value of having your Salesforce or Hubspot CRM up to date with what’s going on in the deal,” said Tasker.

At the organizational level, Otter breaks down traditional information silos by making their platform accessible across departments. Unlike specialized tools for specific teams due to cost constraints, Otter’s competitive pricing enables company-wide deployment. Tasker adds, “The value is in having everybody using the same AI meeting note taker regardless of which virtual meeting platform is used,” explaining how this is crucial to facilitating seamless information exchange and handoffs between teams.

Otter has become the living knowledge hub for all the organization’s meetings. Tasker shares, “Our institutional knowledge, our spoken knowledge, is inside of Otter.” By continuously capturing critical context across teams and actively syncing real-time conversation insights to key business systems, Otter empowers organizations to stay current, learn from live interactions, and make better-informed decisions in the moment and moving forward.

Otter product screen
Otter product screen 2

Looking forward

Otter envisions intelligent AI meeting agents taking on increasingly sophisticated roles in workplace communication and collaboration. Tasker describes their vision: “When my avatar joins a meeting, it will know everything I know: every conversation, document, Slack message, and email.” These avatars will be able to represent users in some meetings while humans focus on higher-value work. With Claude as a trusted technology partner, Otter continues to push the boundaries of how AI can enhance human communication and knowledge sharing.