Case study | Claude

Pacific Community Ventures scales worker feedback 10x with Claude

Industry:
Beneficial Deployments
Company size:
Small
Location:
North America

~300 workers reached

in one nationwide voice survey, up from 12 in a comparable focus group

10x+ the scale of qualitative research

the team can now run with Claude

Pacific Community Ventures (PCV) is a mission-driven community lender that backs small business owners who can’t access capital or quality mentorship from traditional banks, with the goal of creating good jobs in the communities it serves. That work runs two ways: conducting research that centers the workers and owners behind the numbers and moving capital to entrepreneurs that conventional finance overlooks. They’re making it happen with two Claude-powered solutions built by their team: AIKKA, PCV’s voice survey tool, and an underwriting co-pilot in early development.

With Claude, Pacific Community Ventures:

  • Reached close to 300 small business workers in a single nationwide voice survey, uncovering a level of insight depth that had previously required a 12-person focus group run over several weeks.
  • Scaled its qualitative research to 10x of what the same small team could manage before.
  • Collected responses in clients’ native languages and tagged them for sentiment and theme at scale.
  • Shifted its data scientists from coding every response to running spot checks, freeing time for deeper analysis.
  • Synthesized anonymized worker feedback for small business owners, creating feedback loops to strengthen retention and job satisfaction, a practice often out of reach for small business owners.

The challenge

Lending fairly at scale

PCV’s research only works if it reflects what people actually experience, and its lending only works if it reaches the people the rest of finance won’t. Both halves of the work share a problem: the tools built to do them at scale tend to lose the individual person. “We could send standard surveys out at scale, but you don’t get into the real nuance,” said Sachi Shenoy, Chief Data Officer at Pacific Community Ventures. “You don’t lift people’s voices and their stories in that format.”

On the research side, PCV faced a tradeoff. A multiple-choice survey could reach hundreds of clients at once but reduced their answers to checkboxes, while the one-on-one conversations that captured real depth reached only a handful. On the lending side, the question is who gets a fair hearing. The entrepreneurs PCV serves often apply with sparse financials, no credit score, and no banking history, the exact profile a conventional risk model is built to screen out. Underwriters have always made those calls through hours of conversation. The question was whether AI could speed that up without importing the biases community lenders exist to correct.

Q&A
Q&A

A conversation with Pacific Community Ventures on building AI for fair lending

Read more

The solution

A voice survey that captures what people mean

PCV’s answer on the research side is AIKKA, a smartphone tool it built more than three years ago. Clients who opt in answer open-ended questions by speaking, up to five minutes at a time, in their native language. An engine transcribes every response, and Claude tags it for sentiment, emotion, and theme, feeding a dashboard that updates as answers arrive. While the underlying technology supports a broad range of languages, PCV’s testing has confirmed accuracy specifically in English, Spanish, Hindi, and Punjabi.

The choice of AI model mattered. Building AIKKA, the team ran the same voice transcripts through several providers, watching how each categorized, or “coded,” the responses. “When we compared across providers for the level of nuance and the accuracy of the coding, Claude always won out,” Shenoy said.

The gap showed up on the messy, human answers. A worker might be upbeat about some things and unsure about others. Other providers averaged it out: mostly positive, call it positive. Claude held onto the contradictions.

“Claude would say something like, ‘tepid positivity mixed with uncertainty, and there’s uncertainty around how long this respondent might remain in their job, which is leading to some hesitation,’” Shenoy explained. “It was going so much deeper. It seemed to have its finger on the pulse of human emotion.” PCV moved to Claude exclusively, running AIKKA on Claude Opus through the API. The surveys run as part of PCV’s national Good Jobs Community of Practice program among small business owners and their workers.

An underwriting co-pilot built on Claude

Underwriting turns on the same thing AIKKA does, the story underneath the financials. The predictive credit risk model PCV is building is entirely its own. It is a machine learning classifier, not a large language model, trained only on PCV’s historical inclusive lending data. That is by design.

“It is designed for us, by us, with us,” said Bulbul Gupta, CEO and President of Pacific Community Ventures. “We did not want a financial model trained on what traditional finance considers successful, because that would bring in exclusion to the very entrepreneurs we exist to include.”

A classifier only reads numbers, though. In practice, underwriters balance financial indicators with qualitative signals to reach a decision. Without Claude, an applicant might go through three or four rounds of phone calls while an underwriter builds an evidence base. “They might not have a long banking history or a strong credit score, but we’re going to take a bet on this entrepreneur based on full context,” Shenoy explained.

This is PCV’s second Claude build: an underwriting co-pilot. Through the API, Claude will read applications and pull out the qualitative information underwriters rely on, then tag and quantify it to feed the predictive model. The team is starting with the backlog, running Claude over historical applications. The co-pilot will do the same for every new application that comes in.

The work is early. PCV has set aside two months for testing, with a rollout targeted for late September if all goes well. The co-pilot augments the underwriters’ decisions in a way that “never replaces the human,” Shenoy said.

“What we’re hoping is that this helps us speed up the decisions to get to yes, and allows our underwriting team to spend more time building trust and outreach in our communities and getting more maybe’s to yes,” Gupta added. “That helps us deploy affordable capital into the communities faster, scaling efficiencies at an important time for our economy. As a nonprofit responsible small business lender, it is a rare competitive advantage our field needs to compete with much larger venture backed fintechs who offer higher rates.”

Nonprofits
Nonprofits

Turn limited resources into lasting impact. Generate grant proposals, track program outcomes, and free your team to focus on serving your community.

Read more
“When we compared across providers for the level of nuance and the accuracy of the coding, Claude always won out.”
Sachi Shenoy Chief Data Officer, Pacific Community Ventures

The outcome

Capturing depth at scale

The clearest proof is on the research side. Using Claude as the engine, PCV’s most recent worker voice survey reached close to 300 workers nationwide for a research paper on job quality. The comparison Shenoy reaches for is a focus group of 12, run by the same team over several weeks two years earlier.

“An effort like that would have been nearly impossible for a relatively small team,” Shenoy said. “Now we’re surfacing the same depth of information from 300 people in a much shorter amount of time. And we’re just getting started.”

That single survey reflects a broader shift. Across its qualitative research, the team now works at 10x or more its old scale, and how it spends its time has changed too. In AIKKA’s early days, the data scientist still reviewed nearly everything by hand. Over the past year, confidence in Claude’s tagging grew enough that the team moved to spot checks, which freed them for the analysis itself.

“Claude has brought the analysis time down massively,” Gupta added. “It’s still on our team to monitor, evaluate, and assess the insights, and communicate the ‘so what’ to external stakeholders.” The reach points back to the owners PCV serves, most of them small businesses without the HR teams larger companies rely on to hear their people. Workers tell an anonymous survey things they would never say to their boss, and PCV packages those responses, names stripped out, into feedback loops around retention and satisfaction that owners can act on.

“Being able to share that feedback back with business owners has been game-changing for them,” Shenoy said. The worker surveys show what the approach can do at scale. The underwriting work is where PCV hopes to feel it next.

“An effort like that would have been nearly impossible for a relatively small team. Now we’re surfacing the same depth of information from 300 people in a much shorter amount of time.”
Sachi Shenoy Chief Data Officer, Pacific Community Ventures