Q&A | Claude

A conversation with Pacific Community Ventures on building AI for fair lending

Case Study
Case Study

Pacific Community Ventures scales worker feedback 10x with Claude

Read more

Pacific Community Ventures (PCV) is a community development financial institution (CDFI) based in the Bay Area, a mission-driven lender that backs small business owners overlooked by traditional banks to create good jobs, with research and data work that reaches nationally. PCV uses Claude across that work, from a voice survey tool that gathers candid feedback from workers to an underwriting co-pilot in early development. Chief Data Officer Sachi Shenoy and CEO and President Bulbul Gupta sat down with Anthropic in June 2026 to talk about why a community lender is building its own AI rather than adopting the credit risk models built for traditional finance, the national data commons they are starting, and the mission that drives the work.

Anthropic: As a community lender, how is AI changing the way you approach your work?

Sachi Shenoy, Pacific Community Ventures: It is accelerating our work in almost every way, shape, and form. Lending is at the core of what we do, and we’ve been developing a predictive financial model with AI to augment our underwriters’ decisions, so we can get capital to the small business owners who need it faster. It’s also supporting our impact measurement and management work.

A lot of the work you’ve built with Claude relies on human judgment. How do you think about what stays with your team?

Shenoy: With lending, Claude comes in on the qualitative side. A lot of applicants have sparse financials and no credit history. The thing underwriters rely on most is what they learn in conversation. We use Claude to pull all of the qualitative signals out of an application and quantify them so it can feed the model. The financial model augments our underwriters’ decisions. It never replaces the human. These are decisions about a person, not a credit score, and that judgment has to stay with our underwriters.

Gupta: On the research side, Claude helps us reach many more people, but the analysis is still done by humans on our team. Reaching more people is one thing. Deciding what their feedback actually means is the part that stays with us.

“We’ve been developing a predictive financial model with AI to augment our underwriters’ decisions, so we can get capital to the small business owners who need it faster.”
Sachi Shenoy Chief Data Officer, Pacific Community Ventures

You’ve been deliberate about not simply adopting the financial models built for traditional finance. Why?

Bulbul Gupta, Pacific Community Ventures: AI is coming into more and more financial decision-making. It already exists in traditional finance in investment banking and banking. CDFIs were intentionally created as an industry about 35 years ago to meet low- and moderate-income entrepreneurs and communities where banks and traditional financial institutions have historically excluded, or don’t do small enough checks to reach them. So we do not want to bring in a financial model based on what is considered successful in traditional finance. It would disrupt the whole point of the existence of our field. Our whole journey these last few years has been figuring out how to train a financial model on our own inclusive lending data, intentionally designed to serve low- and moderate-income, underserved communities and entrepreneurs. It is designed for us, by us, with us. Our values, our mission.

That financial model is trained only on your own historical lending data. You’re now extending the idea beyond PCV with a data commons, a shared pool of lending data from CDFIs across the country. How does it work?

Shenoy: Our financial model uses a machine learning classifier trained only on data points from PCV’s lending history. We’re also helping a cohort of other CDFIs build customized financial models, each trained only on their own historical data. The larger effort is the data commons, something we launched in June 2026. We invited CDFIs across the country to contribute de-identified historical data, bring it all into the commons so we get adequate data volume, and then we’ll train a much larger predictive financial model on the amalgamation of all those data sets.

Underneath the lending and the research is the idea of a good job. What does that mean, and why small businesses?

Gupta: Our affordable capital and our mentorship are for small business owners who are largely lower and moderate income, so that they and their workers have economic mobility through the power of a good quality job. Half of working Americans are employed at small businesses, and they are the hardest to reach. They don’t have big teams or HR resources, and a lot of economic mobility work is focused on medium and larger companies. How do we complement what they don’t have access to and give them a feedback loop, with their consent and their workers’ consent? Then, knowing what’s working and not working, we shape the ecosystem that shows up for small business owners: capital providers, technical assistance providers, policy makers, other funders. We want that amplifier effect. It is meant to shape an ecosystem with research-driven insights.

Shenoy: For over a decade, PCV has been a leader in our field on worker voice and on what it means when we say good jobs—really getting at the definitions of a good job and the policy implications. Those are the audiences we have in mind when we put out this kind of work.

Nonprofits
Nonprofits

Turn limited resources into lasting impact. Generate grant proposals, track program outcomes, and free your team to focus on serving your community.

Read more
“Claude helps us reach many more people.”
Bulbul Gupta President, Pacific Community Ventures

You take this work beyond PCV, too. Who else are you building for?

Shenoy: The Radiant Data Hub is one of the programs I oversee at PCV, and its mission is to augment the data and AI capabilities of other mission-driven investors. We focus on peer CDFIs, but if others are doing similar, mission-aligned work, we are open to working with them as well. A recent example is an organization called Sheconomy. The founder, Janine, wanted to model what today’s world would look like if, back in 1925, women had earned just as much as men and been just as represented in the economy and politics. We used Claude to help tie historical economics research together into the data-backed headlines behind their national campaign.

What’s the larger goal behind a campaign like that?

Gupta: The activation is getting people who have never seen themselves as an investor to reimagine what the world could look like if they used the economic power they already have. The work Janine does, and that several of us do in our own ways, is to activate women to see themselves as investors. In 2017, for the first time in U.S. history, women owned 51% of the assets in this country. With the $53 trillion wealth transfer happening from boomers to Gen X and millennials, women control more and more. Janine runs a national network called Invest for Better, and there are so many other circles of women investing in women.

What’s next on your list?

Shenoy: One thing I’d love to build with Claude is our own internal knowledge base. Like any nonprofit, we’re sitting on so much information, and much of it in our staff’s heads in different shapes and forms. I’d love to wrap that all up into something rich enough that everyone at PCV can self-serve when they need a historical data point or a stat for a report. I know we can get there.

Gupta: The bigger thing we are building toward is a national financial model designed for underserved entrepreneurs and communities, built from the data of CDFIs across the country rather than borrowed from anyone else.