Case study | Claude Platform

Palo Alto Networks accelerates secure software development with Claude and Google Cloud

Industry:
Cybersecurity
Company size:
Large
Product:
Claude Platform
Partner:
Google
Location:
North America

20-30% increase

in feature development velocity

3,500 developers

onboarded and ramping up

Palo Alto Networks, the world’s largest cybersecurity company, uses Claude on Google Cloud to enhance developer productivity while maintaining their stringent security standards across their global engineering organization.

With Claude on Google Cloud, Palo Alto Networks achieved:

  • 20-30% increase in feature development velocity
  • Reduction in new developer onboarding time from months to weeks
  • Onboarded 2,500 developers, ramping up to 3,500 in the coming months

Meeting the opportunity for AI-accelerated cybersecurity

Palo Alto Networks saw a powerful opportunity: using generative AI to stay ahead of both competitors and bad actors in the rapidly evolving cybersecurity landscape. As the world’s largest cybersecurity company, they recognized that generative AI could help them deliver secure, high-quality software faster while maintaining their strict security standards.

Before evaluating AI solutions, the engineering team at Palo Alto Networks mapped the entire software delivery process to identify where developers spent most of their time and where errors were most likely to occur. Their analysis revealed that while developers spent 30-35% of their time in initial development, this phase was also where the most critical issues emerged. “If a bug is found later, that’s what costs money and reputation and customers are not happy,” said Gunjan Patel, Director of Engineering at Palo Alto Networks. This insight guided them to focus their AI implementation on early development stages for maximum impact.

Why Claude on Google Cloud

After evaluating multiple AI solutions, Patel’s team chose Claude on Google Cloud for several key reasons. Claude consistently demonstrated superior performance in coding tasks while maintaining high accuracy and security standards. “Anthropic prioritized safety and security a lot more than other LLMs. They discuss security and safety implications in every meeting. As the largest cybersecurity company, that’s a big deal for us,” said Patel.

Using Google Cloud provided significant advantages. Patel said, “Google has nailed the unit measurement with GSU (Generative Service Units). They’re granular, usage-based, with flexible commitment periods and pricing structures.” Combined with provisioned throughput capabilities, this enabled Palo Alto Networks to scale their AI implementation efficiently. The seamless SDK integration was crucial for deployment. “The SDK to integrate provision throughput was seamless. We just changed the endpoint and it just worked,” said Patel.

Transforming the developer experience with specialized Claude models

Palo Alto Networks employs different Claude models for specific development tasks. They use Claude 3.5 Haiku for real-time code completion and Claude 3.5 Sonnet in IDE code chat for complex tasks like architectural explanation and complex code generation. Having development, explanation, and debugging tools integrated into an IDE helps maintain a developer’s flow state and reduces context switching..

For new developers:

  • Reduces onboarding time from months to weeks
  • Enables understanding of complex codebases without extensive senior developer support
  • Facilitates faster contribution to production code

For experienced developers:

  • Acts as an always-available pair programmer
  • Assists with complex debugging and architectural decisions
  • Provides instant feedback on code quality and performance optimization

Measurable impact across the organization

Claude’s implementation has transformed software development at Palo Alto Networks. New developers can now contribute meaningfully within weeks, instead of taking months to fully understand and contribute to complex codebases. In the pilot program, junior developers with no prior knowledge of a complex product completed integration tasks 70% faster with Claude’s assistance.

Looking toward an AI-enhanced future

Palo Alto Networks envisions AI fundamentally transforming the software development lifecycle. Patel and his team are mapping out how AI will reshape development processes that have remained unchanged for decades. “Software development lifecycle was designed before the AI era, and our CEO’s hypothesis is that it’s going to change. We probably won’t have all these stages and complicated software development processes,” said Patel.

The company is already pioneering innovative uses of Claude, including an AI post-processing system which improves the code quality and security in CI/CD. This system automatically improves variable names, adds code comments for readability, and generates unit tests—all while maintaining Palo Alto Networks’ rigorous security standards.

Palo Alto Networks is creating a new paradigm for secure, efficient software development by combining Claude’s advanced AI capabilities with Google Cloud’s enterprise-grade infrastructure and unified AI development platform. Their implementation shows how enterprises can leverage AI to transform development practices while maintaining high security standards. As they scale to thousands more developers, Palo Alto Networks is showing how AI can enhance human capabilities rather than replace them—enabling teams to build better, more secure software that protects organizations worldwide.