Case study | Claude Platform

Panorama unlocks student success with Claude in Amazon Bedrock

Industry:
Education
Company size:
Small
Product:
Claude Platform
Partner:
AWS
Location:
North America

25% of U.S.

student population served

11 states

AI platform implementation

Panorama empowers K-12 educators with Claude-powered AI tools that transform fragmented student data into actionable insights while maintaining strict privacy standards for sensitive educational information.

With Claude in Amazon Bedrock, Panorama delivers:

  • Service to over 25% of the U.S. student population
  • AI platform implementation across 11 states
  • Integration of data from multiple disconnected school systems into unified student profiles
  • Secure processing that protects sensitive student information

Breaking down educational data silos for better student outcomes

School districts struggle to understand student needs holistically because critical data exists in numerous disconnected systems. “One of the biggest challenges for school districts is that their data is fragmented across different systems. Student grades, assessment results, and screening data all exist in separate places, making it nearly impossible to get a complete view of how students are performing,” explains John Kennedy, formerly founder and CEO of Mesa (acquired by Panorama in 2023).

This fragmentation creates barriers to identifying struggling students and providing timely support. The pandemic worsened these challenges, with Kennedy noting “About 20% of students nationwide are now chronically absent, missing over 10% of school days, making coordinated support even more crucial.” With 14,400 districts operating independently, there’s no centralized approach to addressing these widespread educational challenges.

Selecting Claude for education-grade security and performance

Panorama chose Claude for its performance quality and robust security capabilities essential for handling sensitive student information. Kennedy explains, “Claude outperformed alternatives in our internal evaluations while meeting our strict security requirements.” The security dimension was critical because “Standard AI tools that improve by learning from user interactions simply cannot be used with sensitive student data due to privacy concerns.”

Using Amazon Web Services (AWS) to implement Claude in Amazon Bedrock allowed Panorama to create an AI solution that maintains strict data privacy standards while working with specific student data context.

“Using Claude in Amazon Bedrock addresses data security concerns completely, ensuring we fulfill our obligation to protect sensitive student information while still delivering powerful AI capabilities,” Kennedy emphasizes.

The true value of these AI models in education is their ability to use detailed student information to create personalized support. The challenge has always been doing this while protecting sensitive student data. Amazon Bedrock’s secure and private infrastructure combined with Claude’s security features solves this problem by creating a secure environment where Panorama can analyze student data while still complying with district privacy requirements and regulations. This approach ensures schools can benefit from AI-powered insights without compromising their legal and ethical obligations to protect student information.

Powering personalized education through AI-enhanced data analysis

Claude powers multiple AI capabilities across Panorama’s educational platform:

  • Solara platform: A purpose-built generative AI tool that processes student data while maintaining privacy compliance
  • Dynamic data summaries: Generation of personalized insights from multiple educational data sources
  • Pattern recognition: Identifying trends and connections across datasets to develop targeted interventions
  • Strategic recommendations: AI-driven guidance for educators developing personalized support plans

These capabilities address what Kennedy describes as a foundational need in education. Kennedy shares, “By creating a complete view of each student that integrates data from all district systems, we can provide powerful insights while maintaining full compliance with data privacy requirements through Claude’s security protections.”

Creating AI adoption blueprints for the future of education

Panorama’s Claude implementation has expanded to 11 states, helping districts like Boston Public Schools and Laguna Beach Unified transform student support. The integration enables districts to identify patterns across previously disconnected information, detect at-risk students earlier, and develop tailored support strategies. Rather than burdening educators with another technology, Claude streamlines their work by automatically generating insights that would otherwise require hours of manual analysis.

Panorama envisions AI as a transformative force for building more responsive learning environments. Kennedy says, “We’re creating implementation models based on real educational data that districts can share, establishing clear pathways for responsible AI adoption.”

Panorama aims to “increase capacity in K-12 education when it’s most needed—reducing teacher burnout while enabling personalized learning experiences” by developing education-specific AI implementations. This helps districts embrace AI’s potential in ways that complement existing practices, positioning educators and students for success in an AI-influenced world.

Enterprise

Security, compliance and admin controls for your whole team.

US$20 + tax

Per seat / month, billed annually.
Usage is charged at API rates, based on what your team uses. Annual commitment required. Minimum 20 seats.

Need help with your rollout? Contact sales

Usage limits (opens in new tab) apply. Prices shown don’t include applicable tax. Price and plans are subject to change at Anthropic's discretion.