Case study | Claude Platform

Panther launches AI security teams can trust, powered by Claude in Amazon Bedrock

Industry:
Cybersecurity
Company size:
Small
Product:
Claude Platform
Partner:
AWS
Location:
North America

70% reduction

in alert fatigue through automated triage

60% faster

alert triage and response times

Panther, the security monitoring platform for the cloud, has launched powerful new AI capabilities powered by Claude in Amazon Bedrock. With this integration, security teams can apply Claude’s advanced reasoning directly to their detection and response workflows to accelerate investigations, enhance signal clarity, and drive faster, more accurate decisions.

Working with Anthropic and AWS, Panther enables customers to:

  • Create trusted, tailored security alerts with low latency
  • Normalize and centralize logs in a security data lake
  • Identify and prioritize critical security signals through AI analysis
  • Reduce alert fatigue by up to 70% through automated triage
  • Decrease mean time to resolution for security incidents

Transforming security operations: Panther’s AI-driven approach

Security teams face a fundamental challenge that goes beyond just alert volume: the nuanced, context-dependent nature of alert triage that demands meticulous attention to detail across disconnected systems. “While detection engineering helped tame the noise, we still have a fundamental challenge: analyzing massive volumes of security signals at human speed,” explains Jack Naglieri, Panther’s founder. “Traditional automation follows predetermined paths, while AI agents can adapt, learn, and make informed decisions based on the broader context and history of your environment.”

Panther’s AI agent, powered by Claude in Amazon Bedrock, transforms this paradigm by recognizing patterns that analysts might miss and eliminating the mental context-switching tax that burdens analysts pivoting between tools. This intelligent analytical layer operates at machine speed with transparent, human-like reasoning, allowing security teams to focus on strategic threat hunting and incident response—areas where human intuition and creativity remain irreplaceable.

Why Panther chose Claude

After evaluating multiple AI models for their security monitoring platform, Panther selected Claude for its superior reasoning capabilities. “We selected Claude for its unmatched creativity and reasoning abilities in security rule writing, alert triage, and analysis,” said Naglieri. “The model’s contextual understanding and ability to process complex security scenarios stood out in our evaluation. The flexibility to choose smaller models like Haiku for simpler summarization tasks helps us optimize costs, while leveraging Claude 3.5 Sonnet for more sophisticated analysis provides the perfect balance of performance and efficiency.”

Delivering rapid AI-innovation with privacy and security

Panther’s integration with Amazon Bedrock transforms how its customers leverage AI for security monitoring without sacrificing data privacy and security controls. The architecture leverages Amazon Bedrock’s enterprise-grade infrastructure to deliver Claude’s capabilities within a customer’s own secure environment.

Panther’s decision to implement Claude in Amazon Bedrock was driven by security and privacy. “The biggest thing is privacy and the single tenancy nature of Panther,” said Naglieri. “It gives customers a way to access Claude foundation models directly through Amazon Bedrock.” This means each customer’s security data stays within their own AWS environment, never traversing the public internet or being exposed to shared infrastructure.

“Amazon Bedrock and Claude have fundamentally changed the way we build and ship AI at Panther,” said William Lowe, Panther’s CEO. “It lets us focus on what matters most: solving real customer problems while keeping their data private and secure. Our AI agents triage alerts, write queries, summarize context, and add compliance-ready comments within the customer’s own trusted environment. This leads to faster response times, less manual toil, and stronger security outcomes.”

Through Amazon Bedrock’s single-tenant deployment model, each customer benefits from:

  • Complete data isolation within their own Amazon Web Services (AWS) environment
  • Direct integration with existing AWS security tools and services
  • Granular control over data handling for compliance requirements
  • Secure proxy access to Claude’s capabilities without exposing sensitive data
  • Up to 60% faster alert triage and response times

The deployment architecture enables rapid scaling and seamless updates. “Accessing the service through account-level integration really speeds things up,” said Lowe. “Each new Panther instance deploys in its own AWS account, providing true isolation while maintaining consistent security controls.”

Claude powers intelligent security operations

Panther uses Claude predominantly for agentic tasks, focusing on interactive analysis, correlation, and resolution of security alerts. “Claude is especially great at reasoning when several data points are presented that provide context for why a behavior is happening and who is involved,” said Naglieri.

The platform leverages Claude’s capabilities to power key security functions:

  • Interactive analysis and correlation of security alerts
  • Automated alert triage at junior/mid-level analyst capability
  • Recommending security rule refinement
  • Detection-as-code feedback loops
  • Novel pattern detection across enterprise data

“Security teams are best served to create signals relevant to them, while Claude can be our first line of defense in judging the overall risk level,” said Naglieri. “This pattern is very scalable and high fidelity versus always putting a human on the receiving end.”

Building the future of AI-powered security

“We believe a multi-agent security monitoring platform can reduce the overall mental load of running a security operations program while improving alert quality, triage time, and proactive identification of suspicious patterns across your Enterprise,” said Naglieri. Panther plans to incorporate Claude into more vertical use cases in the security team, including rule writing.

This vision goes beyond automation—it represents a fundamental shift in how security teams protect organizations. By handling repetitive, time-intensive tasks that previously consumed analysts’ bandwidth, AI frees human experts to focus on what matters most: staying one step ahead of attackers and preventing threats before they materialize.