Case study | Claude Platform
How Parcha built a universal customer diligence agent in two weeks with Claude Agent SDK
“The world’s leading fintechs and banks use Parcha to scale their customer due diligence processes with AI. But one of the challenges we’ve always faced is how to scale our product to capture all the unique workflows of every fintech or bank, which has limited the types of customers we could serve. By adding the Agent SDK to our platform, our product can now adapt to each of our customers’ unique needs on the fly, without the need to use a complex workflow editor, which means we can unlock more use cases and customers than ever before.”
—Miguel Rios Berrios, CTO
Parcha empowers banks and fintechs to onboard customers efficiently with stronger compliance. The company serves some of the world’s largest fintech companies, including Airwallex, Pipe, Flutterwave, and Alloy, helping them navigate complex regulatory requirements while maintaining rapid growth.
With Claude, Parcha:
- Builds generalizable customer due diligence agents that pass rigorous model governance evaluations while meeting the unique needs of every customer
- Enables the product to serve more types of customers through dynamic workflow adaptation
- Develops fully agentic open-source intelligence research capabilities in just two weeks
The problem
Financial institutions face a paradox: they all need to monitor transactions and conduct customer due diligence, but each does it differently. Traditional approaches led engineering teams to build rigid workflows for specific customers that were nearly impossible to adapt for others. Parcha had spent two years developing their own workflow engine, but needed to make it work more naturally and flexibly across their entire customer base.
Beyond their enterprise clients, Parcha recognized that compliance analysts at every institution spend hours conducting open-source research on businesses and individuals using Google—work that’s time-consuming, unauditable, and difficult to standardize.
Why Claude Agent SDK
After two years building with Claude models, Parcha selected the Agent SDK based on proven results and deep familiarity with its capabilities. “Our bank-grade compliant tools are built and certified using Claude models, passing some of the most challenging model governance evaluations in the industry,” Miguel Rios Berrios, CTO, explains. The team chose Claude specifically for its extended reasoning capabilities and reliability—critical factors for compliance applications where errors have regulatory consequences.
The Agent SDK allowed Parcha’s existing product to gain new flexibility. Rather than building separate workflows for each customer’s unique requirements, the Agent SDK enables their product to adapt dynamically on the fly.
Building adaptive compliance systems
“Before the Agent SDK, a significant part of our energy was spent on dealing with edge cases and building rigid workflows that, while they solved the problem for most of our current customers, were very hard to generalize to a broader set of use cases,” the team explains.
With the Agent SDK as a key component of their agentic engine, Parcha’s engineers now focus on building tools and LLM applications that solve real problems while strengthening regulatory programs. Transaction monitoring illustrates the shift: every bank needs to monitor transactions, but the criteria vary wildly. One institution flags transactions over $10,000 to certain countries, while another monitors velocity patterns or merchant categories. Previously, each variation required custom code. Now, Parcha’s Agent SDK-powered system adapts to these requirements through configuration, not reconstruction.
Parcha built a service extending Agent SDK functionality to any fintech standard operating procedure. The system monitors transactions across multiple dimensions, evaluates counterparties through complex decision trees, performs in-depth analysis of businesses and individuals with bank-grade accuracy, and handles varying compliance requirements without rebuilding core systems.
Universal agent for compliance analysts
Parcha’s enterprise solution required lengthy sales cycles, deep integrations, and custom implementations for each institution. When the team started using the Agent SDK for their own engineering workflows, they realized this agentic framework could power customer-facing compliance workflows that reach analysts directly.
With the Agent SDK, Parcha developed a fully agentic open-source intelligence research product in just two weeks—essentially “Perplexity for AML compliance.” “The Agent SDK unlocked this capability—we literally would not have built this product without it,” Miguel notes. “It allows us to reach every compliance person with a solution out of the box, in the same way that coding agents put power into every engineer’s hands.”
The outcome
Parcha delivers workflows that adapt to each financial institution’s unique requirements while maintaining rigorous standards. Compliance processes that previously required months of custom development now deploy rapidly with institution-specific configurations. Engineering teams have shifted their focus—no more edge cases, no more rigid workflows.
For Parcha’s clients, this means faster onboarding, stronger security, and the ability to innovate without regulatory friction. By enabling their product to adapt dynamically to each customer’s unique due diligence process, Parcha can serve more types of customers in a more self-serve way.
“We look forward to working with Anthropic on changing how large fintechs and banks use AI to modernize and automate their operations,” Miguel says. By building on the Agent SDK’s capabilities, Parcha aims to enable banks to scale faster, serve customers more effectively, and continue accelerating innovation in financial services.
“We look forward to working with Anthropic on changing how large fintechs and banks use AI.”

