Case Study
Scaling AI for over 12K employees
Results
- 12,000+: Claude Enterprise monthly active users
- 45 min: Average time saved per sales team member per week
Background
PayPal operates one of the world’s largest digital payments networks, trusted by hundreds of millions of consumers and merchants. As a globally regulated financial institution, it builds and ships technology that meets a heightened, complex set of compliance requirements.
Impact
Claude and other tools now enable how many of PayPal’s employees work and the intelligence it delivers to its customers. More than 12,000 PayPal employees now use Claude across product, technology, and sales. Claude Code is among the most-used AI tools on its technology team.
Teams from PayPal’s product organization can now self-serve their product analysis and dashboard creation through Claude. Its product team built a custom MCP server for data queries and retrieval, reducing reliance on engineering and data analysts.
Merchant underwriting, compliance review, and deal cycles are enhanced with Claude, increasing review efficiency and consolidating data that were previously spread across multiple siloed tools. Reviews that once took hours now take a fraction of the time. Since August 2025, PayPal’s sales team has used a custom-built plugin specifically for pipeline management and account risk review, saving an average of 45 minutes per user per week.
Account management teams use AMOS (an Account Management Operating System), an AI-powered analytics platform built on Claude, to get portfolio insights, merchant health diagnostics, and pipeline intelligence in minutes instead of days. This AI-powered analytics platform replaces manual dashboarding with conversational access to live data. AMOS has cut report prep time to 5–10 minutes and surfaces weekly merchant growth signals, some of which were previously undetected. This frees up account managers to spend more time with merchants.
In addition, PayPal is a partner on Anthropic’s AI Fluency for Small Business course, which helps small business staff—whether in customer interactions, back-office management, supply chain operations, or leadership—build practical collaboration skills.
“In 2025, we gave our employees access to the leading AI tools and let the results speak for themselves. What tells me Claude has become a trusted collaborator at PayPal is that our people now turn to it as an everyday thought and execution partner.”

