Q&A | Claude

Pendo closes the gap between shipping fast and shipping well with Claude Managed Agents

Industry:
Software
Company size:
Medium
Product:
Claude Managed AgentsClaude Code
Location:
North America

90% success rate

On PM-reviewed evaluation sets for Claude-powered agent tasks

3 months to build an AI-native product

processing billions of data points using Claude Managed Agents and Claude Code

Claude Managed Agents: Get to production 10x faster

We're launching Claude Managed Agents, a suite of composable APIs for building and deploying cloud-hosted agents at scale.

Read more

Pendo provides product analytics and AI tools that help companies understand user behavior and act on it to drive product adoption. Over the past few months, the company has been building Novus, a product that detects and fixes usability issues in customer applications. The system runs on Claude Managed Agents. We spoke with Zain Lakhani, Pendo’s Chief AI Officer, about how Managed Agents powers their AI-native product.

What is Pendo building with Claude?

Zain Lakhani, Pendo: Our users used to be product managers looking at dashboards. Now they’re product engineers shipping code. That changed everything about what we needed to build. Most of what we’re building now is around detecting what’s going on inside your application, then cross-referencing that with your codebase to suggest fixes. A sample use case: we see a drop-off in a funnel, look at the code, and say, “This button is positioned below the fold. There’s a lot of drop-off here. Here’s a fix.” The underpinnings of all that are deployed with Managed Agents.

Tell me about Novus. What problem is it solving?

Lakhani: Product managers are becoming developers now. They’re coding, they’re shipping fast, and quite frankly, a lot of what’s going out is difficult-to-use software that struggles to meet its adoption and retention goals. And it’s not just PMs. Even developers using AI coding tools are shipping faster and doing so many multi-threaded tasks, four tickets at once, that a lot of code is hitting production without the user acceptance testing it would have received before. The velocity is there, but the feedback loop isn’t keeping up.

Novus is our answer to that. The idea is: you’ve shipped something, but you don’t know what to ship next. You know something is broken, but you don’t know what. Our approach isn’t to slow anyone down. It’s: keep going fast and we’ll fix it right after. Let’s see how users are responding and try to optimize within minutes.

We’re building this for what we call “product engineers.” If we were building a tool from scratch for that persona, this is what it would look like.

You tried building this before Managed Agents. What did that look like?

Lakhani: We learned pretty quickly that we’re not a coding agent company. We don’t want to be a coding agent company. The bulk of our intelligence, we want to offload onto a cloud agent and inject our own expertise: how do you instrument product analytics for a rapidly evolving product, what’s the best way to use that data and what does good product usage look like. Then we lean on Claude’s intelligence for the heavy lifting.

We spent about three months trying to get there on our own. We tried different homegrown solutions and it didn’t work for us. Without Managed Agents, we were responsible for all the infrastructure around the agent itself. Session management, for example: sessions were stored on disc, and we had to locate them, retrieve them, upload them, and re-download them for every interaction. The shared memory layer required the same kind of manual work.

How quickly did Managed Agents get you to production?

Lakhani: About three days. We’d been asking for the things Managed Agents provide. Session management, shared memory, sandboxing. Those were all gaps we had to fill ourselves before. Now every time we start a customer workflow, we spin up a Managed Agents session on the cloud. We don’t route through our own infrastructure for the intelligence anymore. We go directly to Claude. We give it a copy of the customer’s question, the intelligence insights, what we learned from past sessions, and we pair that with our Pendo data. Then it returns results.

Three days versus months of trying to build it ourselves.

“We don’t route through our own infrastructure for the intelligence anymore. We go directly to Claude.”
Zain Lakhani Chief AI Officer, Pendo

Walk me through how Novus works when it finds an issue.

Lakhani: A user links their codebase on GitHub and installs a Novus snippet that detects clicks and records session replays. Novus surfaces insights continuously. It might say, “We noticed a drop in this funnel from checkout to order confirmation. There are a bunch of flags. Here’s a PR.” That pull request is generated by Managed Agents.

Behind the scenes, every time the agent runs on top of a customer’s codebase, we give it MCP tools to talk to the underlying Novus data. So if it’s looking at the checkout page, it also knows that page gets a thousand clicks a day but the funnel conversion to order confirmation is only 3%. It looks at the click data, the session replays, the funnel metrics, and then reviews the code files between those steps to find fixes.

We also expose everything in Novus as an audit trail. When developers are looking at a ticket that says “checkout page is broken,” they can talk to Novus to figure out the exact details: where were the rage clicks, where did the session replay go blank, what’s happening in the funnel. When you call our MCP from Claude Code, we spin up a managed agent session behind the scenes to do that research and return results.

Over 90% of our customers who use the MCP and skills are using them inside Claude Code. We found that skills are really important, because otherwise you’re kind of guessing on how to use the MCP effectively.

What made you confident enough to use Managed Agents for Novus?

Lakhani: We actually started with a different provider and tried to build our own harness. Then we noticed that internally, nobody on our engineering team was using that provider for their own coding. So we looked at Claude Code, and then we found Claude Managed Agents.

A few things stood out. The sub-agent architecture lets us define agents in plain language. We tried other frameworks where you have to write a ton of code, construct your own graphs and nodes. With Claude, our designers and PMs are the ones defining the sub-agents and how the intelligence should work. They don’t need to be engineers to do it.

We also have a very large tool set. We collect billions of data points daily, trillions total. We needed the agent to manage its own tool searching and routing across more than 150 tools without us defining every decision path. With other providers, we had to build that routing logic ourselves. With Claude, we gave it 150 tools and said, “Here’s what to call when.” It handled it. We know what we do best, which is product analysis. We leave the coding and reasoning to Claude.

And then the evaluation results made the decision clear. Our eval sets are a little different from traditional evals. Rather than running against synthetic benchmarks, we have actual product managers going through the results line by line and saying yes or no. That’s a much harder bar than a benchmark score because these are the same people who would reject the output in production. The agent had a 90%+ success rate against that standard.

We looked at that number and said, why would we switch? Right now all of our tasks use the most capable model. We’re OK with burning token spend in exchange for intelligence. Whatever is the smartest, all the time. We’ll figure out optimization later.

The benchmarks blew us away to the point where even the naysayer PMs couldn’t tell if it was a human that did it or the agent.

How did Novus go from idea to product?

Lakhani: Novus started as me and our CEO building together. Just the two of us were able to ship production software with the Agent SDK. That’s what convinced us this was real. If two people, one of whom is also running a company, can build and launch a product, the barrier to entry is much lower than people think.

Beyond the product, how is Pendo using Claude internally?

Lakhani: All of our engineers are on Claude Code. But it goes well beyond engineering. We’ve got an in-house package of skills that we distribute to employees: finance skills, Excel skills, some from the public library and some custom. We’ve set it up so everyone can code inside Claude Code through a virtual desktop.

Our finance and people analytics teams use it for everyday work. They’re querying financial data, building board memos, creating dashboards. One thing we found is that Claude Code produces higher fidelity outputs than alternatives for presentations and internal tools. People are building web pages and dashboards that get deployed and shared internally. These aren’t one-off analyses. They stick around.

The pace of progress for our strongest adopters is stunning. It makes our people feel powerful. You don’t need a full dev team to build something useful. Build like an engineer. Think like a team of ten.

For Pendo, building Novus was more than a product decision. It was a signal about where software development is heading. As teams ship faster with AI, the gap between what’s deployed and what’s understood grows. Novus exists to close that gap automatically. With Claude handling the infrastructure, reasoning, and tool routing, Pendo’s team can focus on what they know best: turning real user behavior into better products.

AI agents
AI agents

Build powerful AI agents that reason through complex problems and execute tasks autonomously with reliable results.

Read more
“The benchmarks blew us away to the point where even the naysayer PMs couldn’t tell if it was a human that did it or the agent.”
Zain Lakhani Chief AI Officer, Pendo