Case study | Claude Platform

Pensive offers personalized AI teaching assistants for higher ed with Claude

Industry:
Education
Company size:
Small
Product:
Claude Platform
Location:
North America

60x faster

feedback cycle - grading in minutes vs days

7% increase

in student midterm scores

Pensive uses Claude to create AI teaching assistants that transform higher education, providing an AI Grader that reduces grading time by half and an AI Tutor that provides a 24/7 personalized learning experience at top universities.

With Claude, Pensive delivers measurable results:

  • Cutting grading time in half
  • 7% increase in student midterm scores in large intro CS courses
  • 5x increase in student questions during discussion sections
  • 15-20% higher accuracy in converting PDFs to interactive worksheets after switching to Claude 3.5 Sonnet
  • Additional 5% accuracy improvement with Claude 3.7 Sonnet

Meeting the challenges of modern higher education

Yoonseok Yang founded Pensive during his undergraduate years at UC Berkeley after experiencing the limitations of large university settings firsthand. Yang said, “UC Berkeley is a huge public school where the student-to-teaching assistant ratio and support are limited compared to private or smaller schools.” This experience highlighted how difficult it is for students to get personalized help in large educational environments.

Pensive aims to build an AI Teaching Assistant (AI TA) that supports a team of human TAs and provides personalized learning experiences to students. Seeing many AI tools for students being acknowledged as cheating tools by instructors, Yang wanted to build an AI TA that advances students’ critical thinking skills. Yang said, “We wanted to become an AI TA endorsed by institutions and loved by educators rather than being viewed as a cheating tool.” This approach led to partnerships with instructors at top institutions like Columbia University, Harvey Mudd, and even Yang’s alma mater, UC Berkeley.

Why Pensive chose Claude for their AI teaching assistant

After evaluating multiple AI models, Pensive now uses Claude for the majority of their product features based on its performance in educational contexts.

“Claude is consistently the most accurate and reliable model in quality and cost,” said Yang. Switching to Claude 3.5 Sonnet showed 20% increase in grading accuracy and 15% increase in accuracy converting PDFs to interactive worksheets, which is used to build an accurate AI tutoring experience.

Beyond performance metrics, Claude’s instruction-following capabilities were essential for maintaining academic integrity. Yang noted, “Claude models follow instructions better than other models.” This matters for enforcing educational policies, like requiring students to show their work before receiving help.

Pensive’s platform includes instructor-controlled AI policy settings. “Instructors can require students to explain their thought process before getting hints,” explained Yang. When enabled, Claude enforces these policies reliably. “If students press the hint button repeatedly without explaining their approach, Claude insists they show their work first,” said Yang. This feature ensures students develop critical thinking skills—addressing a key concern for educators adopting AI tools.

How Claude powers personalized education at scale

Pensive leverages Claude to create a comprehensive educational ecosystem that addresses pain points for both students and instructors.

With Claude, Pensive is able to offer instructors:

  • AI-powered grading that halves reviewing time
  • Calibration systems that align AI grading with instructor preferences
  • Classroom analytics providing real-time visibility into student progress
  • Interactive PDF transformation, converting static assignments into dynamic worksheets
  • Customizable AI policies that enforce academic integrity standards

The AI grader calibration process is innovative. Yang says, “Often instructors start grading without a clear rubric.” Pensive’s system processes all submissions, clusters them by common mistakes, and presents representative samples with preliminary AI grades. Instructors modify the rubric and provide feedback, effectively teaching the AI to grade like they would.

By bringing in Pensive as the official AI Teaching Assistant for the course, instructors can provide the following benefits to students:

  • Interactive past exam & assignment solving experience with 24/7 available AI tutor
  • Lecture note support with cited answers from course materials
  • Real-time assistance during classroom discussion sections

Transforming education with measurable results

Pensive’s Claude-powered platform has improved outcomes for both sides of the educational equation.

For instructors, Pensive transforms course management. It saves time—instructors now grade hundreds of student exams in half the time—and provides unprecedented insight into learning patterns. “Pensive allows instructors to see each group’s activity and where they’re getting stuck,” said Yang. “This enables targeted intervention exactly where students need assistance.” This visibility helps instructors identify struggling students who might otherwise remain silent and focus their teaching energy where it matters most.

The impact for students is also clear: a 7% increase in midterm scores in large intro CS courses and a fivefold increase in questions during discussion sections. “Students appreciate being able to ask questions 24/7,” said Yang. “With the AI tutor, they get immediate help instead of waiting for their turn to ask questions of the TA.”

Yang recently published a paper in SIGCSE 2025, a top conference in CS Education, with UC Berkeley researchers showcasing the results of deploying Pensive AI TA in a CS1 course at UC Berkeley with 800 students. “Pensive significantly increased student satisfaction, collaboration, and question volume,” said Yang.

Building the future of AI-enhanced education

Pensive envisions AI teaching assistants as integral partners in higher education. Yang emphasized their aim to “supplement areas human TAs can’t cover—answering questions at 2 AM or quickly grading hundreds of submissions.”

Pensive aims to build a comprehensive learning record system. Yang explained, “The best tutor should understand a student’s complete assessment history.” This would enable personalized guidance based on each student’s demonstrated strengths and weaknesses.

Pensive is creating a future where AI enhances education without replacing essential learning skills with Anthropic’s partnership. “We view AI as a powerful technology that amplifies human creativity and motivation,” said Yang. “Our mission is to design AI systems that advance students’ critical thinking, not do the work for them.”

“Claude is consistently the most accurate and reliable model in quality and cost.”
Yoonseok Yang Co-founder, Pensive