Perplexity, a conversational answer engine, uses the Claude model family to deliver factual and relevant search results to users. By employing various models—Claude 3.5 Sonnet, Claude 3 Opus, and Claude 3 Haiku—Perplexity optimizes cost, performance, and accuracy for both its free and paid users.
- 2x faster response times with Claude 3.5 Sonnet
- 2x more accurate results with Claude 3 Opus
- <3 seconds for Claude 3 Haiku to read dense research
Using Claude to help generate answers
Perplexity is on a mission to change the way that we seek and discover information online using generative artificial intelligence. Founded in 2022, the startup integrates LLMs with information on the internet to provide users with comprehensive and contextually relevant answers to their queries. These responses include citations to help users verify the factuality of the chatbot’s sourcing.
The team at Perplexity strives to provide the best possible AI-powered search experience for its users while also balancing cost and performance. Since its launch, Perplexity has offered Claude models for users to power their searches. As new Claude models come to market, Perplexity has quickly updated its AI workflows to integrate the latest models, including Claude 3.5 Sonnet.
With the capabilities of Claude 3.5 Sonnet, Claude 3 Opus, and Claude 3 Haiku, their team has been able to add new features and functionality to their platform without compromising on cost.
Improving accuracy and performance
Perplexity’s infrastructure is built on AWS. They use AWS for core foundational cloud services like databases and container services, as well as the infrastructure for AI development via Amazon Bedrock. Perplexity uses Amazon Bedrock to serve Claude models on both the free and paid versions of its search engine, alongside Perplexity’s internally developed LLMs. Claude plays a pivotal role in helping their platform deliver an amazing user experience with relevant, concise answers.
Claude models play different roles across a variety of use cases. Perplexity uses Claude 3 Haiku, the fastest and most cost-effective model for its intelligence category, in its free tier. Haiku can read a data-dense research paper with charts and graphs in less than 3 seconds—allowing Perplexity to offer a high-quality experience for free users without affecting financial sustainability.
For paid users, Perplexity offers a choice between Claude 3 Opus and Claude 3.5 Sonnet. These models cater to users who require the most advanced reasoning capabilities and desire top performance. Claude 3 Opus outperforms its peers on most of the common evaluation benchmarks for AI systems and is 2x more accurate than Claude 2.1. Claude 3.5 Sonnet offers similar intelligence and is 2x faster than Claude 3 Opus—this performance boost, combined with its cost-effective pricing, makes Claude 3.5 Sonnet ideal for complex, context-sensitive tasks. By offering these advanced models, Perplexity provides paid users with a more premium experience.
“Claude has consistently demonstrated a remarkable capacity for reasoning and provides well-balanced answers,” says Aarash Heydari, infrastructure engineer at Perplexity. “Our users like the tone in which Claude delivers responses. We’ve customized Claude so that we can align these outputs with our ideal vision of how an answer should be presented. But even out of the box, the answers from Claude 3 Opus are excellent, and our users are happy with them.”
Looking to the future
Using the family of Claude models, Perplexity can continue to provide users with a search experience that is accurate, comprehensive, and trustworthy. “Our goal is to consistently deliver an exceptional question-answering service to our users,” says Heydari. “By integrating Anthropic’s most advanced Claude models with our RAG system, we’ve found a winning formula that helps us meet the needs of our free and paid users.”
Looking ahead, Perplexity will continue to work with Anthropic to push the boundaries of AI-powered search. The company will explore new ways to build on Claude’s capabilities and help users discover factual and contextually relevant information more efficiently.
“We want to serve the best AI and make sure that we give such a good experience to our users that they feel like they can’t get it anywhere else,” says Heydari. “We’re excited to work with Anthropic to further customize the Claude 3 models to behave in ways that are tailored specifically to our service. There is immense potential in using Claude as a base model so that we can serve our users in the best possible way.”
