Case study | Claude Enterprise

The Patrick J. McGovern Foundation standardizes grant evaluation with Claude

Industry:
GovernmentBeneficial Deployments
Company size:
Small
Product:
Claude Enterprise
Location:
North America

Hundreds of grants

processed since launching Grant Guardian

100+ philanthropies

using Grant Guardian across US

The Patrick J. McGovern Foundation, a global philanthropy focused on AI and data for good, uses Claude to revolutionize how grant makers evaluate nonprofits. Their Grant Guardian tool transforms financial due diligence from inconsistent manual work into standardized analysis, delivering accurate results for hundreds of organizations while saving hours of document review.

Key results with Claude

  • Processed hundreds of grants since launching Grant Guardian
  • Eliminated hours of manual work transcribing and cross-checking financial documents
  • Achieved consistent evaluation standards across all grant reviews
  • Replaced inefficient spreadsheet processes prone to manual error

Grant evaluation becomes a guessing game without proper tools

The philanthropy sector faces a persistent challenge with financial due diligence—the process of reviewing nonprofit finances before awarding grants. This critical step lacks standardization across the industry, creating inefficiencies and inconsistencies that hurt funders and applicants. Many organizations rely on staff without specialized financial training to analyze complex documents that arrive in various formats, leading to time-consuming manual work and potential errors.

PJMF faced these problems firsthand in their own grant making process. Nick Cain, the Foundation’s Vice President of Strategy & Innovation, said, "Documents come in different formats, so you're left doing inefficient work hunting through them to find the right numbers. You might transcribe things incorrectly."

Recognizing that this broken process wastes time on both sides, and as one of only a few private foundations with an in-house team of engineers and data scientists, PJMF decided to build a solution for the whole philanthropic sector, and chose Claude to do it.

“Philanthropy has often worked at a disadvantage—navigating complex and important decisions with technology that's not fit for purpose,” says PJMF President Vilas Dhar. “Grant Guardian is an early example of how AI systems like Claude can support a different kind of practice that helps foundations engage more thoughtfully, understand more deeply, and better align their work with the needs of partners at the frontlines of social change.”

Nonprofits spend hours reformatting documents while grant makers struggle with inconsistent analysis. Their approach would standardize financial review while maintaining the human judgment essential to thoughtful philanthropy.

Selecting Claude for secure financial document processing

PJMF evaluated multiple AI models for their Grant Guardian tool, ultimately choosing Claude based on factors that aligned with their mission as a responsible AI-focused philanthropy.

One main driver of the foundation’s decision was the value alignment with Anthropic. They particularly valued Claude's commitment to data privacy—a crucial consideration when processing sensitive financial information from nonprofits.

Since Grant Guardian would handle confidential financial documents and grant applications, PJMF needed absolute confidence in their AI partner's data handling practices. Claude's approach to privacy made it the clear choice for processing sensitive information while maintaining the trust essential to philanthropic relationships.

How Claude powers smarter grant evaluation

Grant Guardian uses Claude to transform how financial documents get reviewed and analyzed. When nonprofits submit their financial materials—regardless of format—Claude extracts key metrics and organizes them into standardized profiles that match each funder's specific criteria and values.

The tool's flexibility allows organizations to configure their evaluation parameters based on their grant-making philosophy. For example, funders focused on supporting emerging organizations can adjust settings so that newer nonprofits with shorter financial histories aren't automatically flagged as high-risk. Claude processes these varying document formats and identifies relevant financial indicators without requiring nonprofits to reformat their materials.

Instead of producing a simple yes-or-no decision, Grant Guardian helps grant makers identify areas needing further conversation or clarification. "We do not position or expect the tool to be used as the deciding factor," said Cain. "We're not trying to spit out a single composite score that says yes or no. We're trying to standardize the process of identifying areas where you need to clarify or have deeper conversations with the nonprofit you're considering supporting."

This approach enables direct comparison across grant applications while keeping human judgment at the center of funding decisions.

Building confidence through consistency and accuracy

Grant Guardian, now used by over 100 philanthropies across the United States, has transformed PJMF’s internal processes while delivering measurable benefits to the broader philanthropic community. The tool eliminates the variability that previously characterized their evaluation process, where different staff members might interpret the same financial information differently.

Previously, PJMF used an Excel-based process where staff were trained to extract specific financial metrics. However, they frequently encountered edge cases that required individual judgment calls. Cain explained, "People would add comments saying they pulled in a number but noticed the date cutoff was different, so they did some back-of-the-envelope math to adjust it. That was reasonable, but the next person wouldn't necessarily make the same decision." Now the foundation achieves consistent analysis across all applications, with standardized logic applied to every financial review.

The impact extends beyond internal efficiency to the organizations they serve. For example, United Way affiliates and other grant makers using the tool report significant time savings and increased confidence in their processes. "Compared to our previous manual financial due diligence process, Grant Guardian has made everything simpler, saving us significant time and money,” said Sabra Williams, IT Manager at the United Way of Greater Philadelphia and Southern New Jersey. “In the past, we’d relied on volunteers and consultants because our internal team couldn’t manage the entire due diligence workload of our portfolio alone. With Grant Guardian, we were able to handle it quickly ourselves, freeing up time across our entire staff. You simply upload a nonprofit’s financial documents, and Grant Guardian automatically generates a financial report that’s easily interpretable to all, even those without an extensive finance background.”

Expanding AI's role in democratizing philanthropy

PJMF envisions AI transforming philanthropy along two critical dimensions over the next several years. First, operational tools like Grant Guardian will enable greater transparency and strategic consistency across an industry that often lacks standardized processes, helping foundations scale their impact while maintaining rigorous evaluation standards.

Second, they're focused on helping grantees leverage AI for their mission-driven work. PJMF actively trains other funders to evaluate grant proposals incorporating AI, ensuring the philanthropic sector can confidently support innovative approaches to social challenges. Their Learning Hub provides workshops and other materials to help nonprofits move forward in their AI journey.

PJMF’s approach centers on keeping humans in the loop, developing AI tools that augment rather than replace human expertise. This philosophy ensures that sophisticated analytical capabilities become accessible to organizations of all sizes, not just those with large technical teams.

By positioning AI as an operational enabler and a programmatic lever, PJMF is creating a future where all philanthropic organizations—regardless of size or resources—can make more informed decisions and support innovative solutions to the world's most pressing challenges.