Case study | Claude Platform

Postman automates the API development lifecycle with Claude for 40 million developers

Industry:
Software
Company size:
Medium
Product:
Claude Platform
Partner:
AWS
Location:
North America

Up to 1,150 hours saved per year

for developers using Agent Mode on average

Hours to production via Amazon Bedrock

Postman moved from model evaluation to a production-ready integration in hours

More than 40 million developers and 500,000 organizations use Postman to build, test, and manage APIs, including 98% of the Fortune 500. As AI agents become primary consumers of APIs alongside human developers, Postman is building AI-native tooling that automates the design, testing, and maintenance of APIs end to end. Claude models power Agent Mode, Postman’s AI assistant for automating API workflows, and a growing set of integrations that bring Postman’s API context directly into Claude Code and Claude.ai.

With Claude, Postman:

  • Selected Claude Opus 4.6 as the default model choice in Agent Mode after evaluation showed it was the best-performing model for development and coding tasks
  • Integrated via Amazon Bedrock in hours, with no infrastructure rebuild required
  • Created an AI assistant that understands APIs and can read, write, and reason across collections, tests, specs, and code
  • Built a Claude Code plugin, Claude connector, and Claude skill enabling developers to test APIs, generate client code, and sync workspaces from within Claude
  • Adopted Claude Code across Postman’s own engineering teams for daily API collaboration and testing

‍

The challenge

Fragmented APIs at enterprise scale

APIs sit at the center of modern software, but the lifecycle of building, testing, documenting, and maintaining them remains manual and fragmented. A developer working with an API endpoint typically needs to write tests, generate documentation, update the OpenAPI spec, and keep everything in sync with Git. Each step is a separate task, and any change upstream can ripple through the rest. At enterprise scale, across thousands of endpoints, this manual workflow creates drift: documentation falls out of date, tests don’t match, and standards get applied inconsistently.

Postman’s 2025 State of the API report found that 69% of developers spend more than 10 hours a week on API-related work, with testing, development and documentation being the most time consuming. Postman wanted to address this not by bolting AI onto individual tasks, but by building an AI-native experience with full context of a developer’s workflow that could act across the entire platform.

‍

Claude Platform
Claude Platform

Use the Claude API to create new user experiences, products, and ways to work with the most advanced AI models on the market.

Read more

The solution

Selecting Claude for coding performance and enterprise trust

Postman evaluated multiple model providers, measuring output quality on development and coding tasks. Claude consistently delivered the best results, particularly for code generation, a core capability in the latest version of Postman. The team also found that Claude’s single-shot performance stood out: developers preferred working with a model that delivered complete, usable outputs rather than one that repeatedly asked for confirmation. “Our customers are developers and engineering leaders who have high standards for coding tools,” said Abhinav Asthana, CEO at Postman. “Claude consistently performs at the top for development tasks.”

Beyond raw performance, the decision came down to trust and fit. Anthropic’s approach to information usage and organizational governance aligned with what Postman’s customers expect. And Postman’s products are often introduced by individual developers before expanding to enterprise-wide deployment. “The fact that Claude is available through Amazon Bedrock and that Anthropic has a mature enterprise governance story matters a lot when we’re talking to Fortune 500 teams,” Asthana added.

Integrating Claude through Amazon Bedrock was fast. “We were already using Opus 4.6, and Sonnet shares much of the same capability profile, so adding it didn’t require rebuilding anything,” said Asthana. “Once we made the call, getting up and running was a matter of hours, not weeks.”

‍

Introducing Claude Opus 4.6
Introducing Claude Opus 4.6

We’re upgrading our smartest model. The new Claude Opus 4.6 improves on its predecessor’s coding skills. It plans more carefully, sustains agentic tasks for longer, and features a 1M token context window.

The outcome

AI with full context of API workflows

Agent Mode is Postman’s AI-native assistant, and Claude models power it as the default selection. “Agent Mode is an entirely new way of interfacing with the Postman platform,” said Asthana. “Given developers’ trust of Claude, it was a natural fit for Claude to be the brains behind this product.” What sets Agent Mode apart from a generic chatbot bolted onto a developer tool is that it operates with full context of the developer’s workspace: collections, environments, tests, API history, and underlying code in native Git and filesystem workflows.

In practice, a developer can point Agent Mode at an API endpoint and have it generate a complete workflow: creating a Postman collection, writing tests, updating the OpenAPI spec, and keeping everything versioned in Git. Because Agent Mode has full context of a developer’s workspace, it can also generate a full-stack CRUD app from a team’s APIs, including frontend and backend, without switching tools. When debugging, Agent Mode can identify a failed request, locate the error in backend code, modify and fix the test, and rerun the request to confirm a successful response. “It connects model reasoning to real Postman operations like creating collections, updating tests, modifying specs, and working with Git and the filesystem. By using context from your existing collections, developers reduce manual work while maintaining organizational standards and quality,” explained Asthana.

Postman estimates that Agent Mode can save individual developers up to 1,150 hours per year, translating to nearly $1 million in annual cost savings for a 10-person team.

Beyond Agent Mode, Postman released a Claude Code plugin, a Claude connector, and a Claude skill that bring API context into developers’ agentic workflows. With these integrations, developers working in Claude Code or Claude.ai can test APIs by running collections, generate idiomatic client code, keep Postman workspaces in sync with their codebase, and more, all without leaving their preferred environment.

Looking ahead

Postman will continue expanding AI-assisted capabilities for engineers building APIs for internal, external, and agentic use. The team is also eager to see how Claude Sonnet and Opus perform in more complex, hands-on engineering scenarios. Early signals are promising. “Postman sits at the center of how enterprises manage their APIs,” Asthana said. “By bringing Postman directly into Claude, developers and enterprise teams can move faster at every stage of API development, all without switching tools or losing context.”

“The fact that Claude is available through Amazon Bedrock and that Anthropic has a mature enterprise governance story matters a lot when we’re talking to Fortune 500 teams.”
Abhinav Asthana CEO, Postman