Case study | Claude Platform

How Pratham delivers personalized assessment feedback to thousands of students across India with Claude

Industry:
Beneficial Deployments
Company size:
Large
Product:
Claude Platform
Location:
India

1,500+ student assessments

completed across 20 schools

30% → 80% grading accuracy

through iterative prompt engineering with Anthropic

Nonprofits
Nonprofits

Turn limited resources into lasting impact. Generate grant proposals, track program outcomes, and free your team to focus on serving your community.

Read more
Education
Education

Trusted, responsible AI tools for students and educators, from personalized learning to research assistance.

Read more

Pratham is one of the world’s largest education nonprofits. Founded 30 years ago in India, the organization reaches millions of children annually through programs spanning early literacy to vocational training. Its methods have been validated through more than 10 randomized controlled trials, including studies by MIT’s J-PAL. The World Bank has also recognized the Pratham method as one of the best investments in education for global education. Today, Pratham’s programs operate in nearly every Indian state and have been adopted in more than 30 countries.

With Claude, Pratham achieved:

  • 1,500+ student assessments completed across 20 schools
  • 30% → 80% grading accuracy through iterative prompt engineering with Anthropic
  • 90% accuracy in generating questions aligned to Bloom’s Taxonomy—the universal educational framework for assessing everything from basic factual recall to complex, higher-order reasoning

The challenge: Thousands of practice exams, no way to give individual feedback

In classrooms across India, assessments tend to tell students their results but not how to improve. A teacher managing 60 or more students has little time to provide individualized feedback on each practice exam, and the students who need that feedback the most—those in under-resourced schools and communities—are the least likely to get it. The information exists in their answers, but the problem is turning it into something a student can actually act on.

Pratham has spent 30 years working on exactly these kinds of gaps. But even with a track record of large-scale impact, Pratham kept running into a fundamental constraint: there were never enough people to grade enough practice exams to give students the repetition and feedback they needed.

The issue became especially clear in Pratham’s Second Chance program, which helps young women who dropped out of school prepare for India’s 10th-grade board exam, a credential required for many jobs. The program serves women without access to trained subject-matter instructors. “These women didn’t get a chance to practice the exam enough times because we didn’t have enough people to grade all those answers,” said Nishant Baghel, Director of Technology Innovations at Pratham and a visiting scientist at MIT Media Lab. The bottleneck wasn’t curriculum or motivation. It was grading.

Pratham’s ATM had already reached more than 4,000 learners and auto-graded roughly 8,000 assessments across six Indian states through the Second Chance Program. But the system was challenging to scale: grading could be inconsistent, and there was no structured way to measure accuracy against curriculum standards.

The solution: Designing an automated assessment and feedback engine for real classroom conditions

That constraint led Pratham to create the Anytime Testing Machine, or ATM: an end-to-end practice assessment system that uses Claude to generate curriculum-aligned questions, digitize handwritten student answers, grade them against structured rubrics, and deliver personalized feedback. The system is designed for the conditions Pratham actually works in. Students write answers by hand on paper and photograph them. The system converts those images to text, then Claude evaluates the responses for content, accuracy, and expression.

Pratham chose Claude after running evaluations across multiple models. “Claude did consistently well across tasks including question generation, checking the quality of generated questions, grading, and feedback,” said Sravana Chandra, AI Lead at Pratham. “This, along with Anthropic’s focus on safety and responsible AI, led us to choose Claude over other LLMs.”

The collaboration was hands-on. Anthropic and Pratham teams met one to two times per week over several months, not just to integrate the model but to calibrate every stage of the pipeline. Grading accuracy started at around 30% when measured against expert-reviewed benchmarks. Through iterative prompt refinement and evaluation design, the teams brought that number to roughly 80%. “We implemented an LLM-as-a-judge framework, benchmarking model evaluations against internally developed golden datasets that were manually validated by subject matter experts,” Chandra explained.

On the feedback generation side, Claude’s multilingual fluency was a key advantage. “Given Claude’s linguistic capabilities, it was readily able to handle feedback generation in a mix of Hindi and English, using English terms where relevant (such as for scientific terms) while keeping most of the text in Hindi,” Chandra said.

The approach: Keeping teachers at the center

A core design principle throughout: teachers review and can refine AI-generated feedback before it reaches students. It reflects Pratham’s belief that the teacher’s role becomes more important, not less, when AI enters the classroom.

The response from educators has borne that out. Teachers report that automating the grading frees them to focus on targeted instruction rather than administrative work. “Teachers feel empowered because they remain the final evaluators who validate AI feedback before it reaches the student,” Chandra noted. The system acts as a capacity multiplier: instead of replacing judgment, it gives teachers better information to exercise it.

For students, the shift is about dignity as much as scores. In these settings, receiving a grade without explanation can be discouraging. Claude’s feedback gives learners something specific to work with. Rather than seeing a wrong answer with no context, a student receives a concrete explanation of the concept they missed, with a clear direction for what to study next.

“Human agency is something we focus on,” Baghel says. “Instead of asking what AI can do without teachers, we ask: how can AI help our teachers and students exactly where they’re stuck?”

The results: Personalized feedback reaching learners across six states

With Claude, the ATM now delivers 90% accuracy in generating questions aligned to Bloom’s Taxonomy, the global educational framework. On the grading front, accuracy is roughly 80% aligned with content experts on rubric-based scoring. The Claude-powered system has completed more than 1,500 student assessments across 20 schools, with plans to expand to hundreds of thousands of students across India. Separately, the Second Chance program, which currently serves 15,000 women preparing for the grade 10 exam, plans to migrate fully to the Claude-powered pipeline by the end of 2026.

“AI tools like Claude give us a way to reimagine learning for students who do not have access to advanced educational resources,” said Madhav Chavan, Pratham’s co-founder. “In addition to providing personalized support to understand the textbook, the ATM innovation will help children verify and authenticate their knowledge beyond the textbooks.”

What’s next: Flipping the education system

Chavan sees assessment as just the starting point for something larger: a system where students can eventually be tested on any topic, not only what the curriculum prescribes, and receive a credential for what they actually know.

“Instead of asking children questions about the curriculum, ask them what they know,” Chavan said. “If we flip that, we can flip the education system from being a filtration mechanism to one that offers differentiated pathways based on a child’s interests and background knowledge. Before AI, this was not possible.”

The partnership is already expanding. Anthropic will support Pratham’s Tech in TaRL (Teaching at the Right Level) initiative, an AI-powered teacher support system with a randomized controlled trial planned for several thousand students. The two organizations are also exploring educational digital public infrastructure (including knowledge graphs), as well as geographic expansion to Kenya, Rwanda, and communities across the Global South. Pratham’s three-year goal is to evolve the ATM into a learning and credentialing engine that recognizes competencies gained through non-linear pathways, available to learners worldwide.

“AI tools like Claude give us a way to reimagine learning for students who do not have access to advanced educational resources.”
Madhav Chavan Co-founder, Pratham International

Enterprise

Security, compliance and admin controls for your whole team.

US$20 + tax

Per seat / month, billed annually.
Usage is charged at API rates, based on what your team uses. Annual commitment required. Minimum 20 seats.

Need help with your rollout? Contact sales

Usage limits (opens in new tab) apply. Prices shown don’t include applicable tax. Price and plans are subject to change at Anthropic's discretion.