Case study | Claude Platform

Praxis AI pioneers AI-driven education with Claude in Amazon Bedrock

Industry:
Education
Company size:
Small
Product:
Claude Platform
Partner:
AWS
Location:
North America

Under 8 weeks

from prototype to full private preview

Complex dashboards

created using natural language prompts

Praxis AI is transforming higher education by using Claude in Amazon Bedrock to create AI-powered digital twins of professors. These virtual teaching assistants provide personalized, round-the-clock support to students, improving engagement and performance while alleviating the burden on faculty.

With Claude, Praxis has achieved:

  • 15x increase in usage of platform across higher education
  • 75% student engagement with digital twins, compared to 14% for generic AI tools
  • Full letter grade improvement in class averages after implementing professor digital twins

Solving the capacity crisis in higher education

Today’s college students face unprecedented challenges balancing academics with work, mental health concerns, and mounting financial pressures. Professors are stretched too thin to provide the increased support these students need—especially in under-resourced institutions.

“Students are struggling more than ever before. Many are working multiple jobs to afford tuition, dealing with pandemic learning gaps, and navigating complex personal challenges,” said David James Clarke IV, CEO of Praxis. “For example, at many universities, professors are teaching six classes, coaching sports teams, and don’t have time for research. Not every student can afford private tutors. It can be an impossible situation.”

This lack of individualized support has dire consequences. Clarke explained, “There’s a clear link between a student’s access to tutoring and a student’s success. Students with tutors graduate faster and get better jobs. We wanted to make that level of personalized guidance available to everyone.”

Why Praxis chose Claude

Praxis quickly recognized Claude’s potential to revolutionize educational support through its superior performance and security features. “When we tested different models, Claude stood out for its ability to maintain context and provide nuanced, educational responses,” explained Clarke. The platform’s ability to anonymize student information while delivering personalized support was crucial for maintaining academic integrity.

Leveraging Claude through Amazon Bedrock

Praxis discovered Claude through the Amazon Web Services (AWS) Generative AI Accelerator program, and its seamless availability via the Amazon Bedrock API proved transformative. “We developed an LLM switcher, and all we had to do was switch our default from OpenAI’s GPT-4 to Claude 3.5 Sonnet and it worked like a charm,” recalled Clarke.

The impact on Praxis’s growth has been remarkable. “The fact that we can deliver the industry’s best LLM from within our AWS infrastructure via Amazon Bedrock has improved our middleware performance, allowed us to scale our business faster (15x usage in 6 months), enhanced security, and decreased costs,” explained Clarke. This explosive growth was made possible by housing all key services within the same AWS cloud instance. Just as crucial is Amazon Bedrock’s guarantee of immediate access to new Claude models. “When new Claude models launch, we can seamlessly switch to them in Bedrock with zero downtime,” noted Clarke. “In education, where AI improvements directly impact student outcomes, having day-one access to Claude’s latest capabilities is invaluable.”

Security remains paramount in educational technology. “We deliver one of the most secure AI solutions in Higher Education, and our customers demand that. Rightfully so,” said Clarke. Amazon Bedrock enables Praxis to protect and secure user privacy and institutional IP in secure instance “vaults,” while providing enterprise-grade security controls including secure API authentication, SSO authorization, and protected data processing.

The cost benefits have been equally impressive. As Clarke notes, “All our student identity information is anonymized, and all institutional IP, including the content we use for retrieval-augmented generation, is protected. It’s delivered to the user in a cohesive conversation, in one secure place that’s also fast and portable.” Amazon Bedrock’s pay-as-you-go pricing model optimizes token costs as usage grows, while reducing infrastructure management overhead.

This infrastructure efficiency has freed Praxis to focus on innovation. “This agility has allowed the Praxis AI engineering team to focus on application-level innovation – releasing new features such as multi-agent workflows, real-time conversational voice, proactive trigger APIs, and data insight dashboards,” explained Clarke.

Empowering students and faculty with real-world results

The impact of Claude-powered digital twins has been transformative across Praxis’ partner institutions. At Clemson University, a bioinformatics professor struggled to provide timely feedback to his 125 students. After implementing his digital twin, student engagement soared, with average grades rising significantly. Similarly, at another university, a social sciences professor’s digital twin answered an astonishing 2,000 student questions per week, leading to an average grade increase from a C to a B.

These results demonstrate the power of providing personalized, on-demand support at scale. Clarke said, “By handling repetitive queries, the AI frees up professors to focus on high-value interactions with students. We’ve seen up to 70% time savings for faculty, and when students get the help they need, we see improvements in everything from grades to graduation rates.”

Praxis’ AI-powered solutions are not only enhancing academic outcomes but also helping institutions serve more students effectively. Clarke explained, “That’s the promise of this technology—making quality education more accessible and affordable for all.” With 75% of students regularly interacting with their AI teaching assistants, compared to just 14% with generic chatbots, Praxis is driving transformative gains in student engagement and success.

Expanding impact through strategic partnerships

Praxis is partnering with leading institutions like Alabama State University, Clemson University, and the American Indian Higher Education Consortium (AIHEC) to bring AI benefits to diverse learners. Clarke said, “We’re committed to leveling the education playing field. By partnering with Historically Black Colleges and Universities (HBCUs), tribal colleges, and community colleges, we can empower historically underserved students.”

Praxis is also developing corporate training solutions in collaboration with Fortune 500 companies. Clarke noted, “The technology applications are boundless. From onboarding to upskilling, AI can personalize learning at every stage of an employee’s career.”

Leading the AI revolution in education

Praxis believes AI will be pivotal in tackling the most pressing challenges in education. Clarke warned, “The current system is not sustainable. If institutions don’t embrace AI to transform how they operate, they risk becoming obsolete. But if we harness this technology thoughtfully, we can create an educational experience that empowers every student to reach their full potential.”

Praxis is working to expand access to world-class instruction, enable institutions to serve more students effectively, and equip learners with personalized support to succeed through its partnership with Anthropic and AWS. Clarke said, “What Anthropic has created with Claude is extraordinary. Students can now have meaningful, personalized learning interactions anytime, at scale, which is magical. We’re excited to build on that foundation to redefine what’s possible in education,” said Clarke.

As Praxis scales its AI platform, its collaboration with Anthropic and AWS will be crucial. With Claude’s exceptional conversational capabilities, Anthropic’s commitment to beneficial AI, and secure, scalable infrastructure from AWS, they’re poised to lead a new era of AI-powered, universally accessible education—one where every student can unlock their full potential.