Case study | Claude Platform

Presien reduces critical safety events on construction sites by 70%+ with Claude

Industry:
Software
Company size:
Startup
Product:
Claude Platform
Location:
Asia Pacific

Over 70% reduction in critical safety events

within the first three months of deployment

From hours of manual review to proactive site briefings

Safety managers receive actionable AI-generated risk and site analysis

Presien is a physical AI company that runs its own computer vision models directly on heavy machinery in construction and mining, detecting safety hazards in real time. After six years building its proprietary data infrastructure, the company connected it to Claude through MCP to extend /loop, an agentic intelligence platform that reasons over live worksite data around the clock and surfaces risks before they become incidents.

With Claude, Presien achieved:

  • Over 70% reduction in critical safety events within the first three months of deployment
  • Safety managers shifted from hours of daily video review to starting each day with an AI-generated risk briefing, enabling them to act immediately on issues
  • 24/7 autonomous monitoring across thousands of machines and millions of data points, with no manual review required
  • Compliance monitoring moved from periodic manual checks to continuous, policy-aware analysis
  • Supervisor briefings generated from real incidents observed hours earlier, replacing generic templates
  • MCP server integration built in weeks on top of Presien’s existing data infrastructure

The challenge

A flood of data with no way to reason over it

Construction and mining sites generate massive amounts of data, but less than 5% of it is ever acted on. The U.S. Bureau of Labor Statistics estimates that every 104 minutes, a worker dies from a preventable injury in the U.S. Operators of these sites generate enormous volumes of video and sensor data for the purposes of incident prevention and site management.

Presien spent six years building computer vision models that run directly on heavy machinery, detecting hazards and blind spots in real time from dusk to dawn. That foundation gave them something rare: a continuous stream of real-world physical data from active sites worldwide.

Before Presien created /loop with Claude, safety workflows were manual and reactive. Managers sifted through dashboards and video clips to assess risk, a process that didn’t scale and left machines collecting thousands of data points when teams were already buried in review. There was no way to gain insights across a project, cross-reference alerts against regulations, or catch compliance issues before they became incidents. Reports were compiled by hand and safety briefings were often generic.

“That’s what led us to Claude,” said Mark Richards, CEO of Presien. “Not as a chatbot layer sitting on top of our data, but as the reasoning engine at the heart of our intelligence platform.”

Explore MCP
Explore MCP

Try out MCP Connectors in Claude.ai

The solution

Selecting Claude for orchestration across complexity

In evaluating models, what mattered most to Presien was reasoning quality across complex, multi-source data, and reliability in multi-step agentic workflows the team could trust and explain to enterprise customers.

During testing against real worksite data, Presien gave Claude a prompt: Identify recent high-risk trenching detection events, then create a toolbox talk for site crews, save a draft email to site leads, and block tomorrow morning in my calendar to review before sending. Claude executed the full sequence, reasoning across video, events, telemetry, and policy documents.

“Other models struggled orchestrating complicated tool calls, or produced output that required significant human rework,” said Richards. “With Claude, the adherence to instruction was precise, the generated content was genuinely usable, and it did all of this through our MCP server architecture, knowing which of Presien’s tools to call, without explicit instruction.”

Presien provides end users with starter instructions and pre-built Skills that they add to their own Claude Project connected to Presien’s MCP server. For those using /loop, pre-built agents accelerate the journey further. Interactions are contextualized to their business: their fleet, sites, and risk thresholds. “Skills let us build repeatable workflows, like generating a branded safety report or drafting a site escalation, that anyone on the team can trigger in seconds,” Richards said. “Together, it’s less like using an AI tool and more like having a team member who already knows the business.”

How /loop uses Claude and MCP to monitor sites and detect issues

Presien’s computer vision models run on the machines themselves, generating a continuous stream of detection events: a worker in a blind spot, an excavator operating too close to a boundary, a vehicle moving without a spotter. Those events flow to the cloud, where Presien’s vision-language model processes them and stores them alongside machine telemetry, company safety policies, and government regulations.

Claude connects to this data through MCP servers. When /loop identifies a cluster of high-risk detections on a site, Claude pulls the relevant events, cross-references them against the company’s documentation, and determines what action is needed. Or a safety manager can query /loop directly: “Where are my highest risk activities across all sites this week and what should I do about it?”

/loop runs continuously, 24 hours a day, reviewing events as they happen. Critical detections trigger immediate attention; others are queued for morning review. By the time the safety manager starts their day, the analysis is ready.

Choosing the right Claude model
Choosing the right Claude model

Learn when to use Haiku, Sonnet, or Opus to get better results and stay inside your rate limit. A practical guide to picking the right Claude model.

“Not as a chatbot layer sitting on top of our data, but as the reasoning engine at the heart of our intelligence platform.”
Mark Richards CEO, Presien

The outcome

70% fewer critical safety events in three months

Across early deployments, critical safety events have dropped by over 70% in the first three months. Without hours of daily video review, safety managers and site supervisors spend their time onsite with their teams, having the conversations that actually change behavior, rather than sitting at a desk watching clips.

The capability that represents the biggest leap is the end-to-end agentic workflow. A safety manager can issue a single instruction for a complex, multi-step task, and Claude executes the full sequence. These can also be saved as a repeatable agent that runs continuously, able to recognize a repeat scenario and deploy a workflow.

“I used to spend the first two hours of every day watching videos and filling in reports,” one site safety manager said. “Now I walk the site instead. The AI tells me where the problems are, and I focus on fixing them.”

MCP gave the team the architecture to enforce that. “In a safety-critical industry, a hallucinated insight is potentially dangerous,” Richards said.

What’s next

Presien is expanding /loop toward fully proactive operations, where safety and operations managers begin each day not by logging in, but by receiving a briefing built for that role. For safety managers, that means identified risks, drafted escalations, and the compliance trends that need attention. For operations, it means machine utilization, earthworks progress, productivity trends, and idle time that costs money.

Through MCP, Presien is also offering OEM partners—the manufacturers of excavators, mining trucks, bulldozers and other heavy machinery—the ability to embed its intelligence directly inside their own platforms, so they get a native experience without switching tools.

“The shift is from a tool you query to an intelligence that monitors, interprets, and surfaces what matters without being asked,” Richards said.

“With Claude, the adherence to instruction was precise, and it did all of this through our MCP server architecture, knowing which of Presien’s tools to call, without explicit instruction.”
Mark Richards CEO, Presien