Case study | Claude for Nonprofits

Prosper Global accelerates global humanitarian response to community feedback with Claude

Industry:
Beneficial Deployments
Company size:
Large
Location:
North America

From a week to an hour

to analyze community feedback in CARM pilot testing

88% average time reduction

across tracked tasks in the 13-team pilot midline survey

Prosper Global is a global humanitarian organization running more than 200 programs across 30+ countries. Its Community Accountability Reporting Mechanism, CARM, offers the people it serves a pathway to speak up, whether that means asking a question, making a suggestion, or reporting that something has gone wrong. Claude now helps CARM teams translate, tag, and grade that feedback in a fraction of the time it once took.

With Claude, Prosper Global:

  • Cut community feedback analysis from a week to about an hour
  • Reduced time on tracked tasks by an average of 88% across a 13-team pilot
  • Reached 75% agreement between Claude's proposed severity grades and trained human graders in controlled testing
  • Saved more than 540 hours in a single month across 29 tracked tasks
  • Completed vendor security review and a formal privacy impact assessment with a single provider

The challenge

When a serious report waits in a queue

Community feedback mechanisms are a baseline expectation across humanitarian work, part of the sector's accountability to the people it serves. CARM is Prosper Global’s answer. It gives participants in Prosper Global programs and the people living around them a way to tell the organization what is working, what is not, and when something has gone wrong. That includes questions about assistance to safeguarding concerns and complaints about staff conduct. Reports arrive through hotlines, forms, help desks, and in-person conversations, very often in one of dozens of local languages, from Burmese and Ukrainian to Spanish and French. Before Claude, someone had to transcribe each report, translate it, read it, decide which theme it fell under, grade its severity against the organization's guidance, and route it for action.

Most reports are ordinary program feedback. Some are not. "The whole point of accountability is that the person who raised the concern trusts that we hear it, act on it and report back in a timely manner," said Nayid Orozco, AI Solutions and Delivery Manager at Prosper Global. "If a serious report sits in a queue unread or gets logged as routine when it should have been escalated, we have not just missed a data point. We have let down someone who took a risk to speak up, and we may have left a protection issue unaddressed."

The strain showed up in three places: volume, language, and consistency. Teams had more feedback than they could process quickly, local dialects were hard to translate and respond to, and two people could grade the same case differently. The cost was staff time and delay. "Speed and correct severity grading are the difference between a mechanism that protects people and one that just collects forms," Orozco said.

Q&A: Mercy Corps
Q&A: Mercy Corps

Read the Q&A with AI Solutions and Delivery Manager Nayid Orozco on AI's biggest shift in humanitarian work.

Read more

The solution

Criteria that could disqualify a model

For triage that could touch safeguarding, the first questions "were not about speed," Orozco recalled. "They were about data, responsibility and control." Prosper Global needed a provider that would not train on its data, that held inputs for as short a window as possible, and that could show real certifications rather than promises. Anthropic's commercial terms met both requirements, and together with ISO 27001, ISO 42001, and SOC 2 certifications, they "are what let us even start the conversation," Orozco said.

"What would have disqualified a model was any ambiguity on data use, or any sign that it would confidently invent things on sensitive content," Orozco explained. "We tested by running real cases through it and checking the output, not by taking it on trust."

A CARM colleague ran 20 real feedback cases through Claude, graded against the team's standard guidance, then compared the results to the original human grades. Claude agreed about 75% of the time. "The most useful part was the disagreements," Orozco noted. Some traced to genuine ambiguity in the rubric, and a few prompted the team to look again at whether the original human grade was right. "It gave us a baseline for automated grading, and it worked as an audit of our own consistency," he said. "The reason it gave us confidence to continue was that the divergences were explainable and instructive, not random." The team initially found that Claude sometimes changed its grade when the same case was run again. However, after refining the grading definitions and guidance provided to Claude, the system produced more consistent and accurate classifications.

Trust also had to be earned on the procurement side, not just in the model's answers. Prosper Global works with Anthropic through the Claude Enterprise interface for day-to-day work and the Claude API for production work such as automated grading, under one set of commercial terms and one Data Processing Agreement. The team completed its vendor forms and a formal privacy impact assessment from Anthropic's published documentation. "For a nonprofit that does not have a large procurement or security team, that consolidation genuinely shortened the review," he added.

How it works: A person still owns the decision

In the current test flow, a report comes in, often in a local language. Direct identifiers and the most sensitive content are screened and redacted, then Claude translates it into clear English, tags it by theme, and proposes a severity grade against the team's six-level grading matrix with a short rationale. A CARM staff member reviews that output against the original and confirms or adjusts the grade. The work runs through the Claude Enterprise interface with grading guidance loaded as shared project knowledge.

"Claude never makes the final call," Orozco said. "It speeds up translation, tagging and a first-pass grade, but a trained staff member always reviews the output and owns the decision. Communities can trust the process because accountability still rests with a person, not a model."

"We are still in a testing phase here, not a fully integrated production system," Orozco emphasized. "CARM is deliberately piloting Claude and checking its results case by case before we trust it with anything live." The model the team is working toward is a shared Claude Project holding the CARM grading guidance and standard prompts, so the staff member who handles feedback in any country, what Prosper Global calls a focal point, can get consistent translation, theme tagging, and a suggested grade without building the setup themselves. In the coming months, Prosper Global plans to connect this to Zendesk, its CARM feedback management system.

"The rollout is less about the technology and more about people," he noted. "It means training focal points on how to prompt and, just as importantly, how to sanity check what comes back." The team is expanding only as the testing gives it confidence.

Nonprofits
Nonprofits

Turn limited resources into lasting impact. Generate grant proposals, track program outcomes, and free your team to focus on serving your community.

Read more
"The work that Claude has enabled just wouldn't have been possible before."
Emily Joy, Director, Prosper Global corporate partnerships

The outcome

A week of analysis in about an hour

CARM team members report that feedback analysis that used to take up to a week now takes about an hour, and a report that took 8 hours to produce now takes 30 minutes. The speed ensures serious reports no longer sit unread in a queue, and the people who raised them hear back sooner.

The gains extend well beyond one team. Emily Joy, a director on Prosper Global’s corporate partnerships team, pointed to "the work that Claude has enabled that just wouldn't have been possible before." On the monitoring, evaluation, and learning (MEL) side, a research design estimated at roughly 280 person-hours was completed in about 20, and a market dataset analysis for Prosper Global’s Sudan research went from about a week to a day and a half, with its processing script now in production. Staff without developer skills, she said, "are now able to run reports and get those questions answered that they would not have been able to self-serve before."

In Prosper Global’s pilot midline survey of 42 users across 13 teams, 98% reported faster workflows, the average time reduction across tracked tasks was 88%, and more than 540 hours were saved across 29 tracked tasks in a single month.

"The reaction that stuck with me was a MEL colleague saying their biggest worry was that Claude might go away after the pilot," Orozco recalled. "When the loudest complaint is fear of losing the tool, that tells you something about how embedded it had become."

Next comes moving CARM from testing into a real rollout, taking the shared project to feedback staff in more countries. "Underneath all of it, we are building an AI adoption and governance framework so that expansion stays deliberate and responsible rather than ad hoc," Orozco said. Moving the heavier production work onto the Claude API is, in his words, what makes that scale "realistic rather than theoretical."

"When the loudest complaint is fear of losing the tool, that tells you something about how embedded it had become."
Nayid Orozco, AI Solutions and Delivery Manager, Prosper Global