Q&A | Claude for Nonprofits

Prosper Global on what AI makes possible in humanitarian work

Industry:
Beneficial Deployments
Company size:
Large
Location:
North America

200 programs

in 35+ countries

98% of pilot users report faster workflows

with Claude

Case Study: Mercy Corp
Case Study: Mercy Corp

Read the case study on how Mercy Corps accelerates its global humanitarian response to community feedback with Claude.

Read more

Prosper Global is a global humanitarian organization running more than 200 programs across 35+ countries. Nayid Orozco is its AI Solutions and Delivery Manager, responsible for the organization’s Claude deployment, from administering the Enterprise workspace to setting the guidelines that govern what data can be used. We spoke with Orozco about Prosper Global’s 13-team pilot, what changes when field teams hold the tools themselves, and where AI fits in the future of humanitarian work.

Anthropic: With 13 teams in the mix, what has AI actually changed for an organization like yours?

Nayid Orozco, Prosper Global: In a lot of sectors, the debate is whether AI competes with people, or whether it just helps teams do what they already did a bit faster. In ours, it is different: AI lets us do things we simply could not do before or were never going to be resourced to do—even though we knew they mattered. Synthesizing and drawing insight from large bodies of evidence and learning used to be out of reach for us in most cases. Claude puts it within reach, and it does it at the speed our work moves at, which on the humanitarian side is fast. That is what lets an organization like ours take a real step toward being a learning organization rather than just aspiring to one.

Anthropic: You’re the one running this deployment day to day. What does that involve, and who uses Claude most?

Orozco: I work in our Technology for Development group and serve as a link between the teams using Claude and our legal and data protection colleagues. The teams that use Claude most heavily are our Community Accountability team and our monitoring, evaluation, and learning (MEL) team.

“AI lets us do things we simply could not do before or were never going to be resourced to do—even though we knew they mattered.”
Nayid Orozco AI Solutions and Delivery Manager, Prosper Global

Anthropic: What does the MEL team’s work with Claude look like?

Orozco: MEL is the cornerstone for measuring the effectiveness and outcomes of our programs; it is core to helping us understand if we are improving the lives of people. A core challenge has been establishing consistent analytical frameworks not in just one program, but across our portfolio of more than 200 programs. That includes building and refining the logic models that are key to program and strategy design, indicator frameworks that establish the metrics by which we measure outcomes, processing datasets and running statistical analysis in real time, and turning messy source material into program evidence summaries, often across English, Spanish, and French, ready for donor reporting and for data-driven decision making. One advisor described Claude working through a full indicator framework, across an impact statement, four outcomes, and fourteen outputs, as a genuine thought partner rather than just a formatter.

Anthropic: Can you give us a concrete example or two of work that wasn’t realistic before?

Orozco: A market dataset analysis for our Sudan research that would have taken a very different and less rigorous form, if it was possible at all, was compressed from about a week into a day and a half. The processing script that came out of it is now in production, allowing for repeated analysis that will build a larger understanding of market disruption and shifts in one of the most vulnerable places in the world.

In Pakistan, Claude helped our team diagnose a complex failure in the DHIS2 health information system we support for the national TB program, across 7 provinces and more than 15,000 facilities, in a single conversation that would normally take a senior developer several days, if not weeks. And on the research side, a design we estimated at roughly 280 hours was completed in about 20. It is not only the hours saved. The depth of work has expanded significantly, allowing teams to conduct more in-depth analysis and modeling than was previously possible.

In Kenya, our JobTech Alliance team offers another example: its members, who do not come from a software engineering background, built their own MCP server to query a million-row SQL database. That’s the kind of technical capability that used to require dedicated engineering support.

Anthropic: Some of this work now sits with country teams rather than at headquarters. How do you think about that shift?

Orozco: That shift is immense. Country teams hold the deepest knowledge of the contexts they work in, and giving them Claude lets them build on that contextual knowledge and do their own analysis instead of waiting on the center. We’ve learned critical lessons about bringing field teams on board in new contexts. They need persistent context, so they are not rebuilding background every session. They need version-aware accuracy on technical systems, a low-bandwidth option for remote districts, and short practical training rather than long sessions. The result is more direct program action, more data-driven decision making, and a more organic approach to adaptive management, one that moves away from traditional top-down models toward locally led action. More than any single efficiency gain, that is what we think matters most about expanding Claude to the field.

Anthropic: How do you think about data protection and human oversight?

Orozco: Two things protect the communities behind the reports. First, on data: we screen and redact direct identifiers and the most sensitive content before anything goes into Claude. Inputs and outputs are retained for a default period for abuse detection and are then deleted. Under our Enterprise commercial terms, customer data is never used to train the models. We documented all of this in a formal privacy impact assessment. Second, on oversight: we kept a human in every loop that mattered.

Anthropic: Was there anything in how staff responded that you didn’t expect going in?

Orozco: What surprised me most was how often people stopped describing Claude as a productivity tool and started calling it a thought partner. One person said it asks them the right questions to get to a better answer, which is not what I expected to hear about software.

Nonprofits
Nonprofits

Turn limited resources into lasting impact. Generate grant proposals, track program outcomes, and free your team to focus on serving your community.

Read more
“The way we most want to influence where AI goes in humanitarian work is pushing the benefits outward to local actors, rather than keeping them inside large organizations.”
Nayid Orozco AI Solutions and Delivery Manager, Prosper Global

Anthropic: What would you tell another humanitarian organization that wants to use AI responsibly but isn’t sure where to start?

Orozco: Start small and bounded, and put data protection first rather than last. Do a privacy impact assessment for each real use case before you scale it, because the risk lives in the use case, not in the tool. Pick tasks that are high volume or have a high cognitive load, because that is where the value shows up fastest. Keep a human in the loop for anything that affects a person’s safety or dignity. And invest in training and shared prompts early, because the difference between people who love the tool and people who bounce off it is almost always whether someone showed them how to use it well.

Anthropic: Where does this go next for Prosper Global?

Orozco: We work with a wide range of mostly local partners, and we see real opportunity in helping them access and use AI too, not only using it ourselves. Much of the sector is focused on its own use of AI. We think the bigger prize is improving the performance of local and hyper-local actors, because that is where impact is actually made.

Some of this is already taking shape across the Impact Alliance, a collaborative effort across three leading NGOs to work in a more connected, efficient, and locally led way. The alliance includes Prosper Global, Save the Children, and CARE. In that group we have a CommunityInsights Engine workstream, where community feedback will be analyzed using Claude. That points to where this can go beyond Prosper Global alone.

Our Innovation Catalyst platform is another effort taking shape, weaving AI for social impact through our impact investing, innovation, and market-facing capabilities.

Anthropic: Where does AI take the humanitarian sector from here?

Orozco: AI can move us from a sector that consistently underutilizes the learning from its own work to one that uses it consistently and efficiently. That change feeds better design, better implementation, and greater impact for people in the places where we work. Claude in particular is well suited to this, because it is strong at operational research, learning work, and analyzing qualitative datasets. That’s exactly the kind of data learning our work depends on. The way we most want to influence where AI goes in humanitarian work is pushing the benefits outward to local actors, rather than keeping them inside large organizations.