Case study | Claude Platform

Pulpit AI turns sermons into multiple pieces of content with Claude

Industry:
Entertainment
Company size:
Small
Product:
Claude Platform
Location:
North America

200% increase

in customer base within 3 months

80% cost savings

overnight when switching to Claude Sonnet

Pulpit AI, a tool for pastors to turn sermons into content, uses Claude to help pastors communicate with and reach their congregations.

  • 80% reduction in operational costs while maintaining high-quality output
  • 200% increase in customer base within three months of Claude integration
  • 20+ pieces of content from one sermon to increase reach and engagement

Competing for attention in a digital world

Pulpit AI helps pastors and church teams communicate with and reach their congregation and local community. Using AI, it allows pastors to upload sermons and quickly receive 20+ pieces of content.

Pastors, who put in hours creating their weekly sermons, have limited resources to amplify their content. “The average church has about 100 people, with just one pastor and an admin on staff. Pastors spend 30 hours a week preaching to 100 people, but lack the means to extend that message’s reach,” notes Michael Whittle, Founder and CEO of Pulpit AI.

Whittle, a former pastor, created Pulpit AI to maximize the reach and impact of sermons. With Claude, Pulpit AI transforms sermons into shareable content, empowering churches to amplify their message beyond Sunday service.

Transforming sermons into multi-format content

Pulpit AI originally used a different LLM that didn’t fully meet the unique needs of faith-based content creation. It struggled to parse complex theological ideas and often produced robotic-sounding content.

Andy Waters, Pulpit AI’s CTO, suggested trying Claude, noting, “We chose Claude for its superior ability to parse theological ideas without sounding robotic or obviously written by AI. Our customers noticed the improvement, noting that Claude sounds human and can adopt the ‘voice’ of the preacher.”

The integration process was smooth and efficient. According to Waters, “Integrating Claude into our platform was quick, required minimal prompt engineering and had high-quality outputs.”

With Claude, Pulpit AI offers innovative features for pastors and congregation members:

  • Video clip selection: Claude analyzes sermon transcripts to identify impactful moments, creating video clips with appropriate titles and categories.
  • Multi-format content: A single sermon can be transformed into devotionals, social media posts, e-books, and discipleship materials.
  • Improved sermons: Pastors can get AI-powered feedback on their sermons, with suggestions for clearer introductions or future ideas.
Pulpit AI product screenshot

Expanded reach, empowered pastors, engaged congregations

Claude’s integration into Pulpit AI’s platform created a ripple of positive change. “When we integrated Claude Sonnet into our platform, our costs went down 80% overnight.” Whittle said. This cost reduction fueled rapid growth, and Pulpit AI saw a 200% increase in its customer base within three months.

Pulpit AI drastically reduces pastors’ content creation time, turning hours into minutes. Waters explained, “We’re increasing pastors’ reach and scaling their ability to engage with their congregations.”

Pulpit AI, designed for pastors, has had a significant impact on congregations. It transforms a single sermon into multiple pieces of content, providing “spiritual nourishment” throughout the week, catering to diverse learning styles and preferences. “Our goal is for the local church pastor’s voice to be the loudest in a Christian’s life,” says Whittle. “Pulpit AI helps extend the impact of sermons beyond Sunday.”

The future of faith-based content

Pulpit AI is excited to use Claude’s expanding capabilities for sermon analysis and personalized content creation. The team envisions a personalized AI model based on a pastor’s body of work, revolutionizing the multi-billion dollar Christian publishing industry.

We’re excited to continue our partnership with Anthropic to help pastors connect with their congregations. With 5 million sermons delivered worldwide to 2 billion Christians every week, the impact is enormous!

– Michael Whittle, Founder and CEO, Pulpit AI