Q&A | Claude Code

How PwC trained 400 consultants on Claude Code in a single session

Industry:
Professional services
Company size:
Large
Location:
North America

6 weeks → 2.5 days

Legacy code analysis compressed

30,000-person training rollout

underway across PwC

6 weeks → 2.5 days

Legacy code analysis compressed

Pricewaterhouse Coopers, or PwC, is a global professional services firm offering audit, tax, and consulting services to businesses and organizations worldwide. PwC and Anthropic recently announced an expanded alliance, driving impact across client work and the firm. Partner Ussama Baggili leads legacy and mainframe modernization at PwC, where he built systemized Claude Code workflows that have spread to a firm-wide training initiative. We spoke with Baggili about why PwC puts business users on Claude Code from day one and how a single training session got 400 leaders and consultants building apps in under an hour, and what that means for the firm.

Anthropic: You’ve been one of the more active Claude Code users inside PwC. What were you trying to solve when you started?

Ussama Baggili, PwC: Everybody’s trying to figure out how to get ahead with AI, but not everybody is able to use AI effectively. Claude is giving us the ability to re-energize the AI mindset in our people. It’s a lot more relatable. People feel that they’re getting to results faster that are both higher fidelity and also more in tune with where they’re going.

We have these blind spots in our organization that we weren’t able to connect. Claude Code is how we started connecting those.

What we’re trying to do is get people thinking differently by treating Claude as a capable colleague. We started with coding, which is the obvious entry point. But I discovered that a lot of what Claude Code is really good at is analysis: working through the problem before you even get to the coding part. The early realization was that the analysis itself was the deliverable. You could take it and then make it polished. And once I saw that, it changed how I thought about who should be using it.

What do you mean by that? There’s a common assumption that Claude Code is for developers and that non-technical users should start somewhere simpler.

Baggili: People say, “Maybe we’ll start with chat and then graduate to Claude Code. It’s too complicated for people to want to use it right away” But I think that’s very limited. I think starting with Claude Code at the beginning is actually a more optimal and natural segway for continued progress into more technical realms. When we were first planning our internal training, the thought was that it’s best to use the Claude chat version. However, believing in choice and not assuming we know best how the Claude products set will be used, we decided to run the training in Claude Code CLI within VS Code to start building muscle memory on more technical usage from which point the trainees can decide which one they preferred for their regular usage.

That’s a bold bet with a non-technical audience. How did you set that up to succeed?

Baggili: Installing Claude Code can be complex if there are restrictions on package installations. We managed to get it down to a single-line script that people could run to get everything installed.

Then the question become, how do we get 400 people to pace through a real training in about an hour and walk out energized? If things go wrong on the install, if they stumble on their prompting, they may not feel the benefit of using Claude Code.

So I thought, couldn’t we build a skill or plugin within the training itself that helps people pace forward as they type their prompts? Think of it as a coach plugin within Claude Code. It tells people: great, here’s what we’re going to take you through in this training and helps set the training structure.

Then, the second most notable thing is to coach on how to work with Claude with the outcome in mind first, and then working backwards from there. The Claude Code coach plugin is wired into a project distribution that has a CLAUDE.md that points to a coaching workflow for Claude. It is triggered upon session start and is visible to the user upon first interaction. It walks them through the steps to ‘here’s your first prompt.’

What did the training actually walk people through?

Baggili: It simulates a day in the life of three key tasks we do often. One, we respond to proposals. Two, we produce functional and technical specs for the things we’re going to build. And three, we build applications or mobile applications.

The coach plugin walks them through their first prompt. And within 15 to 20 minutes, people had their initial draft RFP responses ready for their review. Within another 15 to 20 minutes, they had their functional and technical draft specs. By the time we finished the hour, people were posting screenshots of the mobile apps they had built with Claude Code in the team chat.

Regardless of whether it was perfect, people walked out positive and optimistic about Claude Code and why they needed it.

“Claude is giving us the ability to re-energize the AI mindset in our people.”
Ussama Baggili Partner, PwC

What was the reaction after the session?

Baggili: People were already planning what to do next. We did a round of Q&A at the end, and people said things like: ‘Monday, this is what we’re doing.’ Or, ‘Tonight I’m going to talk to my teams. I need everybody on this.’

My thinking was: how do I get this to be enticing enough for people to be yearning for it, so that they could do more with it immediately? Not tomorrow, not next week. We had already taken down the barriers to installation, dealt with the security hurdles, and made it as frictionless as possible.

You mentioned that the shift from coding to analysis was a turning point for you. What does that look like in your day-to-day practice?

Baggili: Once I started producing decks and HTML deliverables with Claude Code, clients gravitated toward them. They were no longer shelfware. Clients could click through them quickly. So what started as 100% coding work shifted toward a non-coding output that was actually more valuable for our clients.

Can you walk through a specific example?

Baggili: I lead our legacy and mainframe modernization practice. We often get these projects last minute where a client says, “We run AS400,” or they have an ERP system for supply chain, or a healthcare TPA system. Systems that don’t have documentation or code that nobody can read anymore because the people who wrote it are retired.

With Claude Code, if they give us access to their code, we know how to run the analysis and give you a point of view very quickly in a package that’s deliverable-worthy. We can show them previous examples and say, “Don’t worry, you don’t have to spend a fortune to get there. We’ll help you see what you need to know.” You’re going to have documentation now.

The crazy part is what used to be six weeks’ worth of engagements is now about two and a half days of doing that. The typical discovery process required significant effort towards collecting, manually reviewing documentation, interviewing stakeholders, reviewing findings, iterating over interim-deliverables and shaping the recommendation. With Claude Claude, the majority of these activities can be performed by the agent. That’s made us very credible with clients.

Anthropic: Where did you take it from there?

Baggili: That’s when I started to see other use cases. If it can do this, can it also produce all this daunting work that we don’t care to do? We started systemizing our proposals and offerings with Claude skills and Claude plugins. By packaging them into a systemized way of working, we built what’s essentially an executive assistant in Claude Code. If you give me any question, I give it to my executive assistant and it spits out a deck with our branding, diagrams, workflows, and content—in minutes. We also started providing it to our leaders so they could use it across the organization.

Anthropic: What’s next?

Baggili: Now the idea is becoming global and the question is: how do we keep this going? How do we take this across all of our offerings for our 400,000 people and repeat the success we are witnessing in the US?

30,000-person

training rollout underway across PwC

“What used to be six weeks’ worth of analysis is now about two and a half days.”
Ussama Baggili Partner, PwC