Case study | Claude Platform

How Qonto delegates financial admin for small businesses with Claude on Amazon Bedrock

Industry:
Financial services
Company size:
Medium
Partner:
AWS
Location:
EMEA

2X faster bank transfers

with no manual beneficiary search, amount entry, or reference copying

3X less time to create client invoices

with Qonto’s AI agents drafting them and the customer confirming before they’re sent

More than 600,000 businesses across eight European markets run their banking and bookkeeping on Qonto. In late 2025, its 15-person AI Lab built agents into the app to take over the repetitive parts of that work: preparing payroll transfers, drafting invoices, answering questions about the numbers. The agents’ most complex work runs on Claude.

With Claude, Qonto:

  • Sends bank transfers 2X faster, with no manual beneficiary search, amount entry, or reference copying, then waits for the customer’s final approval before the money moves
  • Cuts client invoice creation time 3X, with its AI agents drafting every invoice and the customer confirming before it’s sent
  • Runs payroll 5X quicker: agents prepare every pay slip, the customer approves before anything sends, and a 15-to-20-slip run becomes one drag-and-drop bulk transfer
  • Sees customers delegate transfers as large as €100,000 to Qonto AI agents, with the final approval always theirs by design
  • Generated one customer’s 500-plus monthly invoices in a single batch

The challenge

Admin remains the hidden tax

Qonto’s customers run their own businesses: solopreneurs, freelancers, newly created companies, and small teams. Few have a finance team behind them, and financial admin has become a hidden tax on their time: they spend on average up to 8 hours every month on financial admin tasks. “They are not finance experts and they don’t want to be,” said Sophie Cornay, Business Unit Manager, AI Lab. “The manual, repetitive part of managing their finances takes too much time away from running the business.”

Before Qonto launched its agents, using the platform meant learning it: finding the right action at the right time, then doing the work manually. An owner running payroll ended each month with 15 or 20 pay slips and made one manual transfer per slip, attaching each for the accountant. Invoicing worked the same way: client lists lived in a CRM or spreadsheet, and each invoice was re-keyed into Qonto one at a time.

“When you do one transfer, it’s okay, it’s a few minutes, everyone can manage,” Cornay explained. “When you have 10 transfers to do, that’s where the repetitive aspect of the task starts to be a big pain. It’s not only the action, it’s the volume of actions.” That volume cost customers up to 8 hours each month, according to Forrester’s analysis for Qonto’s customers. The other loss was insight: with no finance expertise in-house, cash flow lived in hand-built spreadsheets while account data went unused for decisions.

The solution

A compliance-first path to Claude

Agents that take over that work have to operate inside customers’ bank accounts, touching real money and real financial data. That set a bar most software never faces. “Since we are a financial institution, we need to work with providers that are compliant,” Cornay said. “Security is the foundational layer, and then it’s about performance.”

Performance meant how well a model does the agents’ actual jobs: pulling accurate answers out of a customer’s transaction data, calling Qonto’s systems to prepare a transfer or draft an invoice, and responding fast enough for an in-app conversation. Qonto routes by complexity: routing each step to the right model on latency, performance, and cost. The agents’ complex missions run on Claude Opus 4.5 and Sonnet, while simpler steps go to smaller models, including Haiku. Access runs through Amazon Bedrock, with GDPR and EU AI Act compliance handled at the provider level. Claude also stood out for how well it integrates with Amazon Bedrock, from structured outputs and prompt caching to quota management. Every new release triggers fresh evals so each use case stays on the best model.

None of that rigor slowed the build: the project started in November 2025 and the first agent released six weeks later with several thousand beta customers. Cornay credits that speed partly to Qonto’s legal, risk, and security teams co-building the solution. The lab itself runs on Claude internally too: engineers work in Claude Code daily; product and design teammates live mainly in Claude Cowork, along with Claude Design.

An operator for the busywork, an analyst for the insight

The lab aimed Claude at two goals for users: save them time on admin and finance tasks, and turn their Qonto data into insight. Each goal became an agent that lives in the Qonto app and runs on Claude.

The operator agent takes the high-frequency work, routing each request to a specialized agent scoped to that task, which handles it end to end. A customer running payroll drags 15 or 20 pay slips into Qonto; the agent prepares them all in what Qonto calls a bulk transfer, ready for one final review before everything sends. The same flow covers invoicing: drop in a CSV of clients and the operator agent drafts every invoice, right customer, right amount.

The analyst answers questions about past and present transactions. “From a single conversation, one of our users was able to rebuild four years of cash flow,” said Allison Pianpanya, Staff Product Marketing Manager for the AI Lab. “He identified tax credits, categorized grants, and got a detailed breakdown of his expenses without even opening a spreadsheet.”

Beyond the agents Qonto builds, its Model Context Protocol (MCP) server lets customers connect their own Qonto data to Claude directly and build their own tools. Some have made subscription-audit dashboards to cut what they don’t use; within weeks of launch, one user pulled his transactions, balances, labels, and invoices into Claude, sorted flows across eleven business categories, and built live cash, burn, and runway indicators. “This morning I was on a call with a user who told me: I do a meeting, the meeting transcript is sent directly to Claude, and based on the transcript it creates a quote on Qonto, sent directly to my client,” Cornay added.

All of these flows touch money. “Regulation is our moat,” Cornay said. “From day one, control, transparency and trust were built-in by design. We have always believed that the agent can prepare, the agent can recommend, the agent can give the insights, but the user makes the decision. AI doesn’t reduce responsibility, it changes where it sits.”

Any action with a financial or customer relationship impact requires user confirmation. The review screen shows just enough to approve a transfer or judge whether an insight’s data is accurate. On the most sensitive use cases, deterministic checks sit alongside the model in the architecture.

“From day one, control, transparency and trust were built-in by design. We have always believed that the agent can prepare, the agent can recommend, the agent can give the insights, but the user makes the decision. AI doesn’t reduce responsibility, it changes where it sits.”
Sophie Cornay, Business Unit Manager AI Lab

The outcome

When customers trust, they delegate

Transfers now get sent 2x faster: the user uploads an invoice and the operator agent does the rest, with no beneficiary search, no amount entry, no reference copying. Client invoices take 3x less time to create, drafted by the agents and confirmed by the customer before sending. One pattern surfaced across users: they never had to learn the platform first. The onboarding barrier, as Pianpanya put it, “is disappearing entirely.”

“Users need to trust your agent,” Cornay said. “Otherwise they don’t delegate, and the value is when they start delegating. We were quite surprised to see transfers of 100,000 euros with agents. We were thinking maybe people would start with a very low amount, and no: when they trust, they just do it.”

One solo entrepreneur hands over two or three new clients a day; the operator agent does client creation and invoice drafting in one go, giving him back half a day of admin every month. Another manages 500-plus invoices a month for 550 clients. He tried the operator on his whole billing file to see if it could produce the batch in one shot. It could. He’s now weighing moving his entire client base to Qonto.

Banking reconciliation, one of customers’ most painful tasks, is next on the roadmap. The medium-term ambition changes who starts the conversation. “The next step is moving to proactivity,” Cornay said. “We start to pull the user when their attention is required, when there is an alert, versus having the user go into the app to perform tasks. This, we believe, at some point may disappear.”

“Users need to trust your agent, otherwise they don’t delegate, and the value is when they start delegating”
Sophie Cornay, Business Unit Manager AI Lab