Case study | Claude Platform

Qualified Health and the University of Texas System use Claude to identify patients who need life-saving care

Industry:
Healthcare
Company size:
Large
Product:
Claude Platform
Location:
North America

4–6 million patients per year

in Texas qualify for evidence-based interventions but never get identified

1 million+ patient population

at The University of Texas Medical Branch now being screened by protocols built on Claude to identify candidates for intervention

Advancing Claude in healthcare and the life sciences
Advancing Claude in healthcare and the life sciences

Transform healthcare from insight to action

Read more
Claude for Healthcare
Claude for Healthcare

Claude helps healthcare organizations move faster without sacrificing accuracy, safety, or compliance. Less administrative work, more time with the people you serve.

Read more

Qualified Health is a healthcare-native AI platform that identifies patients who qualify for life-saving treatments and improved evidence-based management but who would otherwise go undetected. The University of Texas System is one of the largest public university systems in the United States, with health institutions serving patients across Texas.

With Claude, Qualified Health and the UT System:

  • Screen a 2 million patient population to identify candidates for life-saving interventions
  • Route eligible patients directly into clinicians’ workflows with supporting documentation
  • Complete chart reviews in minutes that previously required extensive manual abstraction
  • Identify patients who benefit from medication optimization, therapeutic intervention, or further discussion
  • Plan to expand from cardiology to primary care, vascular, GI, rheumatology, and neurology by end of 2026

The problem

In Texas, almost every county experiences some critical physician shortage. Healthcare providers know that catching diseases earlier leads to better outcomes, but the information needed to identify at-risk patients is buried in fragmented clinical data that no human could reasonably review at scale.

“People both want and deserve a level of access to healthcare that our workforce can’t realistically deliver without AI augmentation,” said Dr. Peter McCaffrey, Chief Digital and AI Officer at the University of Texas Medical Branch (UTMB).

Healthcare systems spent years digitizing their records, but digitization didn’t make the data usable. “The problem we face is literally one of search, retrieval, and comprehension,” McCaffrey said. “It’s 90% of what we do. It’s where so much of our workforce gets burned out and it’s where most care gaps accumulate. The size and scope of that data are only growing, the breadth of our responsibility to patients is only growing, but our workforce is not keeping pace.”

Organizations ended up with vast amounts of unstructured clinical notes, imaging reports, and test results scattered across disconnected systems. A patient may receive a new diagnosis of heart failure and may be started on therapy, but those medications and dosages may not align with the latest guidelines. Meanwhile, a Cardiology team–even at the same hospital–may be aware of the latest guidelines, but they would not be aware of whether newly diagnosed patients are receiving guideline-directed care even though doing so improves mortality. In Texas, an estimated 4–6 million patients qualify for evidence-based interventions each year and never get identified—resulting in preventable deaths, avoidable complications, and growing strain on the healthcare system.

Claude powers population-scale patient identification

Qualified Health built an AI platform with Claude Sonnet 4.5 to help health systems identify patients who qualify for proven, evidence-based interventions at population scale. Claude was selected following a structured evaluation of multiple models, based on its performance in accurately extracting clinical information, minimizing hallucinations, and producing outputs that are fully traceable to source data, capabilities required for safe use in clinical settings.

The platform integrates fragmented clinical data, such as notes, laboratory results, imaging, and procedural records, and applies precise, guideline-based clinical criteria to determine patient eligibility across a broad set of cardiology practices.

Patients who meet those criteria are surfaced directly into clinicians’ existing workflows for review, with supporting documentation generated to trace each finding back to source data. This approach shortens the path from identification to treatment while preserving clinician oversight, enabling health systems to deliver evidence-based care more consistently and at a scale that was previously infeasible.

From reactive care to proactive intervention

Justin Norden, MD, a physician and computer scientist, founded Qualified Health to help health systems deploy AI safely and at scale across clinical and administrative operations, enabling clinicians to find and treat patients who would otherwise fall through the cracks. His previous company focused on algorithm safety and trust in high-risk environments before being acquired for autonomous vehicle applications. That background shaped Qualified Health’s approach: building the infrastructure needed to monitor, validate, and govern AI performance in high-risk healthcare settings.

“If we caught patients earlier and intervened, that would be better for everyone. That’s very well known,” said Norden. “What is not yet well known is that today, we have the potential to do that.”

The partnership with the UT System began when Dr. McCaffrey was expanding his AI leadership role at UTMB. The institution needed a partner who could help them move fast and demonstrate real value, not just run interesting experiments. “We’re not so much interested in, oh, you did something that looks cool on a poster,” Dr. McCaffrey explained. “At this stage, we need true examples where AI is deployed in practice and it brings value to care because that is our mandate.”

For cardiologists at UTMB’s Sealy Heart and Vascular Institute, the workflow is straightforward. They log into Qualified Health’s platform and see a census of patients who have been pre-screened by AI and who have opportunities for more optimized management in areas like heart-failure and valvular disease. The system then brings forward relevant medical and historical context balanced with evidence-based appropriateness criteria to highlight those who might otherwise go unnoticed but who would benefit from improved management. The Claude-powered AI platform surfaces relevant details from each patient’s chart, extracting and synthesizing information that would be impossible to manually compile across a patient population.

“I could spend hours looking through charts and find things to worry about,” Norden said. “But you can’t do that on 10,000 patients.” The system doesn’t replace clinical judgment, he added. It amplifies it, enabling clinicians to apply their expertise at a scope that was previously impossible.

Choosing Claude for clinical accuracy

Qualified Health continuously evaluates multiple large language models through a rigorous internal benchmarking process that combines automated testing with structured review by practicing physicians. Models are assessed on their ability to accurately extract structured clinical information from complex source data, minimize failure modes such as hallucinations, and provide traceable citations back to underlying records.

“Our focus is on precision and reliability,” Norden said. “We need models that can consistently identify the right clinical signals, avoid introducing errors, and make every output fully referenceable to the source data. In our evaluations for this work, Claude demonstrated the strongest performance across those dimensions.”

“Safety is non-negotiable in healthcare,” Norden added. “Anthropic has been a clear leader in building models with strong safety foundations, and that was an important factor in our decision-making.”

The validation process reflects Qualified Health’s roots in algorithmic safety and clinical rigor. Each deployment follows a staged approach that includes retrospective back-testing on historical data, automated evaluations, structured physician review, and controlled rollouts prior to broader use with partners.

“There are no fully automated clinical decisions being made,” Norden emphasized. “Every output is reviewed by clinicians, with direct validation against source data. Human oversight is built into the system by design.”

The outcome

In the first month of deployment, the platform revealed that as many as a third of patients with heart failure have opportunities for improved optimization in guideline directed medical therapy. In the initial wave of review, this translated into dozens of patients with opportunities for evidence-based improvement in medication management which cardiologists could then validate and notify care teams. “This is a great example of AI actively augmenting the clinical workforce”, McCaffrey said. “It’s well known that many patients with heart failure can benefit from improved pharmacologic management but examining this adherence and medication practice across a population just isn’t feasible; we don’t have the clinician bandwidth for that.”

The approach extends beyond cardiology. “We started in cardiology, but this isn’t just a cardiology tool,” McCaffrey noted. “It’s the same problem everywhere—there’s a patient in GI with early cirrhosis, there’s someone in vascular with an aneurysm that’s never been flagged. The information is there. We just haven’t had a scalable way to surface it. The need isn’t for AI to make medical decisions; instead, the need is to bring buried issues to the foreground so that clinicians can make medical decisions.”

Cardiology was a deliberate starting point as a specialty with well-established diagnostic criteria, clear clinical guidelines, and availability of proven interventions with life-saving potential.

Building on UTMB’s success, the initiative is now expanding system-wide. By the end of 2026, new deployments will help health systems across Texas identify patients eligible for evidence-based treatments in primary care, vascular, gastrointestinal, rheumatology, and neurology specialties. Dr. McCaffrey chairs AI work across all UT System health institutions, and the system views itself as responsible for all Texans across its exceptional geographic, medical, and socioeconomic diversity.

Dr. McCaffrey added: “Being able to scale that intelligence, that clinical reasoning, to everyone, everywhere is a really inherent social good.”

‍

“Safety is non-negotiable in healthcare. Anthropic has been a clear leader in building models with strong safety foundations.”
Justin Norden, MDCo-Founder, Qualified Health