Q&A | Claude Enterprise

Quantium scales Claude across Australia’s largest enterprises

Industry:
Professional services
Company size:
Large
Location:
Asia Pacific

1,200+ Claude Enterprise users

across Quantium

91% weekly usage

across global workforce

Cowork
Cowork

Give Claude access to your local files and let it complete tasks autonomously. Agentic capabilities for non-technical knowledge work.

Read more

Quantium is an AI and data analytics company headquartered in Australia, with more than 23 years of experience building AI and data solutions for retail, consumer, financial services, government, and health organizations. The firm designs, builds, and deploys AI agents for a client portfolio of large-scale enterprise clients. We sat down with Justin Spratt, Executive, AI Partnerships at Quantium, to talk about how enterprises are deploying Claude, what’s blocking them, and how Quantium’s own development culture has shifted.

Anthropic: There’s a lot of noise about AI disrupting consulting. What’s your read on what’s actually changing?

Justin Spratt, Quantium: Firms do face a workforce-retooling challenge. We believe there is still significant skills uplift required from the consulting firms and systems integrators to build full agentic workloads. On our side, demand for AI-native engineers and the consultants who can pair with them is increasing, not decreasing. Traditional software engineering is giving way to AI-native engineering, where engineers can spec, build, and deploy agents in days. The demand for agents over the next two to three years appears to be exponential, and someone must build and manage them to ensure economic value is delivered to the client. That’s a much bigger opportunity space than the one we were operating in two years ago. The constraint isn’t demand. It’s change management.

Quantium has over twenty years of data science work behind it. How does that legacy show up in your AI consulting today, and where do you see the biggest pull right now?

Spratt: The data science work is what gets us into the room. We’ve spent two decades building data assets for banks, governments, retailers, and health organizations. When AI showed up as a real category, we had the data foundation, the customer relationships, and the operational track record already in place. That mattered, because the conversations we’re having now are about acting on data that we in many cases architected, built or managed.

The pull is across more verticals than people assume. Retail and financial services are the usual suspects, but mining is a meaningful growth area too. The operational safety work in remote sites is checklist-heavy and investment-rich, and it’s the kind of work where careful augmentation can move the needle. The bottleneck today is actually hiring. We’re bringing on roughly 100 new AI-skilled people into a 1,200+ person organization just to keep pace with what’s in front of us.

“The demand for Cowork is enormous. Every CIO and CISO we talk to is asking about it.”
Justin Spratt Head of Executive Partnerships, Quantium

Walk us through your internal Claude footprint. Where is it deployed across the company?

Spratt: We’ve rolled Claude Enterprise out to all our 1,200 employees, with 91% weekly usage. Six hundred of those are on Claude Code covering data scientists, engineers, consultants, and back office team members. Our development lifecycle is now spec-driven rather than waterfall, and that shift has come directly from how our engineers work with Claude day to day. I use Cowork myself for research summaries, automated data flows, and to run a pass across my inbox to flag what I’m missing. It means I drop fewer balls.

A lot of enterprises came out of 2025 worried about the AI investments they’d already made. What did you see, and what’s the underlying issue?

Spratt: There is a lot of C-level anxiety about pilots that didn’t translate into value. In some cases, big deals landed inside enterprises without execution plans or transformation roadmaps attached. The technology arrived, but the people on the other side haven’t been brought along far enough to extract the economic value.

We’ve spent 23 years building production systems in regulated environments, and one of the things you learn doing that work is that AI moves at the speed of culture. It can only go as fast as you can get people to use it. The rate-limiting factor at scale is change management, not technology. We saw that early, which is why we rolled Claude across our own organization first. That level of adoption isn’t an accident. It’s what happens when leadership uses the tools themselves and the rest of the organization follows.

That’s why leadership role-modeling and training sit at the centre of how we work with clients. Without it, you end up with another set of pilots that look good on a slide but don’t show up in the P&L.

You’ve developed a specific workshop format for first conversations with CEOs, C-suite, and board executives that’s been a deliberate answer to that pilot-fatigue problem. How does it work?

Spratt: We run a C-suite GenAI training masterclass called AI Executive Edge. It’s peer-to-peer. Our leadership team runs in-person sessions for other CEOs and executives. Successful organization-wide AI adoption is led from the top. If a CEO, their leadership team, and the board aren’t using the tools themselves, they can’t credibly drive the agenda, and the organization slows down behind them.

AI Executive Edge came out of a pattern we kept seeing. The organizations moving the fastest, and getting the most economic value from AI, had their leadership using it for their own executive work, not just sponsoring it for others. You only see the real value when you take on the more advanced skills yourself, and then share that with your team. That’s where real change and adoption start.

Our own CEO, Adam Driussi, spent significant time building his own digital twin and a digital advisory board, and that’s some of the teaching material. In a session, our leadership team runs three hours of practical training directly for C-suite executives. The conversation that produces is different from the one you’d have in a pilot review. It moves from “should we invest in AI?” to “where do we deploy this next quarter?”

We’ve also extended AI Executive Edge to our clients, training their leadership teams to use generative AI in their own roles.

Claude Code

Anthropic's agentic coding tool. Claude Code understands your codebase, edits files, runs commands, and helps you ship faster.

Read more
“We’ve rolled Claude Enterprise out to all our 1,200 employees, with 91% weekly usage. Six hundred of those are on Claude Code.”
Justin Spratt Head of Executive Partnerships, Quantium

What does Claude Code rollout look like at enterprise scale? Where does it land cleanly, and where does it get hard?

Spratt: It gets hard for the same reason Claude Cowork does: governance. You can’t deploy Claude Code inside a listed enterprise and let an engineer use it against production data without identity mapping and access controls in place. Smaller organizations have fewer constraints, which is why pilots often happen there first. The work we’re focused on is at enterprise scale, where the change management challenge is greatest.

We’re in conversations right now about enterprise rollouts at scale. This work is helping the client redesign how they build software with AI in the loop. Their existing delivery cycles weren’t designed for it. Once you do that strategy work, the adoption follows.

How are you thinking about agent infrastructure for those enterprise deployments?

Spratt: We’ve moved to building agents natively on hyperscaler platforms like Amazon Bedrock and Google Agent Platform, where we hit a model garden and deploy Claude models from there. Part of that is pragmatic: enterprises default to whatever cloud they’re already in, and the hyperscalers are putting real funding behind making agent workloads easy to spin up on their infrastructure.

The thing most enterprises don’t realize yet is that the agent layer doesn’t technically have to be tethered to the infrastructure layer. They treat it as a single decision. It isn’t. Your data has to hit a model to produce value, but interoperability between the hyperscalers is real, and the more sophisticated digital-native customers we work with treat the agent layer as a separable choice. That’s where data-platform partnerships matter. We have a Snowflake and Databricks relationship for that reason: the governance layer and pipelines are strong, and for those customers, data governance is a gating issue.

Claude Cowork is the newest piece of this picture. Where does it fit for you, and what’s holding broader enterprise rollout back?

Spratt: With the increased capability of Cowork, we’re carefully weighing how we balance this with our trust obligations. Identity management is one of the major components we’re thinking about. Rolling out Cowork well requires admins to actually set up their roles for knowledge workers so agents can act autonomously.Once that mapping exists, the information security guardrails fall into place. The demand for Cowork is enormous. Every CIO and CISO we talk to is asking about it.