Case study | Claude Platform

Quillit eliminates 80% of the time-consuming tasks of qualitative research using Claude

Industry:
Professional services
Company size:
Small
Product:
Claude Platform
Location:
North America

80% reduction

in report writing time

89-98% accuracy

in citation accuracy with Claude 3.5

Quillit ®, a product developed by Civicom ®, uses Claude to transform the qualitative research process for market researchers. This reduces time spent writing research reports by up to 80%, ensures data security, and uncovers nuanced insights.

With Claude, Quillit:

  • Reduces report writing time by up to 80% for clients
  • Achieves 89-98% citation accuracy with Claude 3.5, up from 60-70% with previous models
  • Processes more interview data simultaneously with Claude’s expanded context window
  • Implemented their MVP in 3 months, with new features added every 1-2 months

Streamlining the qualitative research process

For qualitative market researchers, conducting in-depth interviews, focus groups, transcribing, analyzing, and reporting data is immensely time-consuming. Critical insights risk getting buried in transcripts and notes.

Jason Deniega, Product Manager at Quillit, explains, “Our vision is to simplify and accelerate research: to eliminate the time-consuming parts, so our clients can focus on finding nuances in their data.”

Quillit serves qualitative market researchers seeking to understand the “why’s” in business and consumer behavior. Their workflow encompasses pre-research, respondent recruitment, data collection, analysis, and reporting. Quillit aimed to streamline this entire process while maintaining high data privacy and security standards.

Why Quillit chose Claude

After extensive evaluation, Quillit selected Claude for several key reasons. Anthropic’s emphasis on data ethics and governance aligned perfectly with their clients’ strict content analysis requirements. The AI’s benchmark performance on multi-task learning and reasoning capabilities also proved superior for Quillit’s use cases.

“Accuracy and peace of mind around data concerns are top priorities for our clients, and we wanted Quillit to deliver on that promise,” says Deniega. “Anthropic’s emphasis on data ethics and governance for Claude models aligned with our clients’ expectations.”

The implementation process was also straightforward. Quillit’s team quickly learned to work with Claude. “We’re very satisfied with Claude’s performance and the support from our Anthropic account manager,” notes Deniega.

How Claude powers qualitative research insights

Quillit harnesses Claude for key aspects of the qualitative research process:

  • Summarizing interview transcripts: Quickly distilling key points from lengthy conversations
  • Querying qualitative data: Enabling researchers to ask specific questions about their data
  • Generating contextual citations: Creating precise references to transcripts and video recordings
  • Conversation threading: Allowing researchers to explore specific insights
  • Research overview: Providing a birds-eye view of all research questions and responses across all interviews

This approach allows researchers to gain deeper insights in significantly less time.

Delivering measurable impact for researchers

Since integrating Claude, Quillit has transformed the research experience for clients. The most dramatic benefit has been time savings, with report writing time reduced by over 80%.

Deniega explains, “Before using Claude 3.5 Sonnet, our accuracy rating for citations was around 60-70%. After that, it was between 89-98%. This level of precision is crucial for our clients’ confidence in the insights they receive.”

Researchers have embraced these improvements. One client shared, “Creating the AI reports was so easy. My client was extremely happy with the results, and it looks like this may be the only deliverable from now on!”

Another highlighted, “Once oriented, Quillit is very easy to use. I like the ability to segment responses in an easy way and with a single file. I like that it will accommodate multiple file types.” It’s noteworthy that Quillit can accommodate the combination of all types of research data, regardless of the platform used to capture the data..

Building the future of AI-powered research

Quillit plans to leverage Claude to streamline the entire research lifecycle. They’re exploring an AI moderator for interviews and seamlessPowerPoint generation from Quillit reports.

“Our work with Anthropic is just starting,” says Deniega. “We’ve had success using Claude for the market research industry, and we’d like more people to know about that!”

By combining Claude’s capabilities with their deep understanding of qualitative research workflows, Quillit is transforming how researchers uncover insights – making the process faster, more thorough, and more accessible while maintaining the highest standards of data security and privacy.