Q&A | Claude

RAINN brings crisis support to encrypted messaging platforms with Claude

Industry:
Beneficial Deployments
Company size:
Small
Location:
North America

Signal Messenger integration in 30 days

extending encrypted, anonymous access to RAINN’s services

Full crisis support deployed for higher education institution in one week

via WhatsApp, text, and phone services

Beneficial Deployments
Beneficial Deployments

Accelerate the work that matters most

Read more

RAINN, the Rape, Abuse & Incest National Network, has connected survivors of sexual violence with confidential support for over 30 years through its National Sexual Assault Hotline and online services. As CTO, William Bondurant leads the engineering work that extends RAINN’s reach to new channels, including building the hotline interface on encrypted messaging platforms like Signal. We spoke with William about how RAINN’s engineering team uses Claude Code to build infrastructure for crisis support, while still keeping the crisis support itself fully human. As RAINN has adopted Claude across its operations, their guiding principle is that AI’s role is to connect survivors with human support faster, not to replace people. The following conversation has been edited for length and clarity.

Anthropic: You’re CTO of an organization that has supported survivors of sexual violence for over 30 years. What is the role of technology and AI in that mission?

William Bondurant, RAINN: The mission has been the same for 30 years: connect survivors with confidential, anonymous support. What’s changed is how people reach out, and that’s where technology comes in. Every channel we build has to be anonymous, confidential, and encrypted, because the people reaching out are navigating a crisis and need to trust us completely. And the efficiency matters as much as the reach: when we don’t have to spend on building a channel by hand, that funding can go to supporting RAINN’s victim services. RAINN support specialists are highly trained, trauma-informed professionals who staff the National Sexual Assault Hotline. They provide free, confidential, 24/7 crisis interventions and support for survivors of sexual violence and their loved ones. That’s how I think about technology here. It’s always in service of the mission to stop sexual violence and get support to more people, more of the time.

Anthropic: RAINN has expanded from the traditional phone, online, and text hotline to encrypted messaging platforms like Signal. For survivors specifically, why does the choice of channel matter so much?

Bondurant: For a survivor, there can be real fear of repercussions in reaching out for help. When a survivor works up the courage to make contact, maybe they’re ready and maybe they’re not, and they need to know they can trust the channel completely. We have an obligation, from a safety and a trust perspective, to be completely anonymous and completely confidential. That’s why we’ve been adding ways for survivors to reach us through Signal, WhatsApp, and coming soon, Telegram. You don’t have to give us any information about who you are. When you’re ready, we’re here.

“We’re not putting a bot up to triage people. Our mission is to put a survivor in contact with a trained human. Everything Claude does at RAINN is on the way to that connection, not in place of it.”
William Bondurant CTO, RAINN

Anthropic: What’s the standard you hold yourselves to for any new channel you bring online?

Bondurant: Your privacy and your anonymity. These conversations are 100% encrypted. I don’t know who you are. You don’t know who you’re talking to on the other end. But we’re here to provide that support. That’s the standard. It has to be like that for the medium to be aligned with our mission.

That trust has to extend to the platform itself, not just our promise to the survivor. Platforms like Signal, WhatsApp, and Telegram work because no one, whether employees or bad actors, can see the messages.

Anthropic: RAINN runs on AWS and uses Claude Code through Amazon Bedrock. Walk us through how your engineering team uses Claude Code to build new integrations.

Bondurant: We’re an AWS shop, so we go through Amazon Bedrock. What Claude Code changes is how much my engineers can take on, and how fast. They can spin up a council of agents to cut code for an integration like Signal, with Telegram next, working from a clear spec and reviewing everything before it ships. An integration like that used to be months of engineering work. Now our small team can stand it up in a fraction of the time. That speed is the whole point for us: the faster we can build a channel, the sooner survivors have one more safe way to reach a support specialist. We’re not a large engineering organization. We have to move fast and do more with what we have.

Anthropic: Tell us about the Signal Messenger integration. What did it take to build, and what does it look like for the survivor and the support specialist?

Bondurant: Signal provides a command-line interface that developers can use to build connectors into support platforms. The work is taking that CLI, wiring it into AWS, piping the conversation into our victim services console, and implementing the redaction logic. In our particular case, everything has to be anonymous and confidential. If a survivor puts in “I live at 123 Maple Lane,” we have to redact that and wipe it to make sure it’s not transmitted, logged, or stored. That’s not a small thing to get right.

When you reach out, it’s anonymous and confidential. We’re not looking at your IP address, and we’re not looking at the content of why you reached out. Keeping messages from being logged or stored, and redacting personal details in real time, took real engineering, and we built that pipeline ourselves, with Claude Code’s help. The redaction runs entirely in our own system; the survivor’s message is never sent to or stored by Claude. Claude Code let us build to our anonymity and confidentiality standards without compromising them.

From the survivor’s side, you’re messaging on Signal. You can find RAINN there the same way you’d find anyone else on the app. From the victim services side, the message comes into the same console that support specialists already use. They’re not logged into Signal. They’re not switching between tools. The conversation just shows up where they work. End-to-end encrypted, no survivor PII retained in our system, no break in anonymity.

With Claude Code, we shipped the full Signal integration in roughly 30 days. We’re one of the first crisis hotlines where people can actually reach out directly to us over Signal.

Anthropic: You also recently stood up a full WhatsApp, text, and phone service suite with a higher education institution in one week. How did Claude Code make that possible?

Bondurant: This university approached us as they were expanding services for students affected by sexual violence on campus. But the timing shifted. They weren’t sure when exactly they’d be ready. Normally that’s a problem because development timelines don’t bend to moving deadlines. With Claude Code, we could move on their schedule. When they said go, my principal engineers tasked Claude Code with building out the connectors, and we deployed a full WhatsApp, text, and phone service within a week. That velocity is not something I could have delivered otherwise.

Anthropic: Beyond engineering, you run much of RAINN’s operations on Claude. What made it the right fit across the whole organization?

Bondurant: Claude is our connector. It enables us to run one suite instead of a stack of separate solutions, integrated with the applications we already use. Our finance team works inside Excel with connectors Claude provides to our accounting and personnel management tools.

The communications team uses Claude connectors for fast-tracking everything from presentations to creative briefs. Having Claude help with administrative tasks allows you to free up resources to focus on your core services. For my own day-to-day, I don’t schedule my own meetings anymore. Cowork does it.

Anthropic: You’ve come up through AOL, AWS, and Facebook. What’s different about the AI shift, and how have you helped your team navigate it?

Bondurant: I came up through America Online in the late nineties and early 2000s, then Amazon Web Services, then I built out the AI network for Facebook. So I’d already seen the leap from dial-up, broadband, on-prem to virtualization to cloud, and the leap to AI inside AWS and Facebook. By the time I came over to RAINN, I didn’t need any convincing to implement AI.

Every efficiency on the tech side is capacity we can put back into people. Every new channel we add, like Signal or WhatsApp, means more contacts coming in, which means we need to scale our support specialists staffing appropriately. Solutions like Claude Code allow us to scale rapidly from a tech perspective, while we are cost efficient to ensure our contact agents can scale appropriately as we expand our reachability.

Anthropic: How do you address concerns from stakeholders about AI in a sensitive domain like crisis support?

Bondurant: The headlines around AI are usually about layoffs or replacing people, and in the crisis support world that overlaps with the documented and dire danger of using AI to replace humans in crisis intervention. Both are very real concerns. My approach as the builder of the tech infrastructure that makes human engagement possible has been to keep the framing on automation, not replacement. The tech does more so the mission can have more human connection, not less.

We’ve also been clear philosophically: AI is not going in front of the survivor. We’re not putting a bot up to triage people. Our mission is to put a survivor in contact with a trained human. Everything Claude does at RAINN is on the way to that connection, not in place of it.

Nonprofits
Nonprofits

Turn limited resources into lasting impact. Generate grant proposals, track program outcomes, and free your team to focus on serving your community.

Read more
“The role of the technology is to clear the path between the survivor and that human being.”
William Bondurant CTO, RAINN

Anthropic: RAINN’s work extends beyond direct support into policy. Does that shape how you approach building AI tools in this domain?

Bondurant: It does. We have a policy team that works on legislation like the Take It Down Act, so we understand tech-enabled sexual abuse (TESA) from the legislative side, not just the support side. That perspective shapes how we build. We know what survivors are up against, and we build survivor-facing tools accordingly: every channel is encrypted end to end, and survivor conversations stay inside our own environment—they’re never sent to the AI tools we build with.

Anthropic: RAINN has been firm that AI will not replace your victim services staff. Why is that line so important?

Bondurant: We are not going to replace our victim services staff with AI. How we’re going to use AI is to automate and get that human being to a human being quicker, faster, and better.

The hotline has been around for 32 years, and what’s made it work is that on the other end of the line, when someone finds the courage to call, there’s a person. A trained person who knows what they’re doing. The role of the technology is to clear the path between the survivor and that human being.

Anthropic: What’s next on your roadmap?

Bondurant: The next build I want to do is a real-time search sidebar for our support specialists. Think about how the Claude plugin appears in Excel, Word or PowerPoint. I want that for the support specialists. It would surface what the support specialist needs, right when they need it, without storing anything, and without Claude ever reading the survivor’s side of the conversation. The specialist asks a question; the sidebar answers from our own information database.

As an example: what’s the statute of limitations in a given state? Today, the support specialist has to swivel over to the information database we maintain internally, look it up, and come back to the conversation. Same thing with local resources. The goal is if someone needs to know where the nearest shelter is in a given city, the sidebar would surface the address. The survivor doesn’t wait.

Anthropic: What advice would you give to other nonprofit leaders thinking about adopting AI for mission-critical work?

Bondurant: Two things. First, don’t let the headlines convince you AI is just about cutting headcount. If you approach it that way internally, you’ll lose your team. Instead, approach it as automation that frees your people to do more of what they’re trained to do. That’s a different conversation.

Second, take your encryption and confidentiality requirements seriously when you pick platforms. The technology has to be aligned with your mission. For us, that meant going with platforms where the privacy story is end-to-end. If you skip that step, the rest of what you build doesn’t matter.