Case study | Claude Code

Rakuten accelerates development with Claude Code

Industry:
Ecommerce
Company size:
Large
Product:
Claude Code
Location:
Asia Pacific

79% reduction

in time to market (from 24 days to 5 days)

7 hours

of sustained autonomous coding on complex refactoring

Case Study: Rakuten
Case Study: Rakuten

Rakuten uses Claude Managed Agents to turn every employee into a builder—shipping major releases every two weeks instead of quarterly and cutting critical errors by 97%.

Read more

Rakuten, a leading Japanese technology company, is using Claude Code to transform software development, enabling their engineering teams to automate coding tasks that accelerate time to market while reliably powering AI features for millions of customers.

Key results with Claude Code:

  • Achieved 7 hours of sustained autonomous coding on a complex open-source refactoring project
  • Reduced time to market for new features by 79% (from 24 days to 5 days)
  • Delivered 99.9% accuracy on complex code modifications
  • Deployed Claude Managed Agents across product, sales, marketing, finance within one week

Empowering every team to innovate at speed

With over 70 businesses spanning e-commerce, travel, fintech, digital content and communications, Rakuten is using AI to better serve their customers, business partners and employees. “We want to give all our teams the power to innovate quickly and drive greater impact for customers faster,” said Yusuke Kaji, General Manager of AI for Business at Rakuten. “It’s about multiplying what each team can achieve, not just automating existing tasks.”

The scale of Rakuten’s ambition presented unique challenges. With thousands of developers serving millions of customers, they needed AI to accelerate time to market while maintaining enterprise-grade quality and security standards. “Speed and ROI are our key metrics,” Kaji explained. “We measure success by how quickly we can deliver value to customers, not just how fast AI can write code.”

Rakuten is weaving AI throughout its entire business operations as part of its “AI-nization” strategy. This includes building AI agents and large language models using the best open models and from the ground up, giving the company a unique understanding of the technology’s potential. That foundational approach, coupled with a commitment to providing Rakuten employees with the best tools available, inspired the team to push the boundaries of AI-assisted software development.

When Anthropic released Claude Managed Agents, Rakuten shipped enterprise agents across product, sales, marketing, and finance that plug into Slack and Teams, letting employees assign tasks and get back deliverables like spreadsheets, slides, and apps. Each specialist agent was deployed within a week.

“With Managed Agents, our power users become like Galileo, contributing across domains far beyond a single specialty or discipline,” Kaji said. “We deploy each specialist agent within a week, managing long-running tasks across engineering, product, sales, marketing, and finance, generating apps, proposal decks, and spreadsheets in sandboxed environments. As agents become more capable, Managed Agents lets us scale safely without building agentic infrastructure ourselves, so we can focus entirely on democratizing innovation across the company.”

Selecting Claude Code for enterprise-scale development

Rakuten’s evaluation of existing AI coding tools revealed a consistent problem: most required constant human guidance and couldn’t navigate complex, multi-language codebases. Claude Code solved both issues, delivering genuine autonomous development at enterprise scale.

This autonomy has started to multiply engineering capacity across Rakuten. “You can have five tasks running in parallel by delegating four to Claude Code while focusing on the remaining one,” Kaji explained.

An inflection point came when Kenta Naruse, Machine Learning Engineer, tested Claude Code’s capabilities by giving it a complex technical task: implement a specific activation vector extraction method in vLLM, a massive open-source library with 12.5 million lines of code in multiple programming languages. Claude Code finished the entire job in seven hours of autonomous work in a single run. “I didn’t write any code during those seven hours,” Naruse recalled. “I just provided occasional guidance.” The implementation achieved 99.9% numerical accuracy compared to the reference method, reinforcing that Claude Code could handle Rakuten’s advanced engineering challenges.

This breakthrough, combined with Anthropic’s commitment to responsible AI that aligned with Rakuten’s values, convinced leadership that Claude Code could transform their development process.

“You can have five tasks running in parallel by delegating four to Claude Code while focusing on the remaining one.”
Yusuke Kaji General Manager of AI for Business

Transforming development workflows across the organization

Instead of retrofitting existing processes with AI, Rakuten redesigned their development workflows around Claude Code’s capabilities.

Engineers use Claude Code throughout the development lifecycle: writing unit tests, mocking APIs, building components, fixing bugs and generating documentation. New team members leverage Claude to understand complex codebases and architectural decisions, dramatically accelerating their ability to contribute meaningfully to projects.

This accelerated development directly benefits Rakuten’s organization and customers alike. Teams ship features in days instead of weeks with augmented workflows:

  • AI-powered code review: Provides instant feedback on pull requests, improving code quality and development speed
  • Parallel development: Runs multiple Claude Code sessions simultaneously to eliminate bottlenecks and accelerate feature delivery

The transformation extends to how individual developers work. Diego Mateos, Senior Machine Learning Engineer at Rakuten, discovered Claude Code changed his approach to coding, saying “I wasn’t naturally using test-driven development before, but Claude Code makes it so easy. It generates comprehensive tests instantly, then builds features that pass them. It’s completely changed how I develop and made me a much more efficient engineer.”

Achieving measurable business impact

The results have been impactful for both Rakuten’s business and their employees. Engineering teams saw their average time to market for new features drop from 24 working days to 5 days—a 79% reduction that changed how Rakuten delivers innovation. “Our time to market has been significantly brought down because Claude Code gives us those super powers to make executions much, much faster,” said Manoj Desai, Manager at Rakuten’s AI Empowerment Section. The seven-hour autonomous coding session became a turning point for Rakuten. “After the announcement, teams from across the company were asking about it,” Naruse shared. “When I explained that Claude Code did it with minimal human input, people were stunned. They realized this could transform how we build software.”

Beyond speed, Claude Code has democratized development capabilities across Rakuten. “We asked non-engineers to use Claude Code as well,” said Kaji. “Thanks to the terminal interface, colleagues from non-technical roles can contribute to coding projects without directly editing code. With appropriate context and coding guidelines, Claude Code acts as a safety guardrail.” This expansion of contributors to technical projects has accelerated innovation velocity, one of Rakuten’s key metrics alongside test coverage and “AI-nization ratio.”

The success has inspired even more ambitious projects. Naruse is now building an “ambient agent” that breaks complex tasks into 24 parallel Claude Code sessions, each handling different aspects of updating Rakuten’s massive monorepo. This project would typically take over a month to complete manually.

Rakuten and Anthropic: Building the future of AI-powered development

Following successful pilot implementations, Rakuten’s leadership is committed to scaling Claude Code access across their massive developer organization. The company is expanding Claude Code’s capabilities from handling quick tasks to managing complex, multi-hour workflows that will become routine parts of development.

“Claude Code is not just a tool—it’s part of our AI journey,” said Desai. This journey, built on shared values between Rakuten and Anthropic around developing helpful, honest and harmless AI, aims to responsibly transform how software is created and delivered to customers.

Rakuten’s AI-nization offers a blueprint for enterprise transformation. By giving thousands of employees access to AI that can code autonomously and significantly augment engineers’ capabilities, Rakuten is creating an organization where technical barriers no longer limit innovation. Complex technical challenges become manageable, non-engineers can contribute to development and customer features ship in days instead of months.

Claude Code

Anthropic's agentic coding tool. Claude Code understands your codebase, edits files, runs commands, and helps you ship faster.

Read more
“With Managed Agents, our power users become like Galileo, contributing across domains far beyond a single specialty or discipline.”
Yusuke Kaji General Manager of AI for Business