Q&A | Claude Managed Agents

Inside Rakuten’s plan to turn every employee into a builder with Claude Managed Agents

Industry:
Ecommerce
Company size:
Large
Product:
Claude Managed AgentsClaude Platform
Location:
Asia Pacific

Major releases every two weeks

down from once a quarter

97% reduction

in initial critical errors

Claude Managed Agents: Get to production 10x faster

We're launching Claude Managed Agents, a suite of composable APIs for building and deploying cloud-hosted agents at scale.

Read more

Rakuten is a global technology company with over 70 businesses spanning e-commerce, travel, fintech, digital content, and communications. As part of its company-wide “AI-nization” strategy, the company moved from using Claude Code to accelerate software development to building AI agents that work alongside employees in every business function. Yusuke Kaji, General Manager of AI for Business at Rakuten, spoke with Anthropic about why the team adopted Claude Managed Agents, what it took to go from experiment to production, and what changes when employees start delegating outcomes to agents instead of tasks. The following conversation has been edited for length and clarity.

Your team invested early in building agentic infrastructure from scratch. What changed when you started using Claude Managed Agents?

Yusuke Kaji, Rakuten: When you are at the frontier, you are often solving problems that have no prior art. We had a strong hunch early on that agents would need persistent compute, memory, and storage to move beyond chat-based AI interaction. That turned out to be exactly the right bet. Our engineers invested significant effort into the infrastructure needed to make our agents reliable and scalable. That was the right call at the time, because no one else had done it before.

Now managing the agent execution layer is not our core objective. With Managed Agents now handling scalability and reliability, that same engineering talent can be redirected toward what actually differentiates us: the agentic experience itself, and the safe, governed integration of agents with corporate systems. We see value in accomplishing things in a week rather than a year. The world will not wait for us.

Rakuten’s company-wide AI strategy accelerated with Claude Code. What made agents across the whole company the next step?

Kaji: From day one, we clearly saw the potential of Claude Code as a new way to work beyond engineering. We understand that technical innovation starts with a small group of users and then quickly scales to change the world. We see the agent as the next wave of that pattern.

With Managed Agents, our power users become like Galileo, contributing across domains far beyond a single specialty or discipline. We deploy each specialist agent within a week, managing long-running tasks across engineering, product, sales, marketing, and finance, generating apps, proposal decks, and spreadsheets in sandboxed environments. As agents become more capable, Managed Agents lets us scale safely without building agentic infrastructure ourselves, so we can focus entirely on democratizing innovation across the company.

In practice, we integrate agents with Slack, Microsoft Teams, and our own Kanban-style task system, where users create and assign tasks to agents. The workspace and artifacts are shared with colleagues. Managed Agents’ support for multiple environments lets us create separate workspaces for each of these use cases.

We learned we can get things done anywhere, particularly from our mobile devices. Information density tends to be sparse in written communication. By natively supporting mobile, we use voice to communicate with agents, capturing more detail about the problem we want to solve while assigning tasks on the go. We see this as especially encouraging because we have Rakuten Mobile as a mobile communications business. We democratized the telecom industry, and now, using this mobile network, we can democratize innovation with AI agents.

“Technical innovation starts with a small group of users and then quickly scales to change the world. We see the agent as the next wave of that pattern.”
Yusuke Kaji General Manager of AI for Business at Rakuten

Walk us through how the task system works in practice. What does a typical workflow look like?

Kaji: In one of our products, we collect user feedback through an agent. The agent chats with users to understand their needs and pain points, then creates tickets. Another agent or our human colleagues triage the tickets. If we decide to take it, we work with agents to finalize the PRD, wireframe, or prototype. We run the iteration quickly until we meet our success criteria.

Our colleagues showcased their leadership skills, managing teams of agents the way a strong leader guides a team. One of our colleagues regularly spawns multiple agents in parallel: one for market research, another for analyzing data, while reviewing outputs generated overnight by long-running agents, sharing concrete feedback in real time, and coordinating the results into a final deck.

You’ve called these power users “Galileo”: people who contribute across domains beyond a single specialty. Can you give a specific example?

Kaji: We have a product manager, Shoko Sakamoto, who now operates far beyond her primary role. She uses agents to build FinOps pipelines across multiple public clouds, fetching data from their APIs, building dashboards from scratch to monitor trends, and implementing customized views for various stakeholders. All by herself. She also sets up ambient agents with observability skills to track anomalies in products she manages. The agents notify her when something comes up.

Engineers like Tanapat Ratana made this possible. Leading the Applied AI Group, Tanapat designed an agent that investigates production exceptions, delivers root cause analysis to Slack, and self-improves from feedback. He distributed it across teams so that non-engineers like Shoko can set it up on their own products without depending on the engineering team.

Shoko now scales the products she manages at a speed we have never seen, overseeing major releases every two weeks when it used to take a quarter, while ensuring that growth is financially sustainable. We see her as our “Galileo.”

Some of your agents work for hours at a time. What becomes possible at that timescale, and how does it change what you delegate?

Kaji: Before, we had to break work into well-defined chunks for the agent to execute. Now that an agent can work for hours, we share the objective or end state we want to achieve, and the agent decides what tasks should be done. That’s the biggest change: we delegate goals, not tasks. This allows us to validate more hypotheses without investing as much cost and time.

Your agents also use memory to self-improve after each session. What have you observed about quality over time?

Kaji: Our agents with memory remember what went wrong in past sessions and avoid repeating those mistakes. In our pilot, initial critical errors dropped by 97%, with cost and latency down more than 30%, without any loss in output quality. Agents adapt, avoiding mistakes they have already seen.

When agents retain memory at scale, the organization itself learns. Today, institutional knowledge is fragmented across people, documents, and systems. With agent memory, every insight one agent gains becomes available to the entire system. Individual learning becomes organizational learning instantly. That is when we stop thinking about agents as tools that remember and start thinking about Rakuten as an entity that continuously evolves its own intelligence. The new categories of work that open up are not just harder tasks, they are tasks that require the full breadth of what the organization knows.

What’s the biggest lesson from this journey?

Kaji: Our biggest learning is this hypothesis we validated through our journey: you need to completely transform the way you work to maximize the “marginal returns to intelligence.” AI-nization is tough, but it is a required step to fully realize the potential of agentic systems.

What’s the end state you’re building towards?

Kaji: We do not see AI agents as future colleagues or competitors. They are systems around us. The modern corporation was invented to reduce the cost of coordination. We believe AI agents will do the same for innovation. Our end state is simple: Rakuten becomes an entity that lowers the cost of innovation so we can accelerate our contribution to society.

Case Study: Rakuten
Case Study: Rakuten

Rakuten uses Claude Code to accelerate software development, achieving 7 hours of autonomous coding and reducing feature delivery time from 24 days to 5 with 99.9% accuracy.

Read more
“With Managed Agents, our power users become like Galileo, contributing across domains far beyond a single specialty or discipline. We deploy each specialist agent within a week”
Yusuke Kaji General Manager of AI for Business at Rakuten