Ramp, a leading financial operations platform, has built a reputation for development velocity—shipping new features almost every other day that help companies control spend and automate manual work.
With Claude Code, Ramp is transforming their software development processes—enabling developers to build applications faster, collaborate more effectively, and deliver greater value to customers.
With Claude Code, Ramp achieved:
- 1+ million lines of AI-suggested code implemented in just 30 days
- 50% weekly active usage across engineering
- Up to 80% reduction in incident investigation time with new internal tooling
Engineering meets AI at Ramp
Ramp helps businesses save time and money through their advanced financial platform, offering spend management solutions that enable merchant-level restrictions, automated approval workflows, and streamlined expense processing. Known for their engineering-first approach, Ramp is now applying the same innovative mindset that drives their customer products to their internal development practices with Claude Code.
Austin Ray, Senior Software Engineer at Ramp said, “Technology has always been our competitive advantage at Ramp. We’ve built a culture that consistently seeks out and rapidly adopts the most advanced tools available. When we discovered Claude Code, our teams immediately recognized its potential and integrated it into our workflows, continuing the company’s tradition of embracing cutting-edge technology”
Why Ramp embraced Claude Code
After evaluating multiple AI coding assistants, Ramp’s engineering team found Claude Code offered unique capabilities that matched their development needs. What began as individual experimentation quickly evolved into a grassroots movement.
“Engineers would try it on their own and have such a transformative experience that they felt compelled to share with their colleagues. That initial experience created enthusiasm that spread further across our organization,” explained Ray.
The rapid spread is backed by compelling metrics: many engineers use Claude Code daily and nearly 50% use it weekly. This high retention rate shows engineers are increasingly adopting and benefiting from Claude Code. The team particularly values Claude Code’s effective tool integration and strong code suggestions, which set it apart from other AI models.
Ramp’s relationship with Anthropic has further accelerated adoption. “Our partnership with the Anthropic team has been exceptional,” explained Ray. “We have direct communication channels where our engineers can flag issues as they arise, and the response has consistently been swift and effective. This level of support has built tremendous trust in both Claude Code and our relationship with Anthropic, making it easier for us to confidently expand our use of the tool.”
A more productive and resilient engineering org
Here’s how Ramp engineers use Claude Code to move even faster:
- Test automation: Ramp has developed extensions to Claude Code that streamline the development-test loop by connecting Claude Code to their testing frameworks through the flexible command-line interface. Since Claude Code can be invoked through the terminal and process standard input/output streams—similar to traditional developer tools—Ramp engineers can easily pipe inputs and outputs between it and their testing frameworks, creating custom abstractions that automate the repetitive cycle of writing code, creating tests, and fixing errors. Claude Code independently analyzes test failures, makes the necessary code adjustments, and reruns tests until everything passes—all through familiar interfaces that integrate smoothly with their existing development environment.
- Enhanced documentation: Claude Code automatically generates comprehensive documentation across Ramp’s codebase, improving the documentation process with consistent, contextual information useful for both current and future development.
- Parallel development workflows: Developers run multiple Claude Code sessions simultaneously on the same codebase, each handling different tasks. This parallel processing eliminates wait time and significantly increases throughput.
- AI-powered incident response: Ramp is building specialized tools for incident management by connecting Claude Code to their observability stack such as Datadog and Sentry. Claude Code integrates with Model Context Protocol (MCP) servers to autonomously aggregate logs, error reports, and system metrics when incidents occur, giving engineers consolidated, relevant information quickly. Early observations suggest this integration could reduce initial incident triage time by up to 80% because on-call engineers can quickly understand complex system issues without manually piecing together data from multiple sources.
- Ticket-to-code automation: Engineers connect project management systems directly to Claude Code, which pulls ticket context, understands requirements, and implements solutions without manual information transfers.
Empowering AI experimentation across teams
While engineers at Ramp have integrated Claude Code deeply into their development practices—processing over one million lines of AI-suggested code monthly—teams across the organization are also adopting Claude Code for specialized workflows. “We’re seeing usage across product, design, data teams, and definitely engineering,” said Zack Field, Engineer at Ramp. “The data use cases are particularly interesting—allowing team members to interact with our Snowflake data warehouse using natural language instead of writing complex queries.”
This natural language interface has empowered non-technical staff in sales, risk, accounting, finance, and recruiting to extract valuable insights directly from company data without requiring specialized coding knowledge.
How AI fits into Ramp’s long-term view
Rather than just helping engineers work faster, Ramp is focused on optimizing their AI tools’ effectiveness through organization-wide process changes. This approach creates a virtuous cycle where both engineers and AI systems improve together, generating compounding benefits over time.
Ramp is excited about what the future of building will hold, and how the software engineering landscape will evolve as AI capabilities continue to advance. Already, Claude Code Code helps engineers leverage their skills, enabling them to focus on work that matters: building and shipping products that save time and money. Ramp sees a future where engineers focus increasingly on high-level architecture, innovation, and customer-centric problem solving, while AI handles more implementation details. By pioneering these workflows today, Ramp is positioning themselves at the forefront of the AI-powered development revolution, creating new possibilities that benefit both their team and customers.

