Q&A | Ramp

Office Hours: Building for the model that doesn’t exist yet

Office Hours with Boris Cherny
Office Hours with Boris Cherny

The best engineering teams are rethinking how they work with AI. Boris Cherny talks with technical leaders to uncover what's changing for their teams, from how they’re building with Claude Code to organization design, and the shifting workflows that come with it.

Read more

At Ramp, more agent sessions are now kicked off by automations than by humans. Boris Cherny sat down with CTO Rahul Sengottuvelu and Staff Software Engineer Austin Ray to talk about treating agents like coworkers, loops versus dynamic workflows, and why they refuse to build for the model that exists today.

Read the full transcript:

Rahul Sengottuvelu, Chief Technology Officer, Ramp: One of the first things I tried when I got my hands on Fable was I wanted to find a use case in Ramp that we can empirically verify. So it must be a large piece of code that I haven’t read, that Fable wrote. It must be in a non-product place. So something in CI. So this is for us in our testing suite. And I wanted to empirically verify it. To be able to produce a lot of data and check if the code is acting like it should. It’s been working really well. We’re running it for a few weeks in shadow, and it’s been consistently faster than what our current implementation is. But I threw the deep critical problems in our codebase. So we have this large monolithic Python code base, and I told Fable to fix all our import cycles. I also told it to make our app lazy. So the app boots up, and it’s an enormous amount of Python modules, and Fable made a lot of progress in both of these. A lot of this code was merged. Really understanding what the boundary of where these models break is very important, because those are the problems that we would want our people to try when the next Fable comes out or the next release comes up.

Boris Cherny, Creator of Claude Code, Anthropic: I have these tests that I give every model when they come out. And no model ever was able to do all of these things. But this is the first model that just did all the things. And when Fable struggled, I just used a dynamic workflow, you guys have used it. This is where Claude has a bunch of subagents that it orchestrates, and using algebra in the sandbox. But essentially it’s a new form of test time compute. And so you just tell Claude: use a workflow and Fable does it. Just yesterday, it actually reduced our CI time from, I think, 18 minute P50 to 6 minute P50. And just optimization after optimization after optimization. And they just kept profiling it. The code landed, then it waited a day and used a routine to schedule itself to run a day later to get that real production data. And then it just repeated this for days on end until it landed all these wins. And then it showed me a chart when it was done.

Austin Ray, Staff Software Engineer, Ramp: Rahul loves that. He’s a huge CI time minimization advocate.

Rahul: It’s all I think about.

Austin: I just have a follow-up question for you. So when you’re doing these dynamic workflows, I would have to expect that you’ve already built up the familiarity with Fable as a main agent? Like a foreground agent, right? Because there’s a lot of learning from what the 40 or 100 different agents are doing in the background that maybe you’re not seeing, but you do have to have comfort by that point, because that’s a big workload.

Boris: The agents have work translation, they might not, they’re executed, you know, in parallel or serial. You might add more rounds of adversarial verification or whatever it feels this task needs. So yeah, I just trust it. Essentially my mental model for dynamic workflows is the test time compute. It goes from low to medium, to high, to extra high, to max. And essentially the way to think about this is ‘This is the maximum amount of thinking the model can use.’ It won’t always use it, but it’s the maximum.

Austin: That’s why you have it on the thinking dial at the very end, right?

Boris: Exactly. And for me, dynamic workflows are just the next level. It’s another form of test time compute. It’s new.

Austin: How do you think about loops versus dynamic workflows for achieving some sort of long horizon thing?

Boris: So loops are repetitive work. And dynamic workflows are dynamic work. You don’t exactly know what the steps are ahead of time. I use a loop, for example, for babysitting my pull requests, to fix the CI, and rebase them automatically. But then I use dynamic workflows for things like system optimization, where you don’t necessarily know what the next optimization is.

Austin: It’s a total mental model shift. It does feel like using Claude Code for the first time, where you have to start relinquishing a lot of the software engineering workflow, including running commands to this agent, right?

Boris: I feel like, if you have a bunch of engineers doing work, loops are slicing a horizontal off of it. If there’s one task every engineer does every day, you can maybe take that and put it in a loop or in a routine. And this is something like a code review, babysitting a PR, addressing feedback. We just have dozens of these. I have one, for example, for deleting dead code. This is a routine that runs every day. And then on the flip side, you can do this vertical slice. And for us this is Claude Tag. An example of that is I’ll have Tag ship an experiment. It’ll make the experiment, it’ll land the PR, and then it’ll set a reminder for itself, using a routine to monitor and check in the next day, it’ll make sure that the exposures are balanced. It’ll crank up the exposure, make sure the experiment’s running, and maybe a couple weeks later, it’ll be like, all right, I’m going to ship this variant and it puts up another PR for that. And I wasn’t in the loop at all. At the beginning I asked Claude to do this. I stamped the pull request, but the rest was just Claude. Okay, I want to detour a little bit. I want to hear about your coding setups.

“We’ve tried to build for what comes three to six months down the line, because when you’re building for what’s available today, it might already be too late by the time you ship.”
Rahul Sengottuvelu Chief Technology Officer, Ramp

Austin: So iTerm2, pretty vanilla. No IDE these days. And as many panes as my monitors can handle. Pretty barebones Claude Code setups, so not a lot of plugins or skills or MCPs, pretty simple CLAUDE.md, inspired by your Twitter posts for the vanilla setup. I think it’s the best way to learn the models. And then a good amount of subagent use, adversarial review.

Rahul: Yeah, mine’s gotten increasingly background heavy, and most of my sessions are information gathering. It’s like, why is the memory spiking on the service? Or how can we get this project done faster? And it’s a great way to fan out a lot of sessions and gather a lot of context. When I do things local with Claude Code, it’s usually more hands on programming, closer debugging, or I need more services or context on my computer.

Boris: Has that changed a lot over time? Do you start with an Austin setup of just terminal, terminal, terminal, terminal? And then you move to this?

Rahul: We have so many services, a lot going on: databases and message queues and Reddits and all that. And so having multiple instances of local dev running can become a constraint very quickly. Especially with the latest models, I think they require much less hand-holding. And sometimes you just gotta let them cook, get out of the way. And so I found myself carrying my laptop with the lid open a little bit too much. And so then we decided to move.

Boris: That’s funny. I know exactly what you mean.

Austin: Yeah, make sure Caffeinate is running, right?

Rahul: So we’ve implemented agents at pretty much every part of our business, but especially in the engineering lifecycle. So if you take the process of building and shipping software, everything from coming up with ideas, figuring out where the bugs are, getting notified when there’s problems in our logs and our systems, to writing the code, to reviewing it. And sometimes after they’re deployed, looking for how they’re doing in production and seeing if they’re doing the thing you want. We’ve tried to build systems along this whole stack. We’ve also thought about it from the lens of security, trying to find bugs and other issues.

Boris: Okay, so now you’re at the point where you’re using the model everywhere throughout the whole lifecycle. How did you get there? What was the first place where you started using Claude Code? And then how did agents expand out of that?

Rahul: We slowly realized, clearly this thing’s going to continue to improve and maybe we shouldn’t build for 2.7, maybe we should build for whatever is coming next, or the model after that. And over time as we built these harnesses, we’ve learned to step back and just wait it out. Because a lot of time we end up removing this scaffolding over and over again, because the model has just outgrown the harness. At any given point, when there’s a shortcoming with the harness or the model, we’ve tried and we’re not perfect, we also need to make the product work today because otherwise we won’t have a business, but we’ve tried our best to go the other direction and give the model more tools, more context, more agency with the goal of almost being able to treat our agents like a coworker. So, hey, can you go figure this out? There seems to be some sort of exception that’s popping up. Or maybe this customer is complaining of a certain issue. And we want the models to be able to access the right systems, the right level of access, and produce the right amount of right code. And so just wanting that simple goal allows us to figure out what we need to do to give the model enough access to do these things.

Austin: I think it’s a velocity bet in a lot of ways. Right? Because you’re basically saying, I think the stuff we would put in place to make this work now really well is going to become technical debt really quickly. And that’s going to slow us down. If we aim a little further in the future or sometimes a lot further in the future, we’ll actually make it further with the resources we have.

Boris: I have so many questions. But maybe one direction we can take is, how do you make sure they have the right guardrails? They can access this data, but not this data, or how do you make sure the cost is under control? How do you make sure the code quality is good? And how have you guys thought about this as you scale up the systems?

Rahul: We’ve also, at various levels on the stack, tried to implement safeguards. We also studied the trace a lot. One of the things that I think we’ve tried to focus more on is studying individual traces and less on aggregate level benchmarks. Benchmarks do give us a lot of information cross model, but a lot of the time there’s usually a correct trace. It’s like, what is the command the model should have run in this scenario, and why did it not get there? Is this a context issue? Maybe it does not have access to the right tool? And just following these simple traces for workflows that should work allows us to get there in the right way. We’ve implemented a lot of layers of defense, and we’ll continue to do that. How many layers we have also allows us to move faster and give it more agency and more access. And so again, at every part of the stack, we’ve done everything we can to give the model what it needs, but nothing more.

Boris: So essentially, you go to BigQuery or Datadog or whatever. And you give it a read-only service key. This is essentially how you think about it?

Rahul: That’s right. Yeah, exactly. I just want to be able to talk to my agent like I talk to my coworker. And so we’re almost focusing on the default experience, the iPhone experience. Where you open it up, there’s a text box. You just say what you need to get done, not how to do it. The prompts must be declarative. We don’t want people to instruct the agent to do it in a certain way. We just want people to say, implement this feature, or fix this bug, or help this person out. And over time, especially when you focus on the correct trace. So what must the agent do? It must first query the source and then it must query these other sources and read the code in these repos. Just by focusing on what the correct trace in your head is, you can then shape the agent trace purely through prompts and tools and skills to get there. And thankfully we’re also on this exponential increase in model capabilities. So maybe if it’s not working right now, you just got to trust that it will get there. With that belief alone, just ship it and wait.

Austin: And the one thing I’ll add is good old fashioned hard controls on top of that, like you said, principle of least privilege stuff. The basics of not even giving it the opportunity to do certain things.

Boris: And how do you think about enforcing it? Is it the security team’s job to do this, or are you federating out the design of these sorts of systems? How do you think about that?

Rahul: The really exciting part about this is the infrastructure has been built by the security team, and the security team is very closely related to this. So they helped us set up the network access policies. They helped us get the keys. And they’re also regular users of these agents.

Boris: How do you think about cost controls? How do you think about code quality? What else do you think about as you scale it?

Rahul: We’re continuing to look for cases where, again, we can guarantee we know for sure the worst thing that could happen if, for example, this code has a bug or something like that, the effects are extremely constrained and we do have an upside and we’re finding more problems like that. And we’re trying to use this hammer for that. We’re also expecting a massive increase in the amount of productivity, especially with the next few models coming. And so we’re readying our verification loops, especially with CI and CD.

Austin: I think also changing what our reviewers look for over time because as the models get smarter, they stop making certain classes of mistakes. And so it’s not worth spending your reviewer tokens on that anymore, right?

Rahul: Yeah. We’ve invested in our own code review bot as well, which is also built on Inspect, our background agents API. We pull from some memories of things that we especially want to look for. We have certain teams that write their own skill files that look for certain things so that they can codify the knowledge that they have built up over the years into these files that allow people to move a little bit faster.

Boris: It sounds like it’s not just Austin and Rahul going in and breaking down every bottleneck. Although I’m sure you’re doing a lot of this, how do you create a culture where engineers feel empowered and have the visibility and the tools, whatever you need, to find the bottleneck and to break it down?

Austin: It’s just Ramp, right? Yeah.

Rahul: I think a lot of it is the culture that the company has built: a culture of experimentation, a culture of building something that maybe didn’t pan out, and that’s okay. We’ve tried something. You move quickly. I think one of the things that has been helpful is, because we’ve had free access to all the tools, to all our engineers, we don’t really like to impose a certain token budget or a tool budget, or tell people that they should use this thing or that thing. And in general, it becomes a lot easier to speak the same language.

Boris: It sounds like you guys just built a huge number of these background agents, various APIs and systems internally. So you mentioned Project Glass, you mentioned Inspect, walk me through these. What are these tools? How do you use them? How are they built?

Austin: Yeah. So Glass is the home base for our non-technical folks. It’s where they interact with the coding agent on a daily basis. And it’s been our belief since the beginning that everybody should have access to this power. And this velocity increases. But you got to meet people where they are. They don’t want to be looking at code. All the technical detail is not going to help them go faster. And some things need to be set up ahead of time.

Rahul: Yeah. Inspect, at this point, is basically a digital coworker. We’ve tried to give Inspect all the tools that a Ramp builder, so a product engineer or design person, would have. So this includes access to GitHub, and Linear, and Slack, and Datadog, and Sentry, and various other tools. And at this point you can ask Inspect to solve a support ticket, or fix a GitHub issue, or look at a Sentry error, or Linear ticket or Zendesk ticket, whatever it may be. It runs on Modal in the background.

Austin: You access it via web. Yeah. And a lot of people kick off stuff from Slack. So if you’re in a conversation with someone about something and you @Inspect, can you go handle this or can you put up a PR to fix this or investigate this? And that actually ended up being the main way that adoption was spread, because you would hop into someone else’s thread and @Inspect. Can you help them with this? And they’d see it and go, oh, you can just do that? Great.

Rahul: Yeah. And every PR now comes with its own VM and it’s running for a little while so people can take over sessions, collaborate, it’s all link based. It’s all multiplayer. It just works out of the box. And again we’ve tried to focus on the correct trace, like, what should this agent have done? And try to shape it that way, so that it can do a lot. At any given point, sometimes people feel the urge to move back to local dev. We haven’t fully finished this project, but we’ve tried to give Inspect that additional tool, that additional repo or dependency that allows people to stay a little bit further in the background.

How Anthropic teams use Claude Code

From debugging production issues to navigating unfamiliar codebases to building custom automation—here's how teams across Anthropic use Claude Code.

Read more
“We don’t really like to impose a certain token budget or a tool budget, or tell people that they should use this thing or that thing.”
Rahul Sengottuvelu Chief Technology Officer, Ramp

Austin: I also do want to mention On-call Assistant, which has always run on Claude Code. And that’s another instance of just taking what works really well locally, proving it out locally, building up the skills and MCPs and prompts that make, essentially, an AI SRE run really well on incidents to root cause them and put up PRs of fixes and then just packaging that and having it run in a container with safeguards and guardrails. So On-call Assistant runs on every incident that gets assigned to our engineers. So that includes customer support tickets that require an engineer, but also includes system-level incidents. We’re working on it. And then it comes back in with a really solid root cause analysis in the Slack channel that we have for every incident. And then the incident responders interact with it. And we’ve had that running since late February or March. The stuff you can build on the primitives on this sort of Unix philosophy, Claude Code executable, it’s just wild.

Boris: Yeah. We have a bunch of really similar tools internally. And now Claude Tag, which sounds pretty similar to Inspect in a lot of ways. It’s also multiplayer. It’s also proactive. It’s in Slack. It’s taken over a lot of these special purpose bots. I wonder if you guys are seeing the same thing?

Rahul: Yeah, we’re seeing something similar. So more Inspect sessions are coming from automations than humans at this point. So every time, there is some sort of trigger. Sometimes they’re scheduled at a certain time of the day, sometimes they’re from other external systems. Then a session kicks off and sometimes notifies people in channels or by DM.

Boris: And I guess for this one also organizationally, culturally, how do you do it? Is it like each of these automations is built by different teams that’s closest to it? Or do you have like a central dev infra or like AI team that is responsible for all of these?

Rahul: It’s been, surprisingly, very decentralized, and we’re very happy about that. There are teams that maintain certain abstractions, the Inspect team, as you mentioned, the Inspect abstraction, which is a bedrock for a lot of these automations. But there’s also competing harnesses. And if you let everybody build what they would like to build, we’re okay with that. And we want that, we want more of it. All we can do is build a great product, so other teams are incentivized to build on top of us. But we’ve tried to keep the culture of not preventing anybody from doing what they want.

Austin: It’s also a mix of desire paths, of people expressing the want for the same sort of thing, or building the same thing separately, and then the platform team going, okay, let’s make a solid thing for this. And vision from the platform team of we’re going to need this when the model gets smarter.

Rahul: So taking a step back, one of the things that we’ve tried to do is not impose limits on how many tokens or dollars each individual spends. We want them to be able to access any level of intelligence without limits. So because of that, we’ve tried to do everything else in our power to make sure that people can step up and get that intelligence where they want. So that includes things like defaults. It’s using batch and flex APIs. It’s using cheaper models for automations when they’re not human controlled. So we always expect to stay on the latest frontier. And so we don’t want features or people to overfit on a certain model’s behavior.

Austin: And then there’s a good amount of just talking to people too. I think you and I have both done this where we see someone suddenly become a top spender in a certain month, way above what they normally do. And we reach out to them and say, hey, what are you working on? It looks like you’re spending a lot. I’m curious. And if it’s something that you’re not planning on platformizing, but is platformizable, let’s work together, let’s do that, let’s expand the impact. And if it’s a mistake then I’ll help you with that. And then we can work on getting the costs down later if it’s something you do want to platformize.

Boris: So essentially it’s this culture of experimentation and innovation. It’s letting you just totally automate big swaths of work that used to be manual before. So obviously it works. And so then your job is to support people and optimize the use case after it takes off.

Rahul: Yeah. And so the other way to look at it almost is, if you are in the positive ROI section where you know that every dollar you spend on tokens, you’re actually making more than $1, you actually don’t want to be minimizing costs. We also expect the level of intelligence that Fable has, the cost of that to decrease over time as it has for the last few years. It’s not anything new. And we’d rather have everybody at Ramp be familiar and really good at pushing the frontier and pushing with intelligence, making it sweat on hard problems sooner than later.

Boris: What is your advice to your peers, to other CTOs that are trying to figure out, what do you do? How do you adopt agents? How do you make your way through this thing that’s happening in the industry?

Rahul: We’ve made a lot of progress in the models today. We have great tools at our disposal. But I think the thing that people don’t pay as much attention to is also the rate of change and how much things are changing over the last few years. And if you pay more attention to that as opposed to the current snapshot, then you begin to see the pattern of rising intelligence and agency, the ability for models to do more things. And I think we’ve tried to build for what comes 3 to 6 months down the line, because sometimes when you’re playing catch up and you’re building for what’s available today, it might already be too late by the time you ship. And so, paying attention to the scaling itself has been very helpful for us.

Boris: All right. So with that, Austin, Rahul, thank you guys so much for taking the time and for hosting us in this beautiful space. Thank you.

Claude Enterprise
Claude Enterprise

Put Claude to work across your organization. Help everyone think deeper, do more, and build securely.

Read more