Case study | Claude Platform

Replit democratizes software development with Claude on Google Cloud

Industry:
Software
Company size:
Small
Product:
Claude Platform
Partner:
Google
Location:
North America

50 million+ users

building software in natural language

6+ hours

continuous autonomous development without human intervention

Replit, an agentic software creation platform, uses Claude on Google Cloud’s Agent Platform to help anyone build and deploy software applications without coding experience. Its AI agent, powered by Claude, has grown that audience to more than 50 million people.

With Claude, Replit:

  • Reached 50 million+ users building applications without coding skills
  • Built Agent 4, an AI agent focused on design, creative flow, and reducing context switching
  • Grew annual recurring revenue from $1M to $240M as the AI-native platform scaled
  • Powered visual testing that runs 3x faster and 10x more cost-effectively than computer-use approaches
  • Launched new agent versions the same day as new Anthropic model releases
  • Created a meta-agent that builds other AI agents and automations from natural-language descriptions

The challenge

The complexity beyond the code

AI made writing code faster for developers. The rest of software development stayed roughly where it was. Setting up environments, configuring deployments, debugging across files, managing infrastructure: for someone with no engineering background, every one of those steps still sat behind a wall. The gap between “I have an idea” and “I have a working application” stayed wide.

The pattern Replit’s leadership kept seeing was that people with business ideas didn’t see themselves as software developers, and didn’t try to learn. “I’m approached by people who didn’t even feel the permission to create software in their life,” said Michele Catasta, President and Head of AI at Replit. “They always had an amazing business idea. Now they’re doing that 0 to 1, complete in Replit. This is changing people’s lives.”

Closing the gap meant building an AI agent that could own an entire development cycle: designing schemas, writing frontend and backend code, testing the result, and fixing its own bugs while a non-technical user described what they wanted in plain English. That required a model with the reasoning depth to hold a complex project in working memory for hours at a time.

‍

Problem Solvers landing page

The most driven founders are problem solvers. Watch their unscripted conversations with the Anthropic engineers.

Read more

The solution

High-IQ reasoning and same-day launches

Replit landed on Claude as the underlying model for its agent in 2024 and has stayed with it across multiple generations of Anthropic models. Agent 4 runs on Google Cloud’s Agent Platform, with Sonnet 4.6 handling sustained development work and Opus 4.7 for sophisticated architectural decisions and complex multi-file refactoring.

“We need a high IQ level in our agent,” Catasta said. “Models are like the car engine, and we’re building the entire car around it ourselves. To remove the barrier of entry to coding, the power of the model is what makes the difference. We made the choice back when Sonnet 3.5 came out, and since then Anthropic has had the best coding models on the market.”

With Claude as the engine, Agent 4 manages the full development lifecycle. The agent breaks requirements into tasks, designs database schemas and APIs, implements features across the frontend and backend, integrates third-party services, and tests the result. Sessions run for 6+ hours without human input, a 10x improvement over previous agent capabilities. Application development that used to take days now completes in under an hour.

Claude’s vision capabilities power Agent 4’s self-testing system. Rather than relying on unit tests alone, the agent watches the application run in a browser, clicks through interfaces, validates form submissions, tests API endpoints, and identifies the root cause of any bugs it finds before fixing them. The approach runs 3x faster and 10x more cost-effectively than computer-use models on the same workflow.

Behind every Agent 4 session is the broader Agent Platform stack: instant deployment to Cloud Run, Cloud SQL databases provisioned automatically, BigQuery integration for analytics, and global delivery through Google’s CDN. The platform’s security infrastructure lets Agent 4 handle sensitive codebases and credentials for enterprise customers.

The pace of new Anthropic models has shaped Replit’s product cadence. Each new release becomes the foundation for a new version of the agent, often shipped the same day.

“It feels like receiving a shiny toy at Christmas,” Catasta said of early research previews. “The discovery process of finding out what it’s capable of is the most exciting window of time we have before grinding to launch the next version of the agent. The moment Anthropic launched the new model, we launched our new agent the same day. There was an incredible marketing pop.”

For Catasta, what was driving the pop stood out from anything Replit had launched before. “Users experience something that I’ve never seen before in our product,” he said.

“The moment Anthropic launched the new model, we launched our new agent the same day.”
Michele CatastaPresident and Head of AI, Replit

The outcome

Software creation at the scale of 50 million users

Replit’s natural-language platform now serves more than 40 million users, a population the previous generation of coding tools never reached. Annual recurring revenue has grown from $240M as the AI-native platform has scaled. “We remove all the complexity that makes the job of a software engineer really hard,” Catasta said. “That barrier has been completely crushed by Replit.”

The user base reaches well beyond traditional developer profiles. Marketing teams build custom analytics dashboards. Sales operations teams create CRM integrations. Some users go further and use Agent 4 to build other agents, describing a workflow in plain English and watching it produce a Slack bot that queries GitHub or a daily digest pulling tasks from Linear.

Teams from Zillow to Duolingo deploy Agent 4 to ship internal tools. “What previously required weeks of developer time now happens in a single afternoon,” said Amjad Masad, CEO and co-founder of Replit. “AllFly rebuilt their entire application in days.”

The reach is global. One developer in India built their first applications entirely from a phone using Agent 4, earned enough to buy a laptop, and now builds enterprise systems on the platform. Another power user generated more than 36,000 lines of production-ready code in a single Agent 4 session, building a business operating system that integrated eight admin systems with eight client portal systems over roughly 400 minutes of autonomous runtime.

For many of these users, opening Replit is the first time they’ve built software. “They see the magic for the first time,” Catasta said. “They don’t even feel that they’re writing code anymore. They’re just creating an idea they have in their mind and turning it into an application, or a website.”

For Catasta, the work is personal. “When I was 16, I was focusing on becoming a good open-source developer,” he said. “I love the fact that I’m still working on something I was passionate about as a teenager, and I think this is going to be my life’s mission.”

“What previously required weeks of developer time now happens in a single afternoon.”
Amjad MasadCEO and co-founder, Replit

Enterprise

Security, compliance and admin controls for your whole team.

US$20 + tax

Per seat / month, billed annually.
Usage is billed as you go at API rates, based on what your team uses. Annual commitment required. Minimum 20 seats.

Need help with your rollout? Contact sales

Usage limits (opens in new tab) apply. Prices shown don’t include applicable tax. Price and plans are subject to change at Anthropic's discretion.