Case study | Claude Platform

Reversia translates e-commerce stores across 110+ languages with Claude

Industry:
Ecommerce
Company size:
Startup
Product:
Claude Platform
Location:
EMEA

99% translation accuracy

validated by native-speaking translation professionals

2–3 weeks to minutes

to launch a new language on a merchant’s store

Reversia is a Paris-based e-commerce translation platform that integrates natively with Shopify app. It translates every piece of a merchant’s store: product descriptions, collections, blog posts, navigation, SEO metadata, and the structured data fields that power modern Shopify storefronts. More than 100 brands use Reversia across 110+ supported languages.

With Claude, Reversia:

  • Achieved 99% translation accuracy, validated by independent native-speaking translators across multiple language pairs
  • Estimated 70–80% lower cost than traditional per-word pricing, enabled by Claude-powered flat subscription model
  • Reduced new language launches from 2 to 3 weeks to minutes
  • Translates content updates within 1 to 3 minutes of a change, with no manual intervention
  • Supports 110+ languages, including regional variants, with no per-language surcharge

The challenge

Machine translation wasn’t built for brand copy

For brands running Shopify stores in multiple countries, localization has been a persistent bottleneck. When Reversia’s co-founder Anatole Rozan looked at what was available, the options weren’t close to what merchants needed.

“The existing translation apps on Shopify had massive gaps,” Rozan said. “The translations themselves were literal and low quality, and most apps capped the number of languages you could add.” Key content types like metafields and metaobjects often went untranslated entirely, and internal linking for SEO was broken or ignored. Merchants knew international expansion was a growth lever, but the tools weren’t keeping up.

Reversia’s first version used a conventional machine translation engine, and the same problems applied: the output was overly literal, and the engine produced significant errors when processing HTML content. Launching a new language still took two to three weeks of manual work, coordinating translations, verifying internal links, and checking that nothing was missed.

Choosing the right Claude model
Choosing the right Claude model

Learn when to use Haiku, Sonnet, or Opus to get better results and stay inside your rate limit. A practical guide to picking the right Claude model.

The solution

Selecting Claude for contextual understanding

When the team decided to rebuild the translation layer on an LLM, they ran a structured benchmark across multiple providers. They tested each model side-by-side on real merchant content across multiple language pairs. The criteria included translation quality, contextual understanding, tone consistency, and the ability to handle glossary rules and HTML structure. Claude scored highest on all four quality metrics.

“It’s overall more expensive than some alternatives, but we haven’t found anything better to this day,” Rozan said. “For a product where translation quality is the entire value proposition, that’s what matters.”

Reversia now runs Claude Sonnet 4.6 as its primary translation model, with Claude Haiku 4.5 running a secondary quality-check pass on all translated content to flag inconsistencies before publication. The team plans to upgrade to Opus 4.7.

How Reversia translates stores with Claude

The core of Reversia’s product is a glossary system that injects merchant-defined rules directly into Claude’s prompt context at translation time. Rather than simple find-and-replace word matching, merchants can force specific term translations (always render “vestiaire” as “wardrobe” in English), exclude brand and product names from translation so they stay unchanged across every language, and add free-form natural language instructions such as “Adapt shoe size conventions for the German market” or “Translate in a modern, accessible tone for urban 20–40 year-olds.” This is where Claude’s reasoning matters. A conventional translation engine can swap words, but Reversia needed a model that could apply brand-specific rules around tone, audience, and terminology without breaking the output.

Claude also translates content types that often go unaddressed in localization: metafields and metaobjects, SEO title tags, meta descriptions, hreflang attributes, canonical URLs, and internal cross-language linking. Every URL is preserved so shoppers experience identical navigation in any language.

Reversia monitors each merchant’s store in real time. When content is created or updated, the platform detects the change and triggers a new Claude translation within 1 to 3 minutes. The pipeline runs on Google’s Cloud Run with Cloud Tasks managing job priority, and the app is fully native to Shopify, so merchants manage everything from within their existing admin.

“The goal is that after six months on Reversia, the AI translates as if it were an internal team member who knows your brand inside out,” Rozan said. “Claude’s ability to reason about context, not just words, is what makes that possible.”

Introducing Claude Sonnet 4.6
Introducing Claude Sonnet 4.6

Hybrid reasoning model with superior intelligence for agents, featuring a 1M context window

“Claude’s ability to reason about context, not just words, is what makes it possible.”
Anatole Rozan Co-founder, Reversia

The outcome

Native-quality translation in minutes

What used to take two to three weeks per language now takes minutes. A merchant activates a new language, and the entire store is translated automatically: products, collections, metafields, URLs, SEO metadata, internal linking. No manual verification of links or content completeness is required.

Reversia validates the output by having native-speaking translation professionals audit batches of merchant content across multiple language pairs. Across those audits, accuracy has consistently landed at 99%. Reversia charges a flat monthly subscription rather than per-word rates. The company estimates this runs 70–80% less than traditional translation pricing for a typical store.

What’s next

Reversia’s roadmap deepens its use of Claude on two fronts. Automatic quality scoring will have Claude evaluate its own translations before publication and flag segments that fall below a confidence threshold so merchants only review what needs attention. And persistent brand memory will soon let the system learn each merchant’s preferences over time, making translations progressively more on-brand without additional glossary configuration.

“Our customers tell us the translations feel like they were written by a native speaker who actually knows their brand,” Rozan said. “That’s what we were after. Claude makes that possible at scale.”

“The AI translates as if it were an internal team member who knows your brand inside out.”
Anatole Rozan Co-founder, Reversia