Case study | Claude Platform

RileyBot creates safe AI learning experiences for students with Claude

Industry:
Education
Company size:
Small
Product:
Claude Platform
Location:
Europe

Safe AI learning

increases self-efficacy and confidence

Complete transparency

for teachers and parents

RileyBot uses Claude to power an AI learning assistant that helps K-12 students learn more effectively while giving teachers and parents complete transparency into children’ s AI interactions.

With Claude, RileyBot:

  • Increases student self-efficacy and confidence in learning
  • Reduces classroom disruption by helping students get unstuck quickly
  • Provides age-appropriate responses based on student learning needs
  • Enables complete transparency of AI interactions for teachers and parents
  • Maintains strict safety standards for K-12 students

Making AI safe and beneficial for education

As AI adoption accelerates, schools must help students use AI safely and productively. If they don’t, students will likely use AI tools on their smartphones without any school oversight. It’s also often challenging for schools to find technology solutions specifically built for education, rather than retrofitted corporate tools.

“Most educational tools aren’t built for education. They’re just an afterthought - companies build their main product first, then create a school version,” said Adam Webster, architect of RileyBot and Director of Digital Transformation at Caterham School in the UK.

Webster saw an opportunity to lead AI adoption in schools, unlike previous technology waves. “With social media, the horse was out of the gates by the time schools got to it, and there still isn’t a safe version for students,” said Webster. “But with AI, we have an opportunity to be first and create a safe version. Students will use AI tools anyway, and now they’ll have RileyBot as a resource for responsible AI use.”

Sphinx AI, Caterham School’s subsidiary EdTech company, built an AI platform specifically designed for K-12 environments that adapts to students’ ages and learning needs while maintaining strict safety standards and giving teachers and parents complete visibility into AI interactions, drawing on his experience as an educator and digital safety expert.

Choosing Claude for safety and age-appropriate interactions

When RileyBot launched, they started by using one of OpenAI’s GPT models, but soon discovered insufficient safety measures for younger students. They subsequently found a compliant solution in Claude, which stood out for its robust safety focus and Anthropic’s willingness to engage on educational use cases.

“Anthropic immediately had its trust and safety team evaluate and approve our use case, and they provided clear guidelines for working with students under 13. That opened up a whole new generation of learners,” said Webster.

The ethical alignment between Anthropic and RileyBot was crucial for the partnership. “As soon as I spoke to someone at Anthropic, I felt our missions were aligned,” said Webster. “There’s a sense of ‘we want to be careful and do good.’ That is super important when you’re talking about education and children.”

How RileyBot uses Claude to transform learning

RileyBot integrates with school management systems to understand each student’s age, classes, teachers, and learning needs. This allows Claude to:

  • Provide age-appropriate responses and accommodate learning needs
  • Offer helpful instructions to guide students to the answer, rather than just give them the answer
  • Give feedback on student work through photo uploads
  • Enable voice conversations for natural interaction
  • Flag inappropriate content for teacher review
  • Give parents visibility into their children’s AI interactions

Improving outcomes for teachers and students

RileyBot’s Claude-powered platform has transformed classroom dynamics by removing common learning barriers: fear of asking questions, waiting for teacher assistance, and the need for personalized support. The result is more confident students and more effective educators.

Fear of judgment often prevents students from seeking help when they don’t understand something. Webster said, “Kids are brave when it comes to school. They’ll put their hand up and ask a question. But if you get an answer and you still don’t understand, it can feel incredibly daunting to put your hand up again. With RileyBot, you can ask again without judgment. Eventually you understand, and that’s huge for kids.”

RileyBot also solves the problem of students waiting for teacher assistance. Webster said, “In a normal classroom, if a teacher is helping one student, three others might be stuck waiting. Now the teacher says ‘I’m going to speak to this student, you three get started with RileyBot and I’ll come back.’ The teacher returns and they say ‘we’re okay; we sorted it ourselves.’ Even though RileyBot helped them, they feel amazing because they were in control of solving the problem.”

The platform excels in providing personalized support. For example, one student with dyscalculia, a math learning disability, struggled with a concept until RileyBot explained it using building blocks instead of numbers. “This student shared, ‘my teacher’s been trying to explain this to me for a month, but this is the first time I’ve understood it.’” By providing always-on, personalized support, RileyBot creates a more level playing field for all students, regardless of their language, learning needs, or access to academic support at home.

Building the future of AI in education

RileyBot aims to transform how schools adopt AI by creating safe, transparent learning experiences that prepare students for an AI-powered future. Webster said, “These kids will never know life without AI. We have a responsibility to introduce them to AI in a way that teaches good habits and shows what responsible AI use looks like.”

The challenges facing schools extend beyond AI safety. Many schools struggle to find qualified teachers for subjects like physics and computer science, while others face budget constraints limiting individual support. Webster sees AI as part of the solution: “This isn’t about taking jobs—it’s about filling huge gaps in education.”

RileyBot will continue developing tools to help schools stay ahead of AI adoption through their partnership with Anthropic, unlike previous technology waves that caught education off guard. Their goal is to expand access to safe, effective AI learning tools while helping schools navigate the complexity of AI integration. For RileyBot, success means ensuring every student can confidently and responsibly use AI to enhance their learning—skills that will serve them well throughout their academic and professional lives.