Case study | Claude Platform

Rising Academies’ chatbot tutors reach 150,000+ students across Sub-Saharan Africa with Claude

Industry:
EducationBeneficial Deployments
Company size:
Small
Product:
Claude Platform
Location:
Africa

150,000+ students

reached across Sub-Saharan Africa

0.3 standard deviation

effect size accelerating learning outcomes

Working with communities across Sub-Saharan Africa, Rising Academies has developed two mobile-based educational tools using Claude: Rori, a virtual math tutor for students, and Tari, a newly launched support system for teachers. These tools complement existing educational systems by providing additional learning resources through widely-used mobile platforms.

With these tools, Rising Academies has:

  • Already reached over 150,000 students, with a large number of students using Rori across Ghana, Sierra Leone, Nigeria, Kenya and Rwanda.
  • Achieved a 0.3 standard deviation effect size in learning outcomes, equivalent to accelerating a year's worth of learning
  • Provided teachers with 24/7 access to curriculum support and subject matter expertise

Creating accessible education solutions through widely available mobile technology

Rising Academies was founded in Sierra Leone in 2014. The organization aims to improve learning outcomes in the places that need it most using a unique blend of high-tech and low-tech learning solutions. They are already working with 1,000 schools across Africa, supporting more than 300,000 students through their programs. From this experience, they recognized that in most educationally disadvantaged regions, many learners progress through the curriculum without mastering critical skills, creating knowledge gaps that compound over time.

"When students learn in large classes, they often receive minimal individual attention," explains Owen Henkel, Product Manager at Rising Academies. "This creates situations where learners encounter increasingly complex material before mastering fundamentals—like attempting college chemistry without the necessary background knowledge."

In recent years, Rising Academies has developed tools leveraging basic smartphones and WhatsApp, noting that conventional edtech solutions requiring laptops and reliable high-speed internet reach less than 5% of students in their service regions. “This approach meets families where they are, using technology that's already integrated into their daily lives while superpowering it with AI, and what’s best is that it can sustain the test of time,” says Shabnam Aggarwal, Chief Technology Officer at Rising Academies.

How Claude supports personalized learning and teacher development

Rising Academies has built two educational tools that utilize Claude; Rori for students, and Tari for teachers.

Rori is a student-facing math tutor that uses a mix of pre-written lesson plans and dynamically generated conversations to help students learn mathematics. Claude helps students by

  • Intelligent answer interpretation: Claude evaluates open-ended responses, recognizing correct answers despite varied formatting. This approach accommodates diverse ways students express their thoughts and solutions, making the learning experience more effective than traditional multiple choice formats.
  • Smart question handling: When students ask off-topic questions, Claude uses retrieval augmented generation (RAG) to maintain appropriate and educational interactions, redirecting the conversation back to learning objectives.
  • Soft skill development: Claude powers discussions about learning mindset, normalizing mistakes in the learning process, and supporting goal-setting. The system incorporates strict safety guardrails specifically designed to protect young users throughout these interactions.

Tari is a teacher support tool where almost all the interactions are powered by Claude:

  • Proactively initiates conversations with teachers about lesson planning
  • Offers private subject knowledge support without risking teachers' professional standing
  • Maintains conversations across multiple messages, checking in when users don't respond
  • Provides an AI-native experience with 95% of interactions through Claude

Both platforms use WhatsApp to reach users on basic smartphones without requiring downloads or banking access. "WhatsApp is the main communication platform in Sub-Saharan Africa," explains Henkel. "Many phone users can't access app stores without credit cards or formal banking."

“Across many regions where we work, people typically purchase mobile data in small amounts—perhaps one gigabyte for a dollar,” notes Henkel. “Text conversations use significantly less data than video, making this solution more cost-effective and accessible for everyone”.

Improving educational outcomes for students and teachers

Rising’s Claude-supported solutions impact regional education. School-based studies by researchers from the University of Oxford and JPAL show Rori producing a 0.3 standard deviation effect in math learning—accelerating progress beyond a typical school year.

For students, Rori delivers learning tailored to actual ability rather than nominal grade level for students. Henkel says, "There's robust evidence that teaching students at their current level, with practice opportunities and immediate feedback, is highly effective. It's one of the few approaches that consistently works." This approach builds confidence as students progress at their own pace.

Teachers find Tari valuable as a professional development tool. The platform provides confidential support for strengthening content knowledge and preparing lessons, creating a judgment-free space for educators to explore concepts and enhance their teaching effectiveness.

Rising Academies expands access to educational resources through technology already in use. The text-based format ensures affordability for users with pay-as-you-go data plans, where video content would be cost-prohibitive.

Building toward an AI-enhanced educational future

Rising Academies is expanding Rori to more countries while developing open-ended lessons beyond their core curriculum. Henkel says his vision includes group chats where "Rori is one member in a conversation with multiple students."

Future innovations aim to break down barriers. Voice interfaces will eliminate reading constraints. Support for indigenous languages and visual classroom analysis (uploading photos of classroom activity) will bring expert teaching guidance to remote areas. "The teacher could speak in their native language but receive answers in English," explains Henkel, creating more linguistically inclusive educational experiences.

By leveraging the simple smartphones already in people's hands, Rising Academies is proving that transformative education doesn't require expensive infrastructure or cutting-edge devices on the front-end. Their success across Sub-Saharan Africa demonstrates a powerful truth: when innovation meets accessibility, we can build educational bridges that reach every learner, no matter where they are. With each student who masters a new concept through Rori, and each teacher who gains confidence through Tari, Rising Academies is turning this vision of inclusive, quality education from an aspiration into reality.