Case study | Claude Platform

Rocket generates agency-grade websites from a single prompt with Claude

Industry:
Software
Company size:
Small
Product:
Claude Platform
Location:
India

$200 vs. ~$20,000

for a comparable website that would take a traditional agency a month to deliver

1M+ users

Building websites on the platform

Introducing Claude Opus 4.6
Introducing Claude Opus 4.6

We’re upgrading our smartest model. The new Claude Opus 4.6 improves on its predecessor’s coding skills. It plans more carefully, sustains agentic tasks for longer, and features a 1M token context window.

Claude Code

Anthropic's agentic coding tool. Claude Code understands your codebase, edits files, runs commands, and helps you ship faster.

Read more

Rocket.new generates websites and web applications from a single natural language prompt—multi-page sites with working forms, navigation, and design decisions built in, rather than requiring users to iterate their way to a finished product.

The challenge: Delivering beautiful designs without sacrificing depth

From the start, Rocket’s team of 35 engineers focused on depth: generating complete, multi-page website experiences from a single prompt rather than requiring users to refine their way to a finished product.

Early user feedback validated that approach, but pointed to a gap. “The constant feedback was that our solutioning is good, but the designs look outdated,” said Vishal Virani, CEO and co-founder of Rocket. Users wanted both: the comprehensive output Rocket was known for, and a design quality that felt current and intuitive.

The team considered switching to a different model for design generation, but found that doing so meant losing the code quality and comprehensiveness they had spent months optimizing with Claude. Rocket had built its platform on Claude Sonnet 4 from the beginning, and rather than accept that tradeoff, the engineers committed to achieving both depth and design quality by investing deeper in Claude’s capabilities.

Hundreds of experiments to unlock design on Sonnet 4.5

Rocket’s conviction came from what the team had already seen in Claude’s output. “The code quality is up to the mark, very low hallucination—we didn’t want to compromise on our solutioning depth by switching to another model,” Virani said. Instead, the engineering team ran hundreds of experiments, adjusting system prompts, context layers, and research inputs to get high-quality visual output from Sonnet 4.5. Within weeks, Rocket was generating creative, animated, and media-rich website designs with zero iterations required.

How Rocket routes prompts across Claude’s model family

Rocket’s implementation of Claude goes beyond a single API call. The platform uses a seven-layer decision-making architecture that processes every user prompt through a series of steps before generating any code.

The process started on Claude’s chat interface. “I ran the same basic prompt across models to see what the output looked like,” Virani said. “I started to understand which model to use for which kind of query, when to use deep thinking mode, and when to turn it off.” From there, the team moved to the API and built an internal evaluation tool where engineers run permutation combinations of model settings, score results side by side, and vet code quality.

Today, when a user enters a prompt—even a single sentence—Rocket’s system makes decisions at each layer: which model to use, whether to enable extended thinking, what design context to feed, what content decisions to make, and how to structure the final code generation. The platform strategically routes tasks across Claude’s model family:

  • Opus 4.6 handles deep research and strategic decisions about site architecture and user flows
  • Sonnet 4.5 powers code generation, producing clean, production-ready HTML, CSS, and JavaScript
  • Haiku 4.5 is used for speed- and cost-optimized tasks where lighter processing is sufficient.

This hybrid approach lets Rocket optimize for both quality and cost. “Instead of giving a choice of model to the user and increasing the cost, we decided to use a combination of multiple models for different purposes to optimize cost and speed,” Virani said.

“Not every model is good at everything,” added co-founder and COO Deepak Dhanak. “After thousands of experiments, we decided to be a deterministic platform and have an opinion about which model to use and when.”

From engineering bet to measurable results

The engineering investment paid off in concrete terms. A comparable website project that might cost around $20,000 through a traditional agency and take a month to deliver can be generated on Rocket in roughly 15 minutes for about $200. Users who had spent 10 or more hours iterating with other AI tools to get a passable result found they could get there in a single prompt. More than a million users have now built on the platform.

The shift in design quality is visible in what the system produces. A single-sentence prompt requesting a landing page for an indie electronic artist returns a complete site with animations, embedded audio tracks, and a visual language that matches the genre, requiring very few follow-up prompts. For more complex requests, the platform generates multi-page websites with booking flows, forms, and navigation, making design decisions about fonts, color schemes, and layout based on the context it infers from the prompt. “Even if a user puts in a one-liner, we’re able to generate an intuitive result,” Virani said.

The response to the design improvements has shaped Rocket’s roadmap. Users who saw what the system could create from scratch started asking whether it could also revamp their existing websites. The team is now building a feature where users input a URL and specify constraints—like keeping the SEO intact but redesigning the visuals, or preserving the copy but updating the layout—and the system rebuilds the site accordingly.

Virani’s team is also experimenting with Anthropic’s Agent SDK for future capabilities, though those plans are still in early stages.

“We are using almost everything in the Anthropic system,” Virani said. “We don’t want our users to have the cognitive load of putting more and more prompts to get the result. We want them to feel the magic.”

‍

“We are using almost everything in the Anthropic system.”
Vishal Virani CEO and Co-founder, Rocket