Case study | Claude

How Rocket Money built its personal finance agent with Claude

Try Claude
Contact sales
Industry:
Software
Company size:
Large
Partner:
AWS
Location:
North America
11x increase in code commits
from 11 in December to 128 in July, as the team built its financial agent Rowan
Near-zero hallucinations across Rowan's beta,
with apparent errors tracing to data, not the model

Rocket Money is a personal finance app used by millions of people to track spending, cancel subscriptions, negotiate bills, and automate savings. Its newest innovation, Rowan, is a financial agent built on Claude that users reach by text message: ask a question in plain language, and Rowan does the work.

With Claude, Rocket Money:

  • Ran Rowan's beta with near zero hallucinations, the apparent errors tracing to source data rather than the model
  • Grew monthly code commits 11x, from 11 in December to 128 in July
  • Saw a Rowan product manager climb to 9th of 76 PR authors across the entire repository within three months of her first commit
  • Designed an agent-workflow hybrid that routes each request through a Haiku 4.5 classifier to single-responsibility subagents, with Sonnet 5 running most of them and Opus 5 reserved for financial tasks that need deeper reasoning
  • Automated routine tasks as deterministic code, with an agent that repairs the code when a website changes
  • Made every failure traceable to the exact classifier or call that went wrong, so a single fix covers every user

The challenge

Q&A: Rocket Money on building agents that fix their own code

Anthropic spoke with Rocket Money's engineering team about the architecture behind Rowan and their approach to building agents in consumer AI.

Read more
Q&A: Rocket Money on building agents that fix their own code
Next

Anthropic spoke with Rocket Money's engineering team about the architecture behind Rowan and their approach to building agents in consumer AI.

Next
Q&A: Rocket Money on building agents that fix their own code

Anthropic spoke with Rocket Money's engineering team about the architecture behind Rowan and their approach to building agents in consumer AI.

Putting a money manager in everyone's pocket

The people who manage their money best usually have help: someone watching their accounts, flagging what looks off, and weighing in when a decision comes up. That kind of attention has long been reserved for the wealthy, and everyone else has managed on their own, mostly by opening an app and reading dashboards.

Aaron Dignan, Rocket Money's VP of Product & AI, puts it simply: "The most successful people have a financial expert on their team, who is looking after their accounts and taking action to save them time and money," he said. "What would it mean to put that in everyone's pocket?"

Rocket Money had already built the underlying machinery, with millions of users relying on it to stay on top of their finances. But that value still depended on people doing the work themselves, and a large share of those who want to manage money well don't have the time, aptitude, or interest to sit in an app. "I don't want to make anyone open a dashboard or read a graph," said Chase Adams, VP of AI Engineering. The job was to deliver that value without asking for attention.

The solution

Choosing the right Claude model

Learn when to use Haiku, Sonnet, or Opus to get better results and stay inside your rate limit. A practical guide to picking the right Claude model.

Choosing the right Claude model
Next

Learn when to use Haiku, Sonnet, or Opus to get better results and stay inside your rate limit. A practical guide to picking the right Claude model.

Next
Choosing the right Claude model

Learn when to use Haiku, Sonnet, or Opus to get better results and stay inside your rate limit. A practical guide to picking the right Claude model.

Choosing a model that could be trusted with money

Delivering on that reliably meant choosing the right model, and the two leaders building Rowan had unusual standing to judge. Dignan and Adams arrived at Rocket Money after years building an AI automation platform together, work that meant writing integrations for every major model and developing a feel for how each one behaved. They ran their own internal tests across models for Rowan, and Claude's approach to agentic engineering kept producing the highest quality output and reliability. For Adams, the moment it clicked was Opus 4.5, which could complete complex tasks in a single pass. The pace of improvement, the consistency, and a philosophy that matched their own made it the choice.

The stakes set the stage. "We're in finance," Dignan said. "Our bar for accuracy needs to be 100%." An agent that moves real money has to be right every time, and that shaped how the team built Rowan.

Agents that fix their own code

Most teams building agents reach for one large agent loaded with tools and hope it works out the sequence. Rowan is built the opposite way. A classifier running on Haiku 4.5 reads each incoming request and routes it to a subagent built to do exactly one thing. Most subagents run on Sonnet 5; for a financial task that needs real reasoning, the system reaches for Opus 5; and a final subagent formats every response so Rowan's voice stays consistent. The design keeps each step small on purpose, because shorter context tends to produce more reliable results than one call carrying everything. All of this runs in production on Claude through Amazon Bedrock.

The deeper idea is what Dignan calls "third way engineering." Most people, in his view, are either “all in” on agents or stuck in a fully programmatic approach, and neither is right. To reason about this, he likes to imagine superintelligence arriving tomorrow: rather than canceling subscriptions as a novel agentic problem over and over, ASI would almost certainly write code to automate the task. "Let's behave as if that intelligence is already here," Dignan said, "and build accordingly."

Adams makes that concrete: "A cancellation should be codified into a procedure a computer runs over and over until it breaks, usually because a website changed," he said. "At that point an agent steps in, figures out where it broke, self-heals the process, and turns it back into code so it can run on autopilot again." The pattern crystallized when the team saw Agent Skills, which let them package executable scripts alongside instructions, not just prose.

Because Rowan handles money, the architecture is also built to be auditable. Structured outputs let the team run evals against deterministic results instead of asking a model to grade itself, and classifier fall-throughs catch off-topic requests early so a conversation never drifts away from money. After Rowan takes an action, Claude classifies whether it actually completed, such as whether a cancellation went through, and surfaces why when it hasn't, so a person can decide what happens next. Opus 5 also runs automated analysis over traces of production data. "We can trace the thread back to exactly where it went wrong—a specific classifier or a specific call—and fix it for everyone," Dignan said.

"We're in finance. Our bar for accuracy needs to be 100%."
Aaron Dignan
VP of Product & AI, Rocket Money

Next

Next

The outcome

An agent reliable enough for personal finance

As Rowan came together, the team's monthly code commits climbed from 11 in December 2025 to 128 in July 2026, an 11x increase in seven months. Much of that came from widening who writes code: Rowan's product manager made her first commit on March 24 and, within three months, ranked ninth out of 76 PR authors across the entire Rocket Money repository. The code itself is written with Claude Code, using primarily Opus, with Fable in the mix as well. That velocity lets a group of about 23 people, 10 of them engineers, own and improve many specialized subagents at once, and it has given the team capacity to expand what Rowan can do.

Expanding what Rowan does depends on it staying reliable. Across Rowan's beta, the team has seen near-zero hallucinations. "We haven't had any meaningful hallucination patterns with our beta users so far," Adams said, "and when someone thinks they've found one, it usually turns out to be a data problem under the hood, not the model making something up." That track record matters for an agent trusted to act on people's finances.

Rowan is now beginning a phased private rollout, starting with its first paying users and expanding through the second half of the year, and the discipline, the team says, is staying focused rather than saying yes to everything. "Our hypothesis is that people will eventually hire a handful of specialized agents for the major roles in their life, not one agent for everything," Dignan said. "Specialization is what delivers a high quality experience, so Rowan will continue to think about one thing: money."

"We haven't had any meaningful hallucination patterns, and when someone thinks they've found one, it usually turns out to be a data problem, not the model making something up."
Chase Adams
VP of AI Engineering, Rocket Money