Q&A | Claude

Rocket Money on building agents that fix their own code

Case Study: Rocket Money
Case Study: Rocket Money

Read how Rocket Money built its personal finance agent with Claude.

Read more

Rocket Money is a personal finance app that tracks spending, cancels subscriptions, negotiates bills, and automates savings. Its newest product, Rowan, is a financial assistant built on Claude that users reach by text message. Anthropic spoke with Aaron Dignan, VP of Product & AI, and Chase Adams, VP of AI Engineering, about the architecture behind Rowan and their approach to building agents in consumer AI.

Anthropic: What’s the bet behind Rowan, and how is it different from what already exists in the personal finance space?

Aaron Dignan, Rocket Money: The way I think about it, over time, technology brings to everyone what used to be exclusive to the 1%. Take an Uber or a Waymo, and you're doing what was reserved for a celebrity 20 years ago. Money works the same way. The most successful people have a finance expert looking after things and advising them. What would it mean to put that in everyone's pocket? Because of AI, you don't need to be a celebrity to access that anymore. You just text: ‘How much did I spend on clothes last month, and was that a good idea?’ A much larger number of people want to manage their money well but don't have the time, aptitude, or interest to sit in an app. Rowan can take that on for them.

What does Rowan actually do?

Dignan: Rowan is an assistant running on Claude models that sits on top of the Rocket Money app which already tracks spending, cancels subscriptions, negotiates bills, and automates savings. Users reach Rowan by text message, and an in-app version is coming soon. You ask Rowan questions in plain language, like: How much did I spend on this? Can you negotiate this bill? Can you cancel this subscription? Then Rowan goes and does the work. We're about to roll out free-trial tracking, where Rowan reads your Gmail, notices you started a trial, and texts you the day before it renews so you can decide whether to keep it.

Chase Adams, Rocket Money: I don't want to make anyone open a dashboard or read a graph. Rowan should be the thing that notices a subscription you forgot about, or flags a charge that looks off, and just tells you. The experience we're going for is that you get the value without having to think about it.

"With the least amount of context, Claude tends to get the most things right."
Chase Adams, VP of AI Engineering, Rocket Money

You tested every major model at your last company. Why go all in on Claude?

Dignan: Being co-founders of an AI automation platform meant we had to build integrations for every company’s models, so our hands were in the “dirt” constantly. When you work with every provider in that way, you develop an intuitive sense of how each one behaves. Claude's approach to agentic engineering kept producing higher quality and higher reliability, and it was the most natural to build on. Pair that with the rate of development, the consistency, and a philosophical position that aligned with ours, and it was an easy call. There are plenty of decent models out there, but who can we count on to reliably keep delivering progress?

How do you make product bets in an environment where models are constantly improving?

Dignan: When we plan, we don't design only for today's models. We assume that even without AGI or ASI (artificial superintelligence), the models get 10-20% better over the next couple of years. Then we ask what it looks like to manage money in that world. In two or three years, the idea that people will still pick up their phone and wonder what's happening with their money seems unrealistic.

Most teams build one big agent with a lot of tools. How is Rowan put together differently?

Adams: Rather than a monolithic agent that you throw all the tools at and hope it figures things out, we built an agent-workflow hybrid. A classifier running on Haiku 4.5 reads each request and decides which subagent should handle it. We use Sonnet 5 for most subagents, and for a financial task that needs real reasoning we reach for Opus. On the way out, a single subagent acts as a response formatter so the voice and tone stay tight. Everything is single-responsibility. I would rather have five back-to-back calls with small context than one call with a huge context, because of recency and primacy effects. With the least context, Claude tends to get the most things right.

Dignan: It is much more common right now to use a simple harness, give the orchestrator a bunch of tools, and cross your fingers. But we're in finance. Our accuracy needs to be 100%. We built a blueprint and a harness that is a little unusual to pull that off. When we don't get what we want, we can trace the thread of exactly where it went wrong to a specific classifier or a specific call, and fix it for everyone.

You call your philosophy "third way engineering." What does that mean?

Dignan: Most people are either agent-pilled or programmatically stuck in the past, and neither is right. Picture ASI showing up tomorrow. The world's most incredible intelligence would not cancel a streaming subscription by hand in the browser, then do it again by hand the next time, and again. It would notice the pattern and write code to automate it. So let's behave as if that intelligence is already here, and let the agent do only the job it needs to do—which is fixing the programmatic part when it breaks.

Adams: A cancellation should be codified into a procedure a computer runs over and over until it breaks. Usually it’s because a website changed. At that point an agent steps in, figures out where it broke, self-heals the process, and turns it back into code so it can run on autopilot again. Agent Skills was where this clicked for us. With Skills, it isn't just markdown files anymore, you can put scripts in it. We looked at that and realized we were already doing this, so we turned the idea into a document the whole team follows.

Personal finance is a high-trust domain. How do you keep accuracy high and decide what to automate?

Adams: We rely a lot on structured output, which lets us run evals against deterministic results instead of asking a model to judge itself. We also built distinct classifier fall-throughs that catch off-topic requests early, so a conversation never drifts away from money. We haven't had any meaningful hallucination patterns with our beta users so far. And when someone thinks they've found one, it turns out to be a data problem under the hood, not the model making something up. For the agentic actions, we use Claude to classify whether an agent actually completed the work, like whether a cancellation succeeded. If it didn't, the agent classifies why not. Then it hands off to a human in the loop to decide what happens next.

Why do you part ways with the industry on how to build agents?

‍Adams: I have a counterintuitive belief, which is that by the time agents are good enough to be good enough, they won't need most of what we are doing now. What I see across the industry is that if you can get an agent 70% of the way there, people say, that's great. But if you are building something focused, where people genuinely care about it being right, there is a lot more complexity in keeping it from going off the rails. A generic harness hides that complexity. That is why we built the system the way we did.

"There are plenty of decent models out there, but who can we count on to reliably keep delivering progress?"
Aaron Dignan, VP of Product & AI, Rocket Money

As Rowan starts taking actions out in the world, it will run into other companies' agents. How does that change things?

Dignan: These spaces are very tractable. Once Rowan starts taking action at scale, it opens up different possibilities. If our agent is going to call some company's line 30,000 times a day, at some point, the best move is to agree to handle it at the API layer and do it programmatically on behalf of users. There is a genuinely interesting game theory coming: when the insurance company's bot is answering the phone, and that's an agent, and our agent is the one calling, what is the most elegant way to solve that? I look forward to seeing how we apply pressure to the system and how the system reacts for the benefit of consumers.

Where do you want to take Rowan?

‍Adams: The best use of AI is carving out the small things you carry in your head and shouldn't have to. I don't want to remember that three birthdays land in one month and that my budget should flex for it. We do those things in our heads, we do them badly, and they stress us out. Rowan can take them off your plate.

Dignan: The scope within money alone is almost endless, so the discipline is staying focused rather than saying yes to everything. Our hypothesis is that people will eventually hire a handful of specialized agents for the major roles in their life, not have one agent for everything. Even a billionaire wouldn't hire one person to handle their food, their health, their money, and their business. Specialization is what keeps each one focused and high quality, so we will put real walls around what Rowan is and stay focused.

Rocket Money Q&A | Claude Platform (API) | Claude by Anthropic