Q&A | Claude Platform

How Rogo evaluates frontier models for institutional finance

Industry:
Software
Company size:
Startup
Product:
Claude Platform
Location:
North America

50,000+ queries per day

across research, analysis, and artifact generation

35,000+ financial professionals

at major banks, investment firms, and advisory practices

Financial services
Financial services

Accelerate financial due diligence, modeling, and analysis with enterprise-grade AI built for compliance and security.

Read more

Rogo is an AI platform built specifically for finance. More than 35,000 financial professionals at major banks, investment firms, and advisory practices run over 50,000 queries a day on the platform. We spoke with Strib Walker, Head of Product at Rogo, about what makes financial AI different, how Rogo evaluates models, and where the work is headed.

Anthropic: What do most people get wrong about applying AI to finance?

Strib Walker, Rogo: Finance demands very bespoke tools, and the difference between “looks right” and “is right” is enormous. A lot of what makes something “right” in finance is highly specific to the context. It varies by specialty, firm, industry, team, and even individual senior preferences. General models may understand standard financial line items from a 10-K, but they often miss nuances like which ratios matter most, which peers are appropriate, or how information should be presented. Those details are critical to professionals and can change the interpretation entirely.

Where does Claude fit into what you’re building?

Walker: What we do in plain terms is help institutions operationalize AI inside their firms. Claude Opus 4.7 and Sonnet 4.6 are integrated across the Rogo platform, where they power parts of the core research, analysis, and artifact-generation experience our customers rely on every day. Anthropic models are available through Felix, our agent orchestrator for end-to-end financial workflows. Felix takes on the kinds of multi-step assignments that define the work in finance: building decks, financial models, and documents from start to finish with the structure, formatting, and rigor the work demands. Claude is one of several frontier models Rogo draws on inside Felix.

What specifically drew you to Claude?

Walker: Two things. The first was long-context reasoning over the documents that finance lives in: data rooms, multi-year filing sets, transcript archives, internal research libraries. Reasoning effectively over a fully utilized context window is exactly what diligence and deep research demand.

The second, and the one that most directly tipped the decision, was artifact creation. In our most recent benchmarks, we focused specifically on artifact generation in PowerPoint and Excel, reflecting the primary formats used in real-world financial analysis and reporting. Claude showed strong improvements in PowerPoint generation.

Success for us had three components: measurable improvement on our internal finance benchmarks; production-grade quality on artifact generation as graded by our finance evaluators; and a deployment that met the security, privacy, and compliance bar our customers require, at the speed they expect us to move.

You have former bankers working alongside AI researchers. What does that collaboration actually look like?

Walker: To close that gap between looking right and actually right that I mentioned, we have an entire team of former bankers, investors, and research analysts embedded alongside our AI researchers and engineers. They work together on model evaluation, prompting, artifact pipelines, and workflow design, mapping how the work is actually done on the desk onto what frontier models like Claude can do.

“Claude’s strengths in long-context reasoning and artifact generation are a part of what makes that possible.”
Strib Walker Head of Product, Rogo

How has the work evolved since the early days?

Walker: Early on, the work was proving frontier models could do serious finance work at all. As the underlying models matured, our focus moved up the stack: orchestrating multiple models, building deeper firm-specific intelligence, and turning point capabilities into end-to-end agentic workflows. That trajectory is what led us to Felix, and to the deeper integration of Claude into the platform.

Can you walk us through a specific workflow in Felix?

Walker: A user would typically start with some guidance and raw inputs: financials, documents, a banker brief, or other data room materials. From there, research is conducted within the platform, and financial data is pulled and substantiated directly from the inputs. Supporting materials and backups are built alongside the core narrative. Then Rogo shells out the deck and starts populating it with the appropriate inputs. The output of this work is almost always a deck or a financial model, and we needed a system that could produce structured PowerPoint and Excel output at institutional quality, not a generic approximation of it.

How do you evaluate which model to use for which task?

Walker: We’re a model-agnostic business. We run dedicated testing to evaluate each model’s performance across core financial workflows, and we dynamically route tasks to the systems that perform best for a given job.

Our evaluation framework goes beyond measuring raw financial intelligence. We place a strong emphasis on artifact creation, which is central to how financial work is actually consumed. Our internal testing assesses not only correctness but also the structure, clarity, and usability of generated outputs.

What can your customers do now that wasn’t possible before?

Walker: This is really about enabling workflows that didn’t exist before, not just speeding things up. Users can now create and iterate on full outputs, decks, financial models, much earlier in the process. They can explore multiple directions in parallel without the usual time constraints. That changes how work gets scoped and executed. It opens up a more iterative and exploratory way of working. Users often go from skepticism to excitement once they see something usable emerge, and that shift tends to stick once they validate the results.

If you were advising another financial institution just getting started with AI, what would you tell them?

Walker: A big part of getting started with AI is operationalizing it effectively. Having strong underlying intelligence is important, but making it usable in real workflows takes time and effort. That means building processes, integrations, and validation layers around it.

What’s next for Rogo?

Walker: We’re extending Felix and the broader platform deeper into the work financial institutions actually do: not just material creation, but the full arc of a deal process, from origination through execution. Claude’s strengths in long-context reasoning and artifact generation are a part of what makes that possible, and we expect the workflows we take on to get longer and more complex.

Choosing the right Claude model
Choosing the right Claude model

Learn when to use Haiku, Sonnet, or Opus to get better results and stay inside your rate limit. A practical guide to picking the right Claude model.

“We needed a system that could produce structured PowerPoint and Excel output at institutional quality, not a generic approximation of it.”
Strib Walker Head of Product, Rogo