Case Study

How Runway is directing 60+ media models from one brief with Claude

Industry:
Software
Company size:
Small
Product:
Claude Platform
Location:
North America

+23%

Weekly Runway Agent tasks in the four weeks after Claude Sonnet 5.5 became the default

~12x

Ads per week in Runway’s own marketing with Runway Ads

Runway (opens in new tab) builds foundational AI for how the world creates, with products for creative teams, developers and robotics. More than 70M people and 95% of the Fortune 100 use Runway to make video, images and audio with more than 80 leading generative media models, including Runway’s own, in the Runway app or through its API and MCP. Two of its core products, Runway Agent and Runway Ads, are built on a system that draws on the expertise of Runway’s creative experts to choose the right model and prompt for every shot, with Claude as its reasoning layer.

With Claude, Runway:

  • Takes customers from a brief to a finished creative asset in hours instead of days
  • Combines Claude’s reasoning with its own creative expertise to direct 60+ media models from one conversation in Runway Agent
  • Saw weekly Runway Agent tasks rise about 23% with the same number of people, and costs fall, in the four weeks after making Claude Sonnet 5.5 the default reasoning layer
  • Raised the share of Agent video sessions that become a finished, multi-shot piece by about 20% since July
  • Defaults to Claude Opus 5.5 in Runway Ads to create, publish and measure ads on Meta, Google, TikTok and LinkedIn
  • Grew its own ad output from 77 to about 900 ads a week with Runway Ads, with 2x return on ad spend, 34% higher conversion, 41% lower cost per subscriber and more than $100M in additional annual recurring revenue attributed to its performance marketing

The challenge

Great shots, but no one to direct them

Most of the market still makes video through traditional production. Runway’s customers could already get a strong shot from one media model, but not a finished piece, so a brand, agency or creator making a 30-second spot with AI still worked across five or six tools, with a language model for the script, an image model for keyframes, a video model for each shot, audio models for voice and music and an editor to cut it together. Many of these handoffs were manual and lost context, so characters drifted, aspect ratios broke and voiceovers stopped matching the cut.

Direction was the missing piece. Getting professional results meant knowing which of the always-growing list of media models suited each shot, how to prompt each and how to hold continuity across all of them.

That knowledge lived with a few creative experts, which left a wide gap between what they could make and what everyone else got from the same models. Even skilled teams often made one hero asset and stopped because the budget ran out before they could reach new sizes, languages or markets. “Media models improved so much that the hard part stopped being ‘can the model make this shot’ and became ‘can anyone direct ten models to make one coherent piece,’” says Anthony Maggio, Chief Product Officer at Runway.

The solution

A reasoning layer capable, fast and affordable enough for every step

Directing a video is a long chain of decisions, and a miss at any step breaks the piece, so the reasoning layer for Runway’s agent had to be capable, fast and affordable at once. That’s why Runway chose Claude Sonnet 5.5 as the default. “Claude balances intelligence, speed and cost very strongly,” Maggio says. “That matters a lot when an agent runs dozens of steps for every brief, for every user.”

Claude also has to make sound safety calls. Runway runs its own moderation on every prompt and output, and it reviews the agent’s refusals against its content policy, which covers intellectual property, the likeness of real people and minors. Claude made the right call more often than the alternatives Runway tested. “Claude’s refusals were consistently the calls we’d have made ourselves, and it rarely blocked a legitimate creative brief,” Maggio says. “For creative work, that second part matters just as much as the first.” Because brands make some of their most sensitive assets in Runway, enterprise customers also get the privacy standards they expect, including no training on their data, zero data retention and GDPR compliance.

Claude at work across Runway Agent and Runway Ads

Runway launched Runway Agent in June to make high-quality media available to anyone. Today’s video models are highly capable, but the best results went to teams who knew how to use them, and Runway Agent closes that gap so anyone with an idea for a commercial, a display ad or a music video can turn it into professional-quality work. It pairs Claude’s reasoning with everything Runway has built for making professional-quality video. Claude reads the brief and plans the piece, and Runway’s skills direct the decisions it makes along the way.

Those skills are written by Runway’s in-house Technical Artists from years of working with media models. Each one captures their best practices and quality bar for a specific type of output, so Claude knows what great work looks like and how to get there. Every skill is tested against the artists’ standards before it ships, and when an artist improves one, every session that uses it improves, so expertise that once sat with a few operators now reaches every user.

A brief can be as simple as “a 30-second ad for our running shoes, energetic, for Instagram.” If anything is unclear, Claude asks questions and suggests directions. It then picks the right skill, in this case product hero, to shape the structure, shots and pacing, and shows the user the plan before production starts. The skill tells Claude which of the agent’s 60+ media models, including Runway’s own, and which prompting approaches get the best results for each shot. Claude generates the models, reviews them against the skill’s quality bar and regenerates anything that falls short.

Users give notes the way they would to an editor, such as “make the opening punchier,” and Claude draws on the skill to turn each note into a change, proposing options that fit the format.

Claude Opus 5.5 in Runway Ads

Ads became one of the biggest uses of Runway Agent faster than Runway expected. They wear out quickly, and brands need more new ones to test than most teams can produce. Volume was only half the problem. Performance data lived in ad tools while the creative was made somewhere else, so the insights that would make the next ad better rarely reached the people making it.

So Runway built Runway Ads, the same agent connected to a brand’s Meta, Google, TikTok and LinkedIn accounts, which entered beta in September and became generally available in October. Claude reads the performance data and existing creative to see which hooks, formats and messages are working, then makes new variants grounded in them. Nothing goes live until the brand’s team approves it, and each published ad is measured, so the more ads a brand runs, the better the agent knows what works.

Runway Ads defaults to Claude Opus 5.5 because ad work juggles brand rules, product fidelity, exact sizes, safe zones and a real budget all at once. “Opus stands out in motion work,” Maggio says. “Timing, typography and layout all have to be exact, and Opus gets them right more reliably.” Opus also keeps the product, look and each platform’s specs consistent across every variant instead of drifting after the first few.

Runway is also its own customer. Using Runway Ads for its own marketing, it now produces about 900 ads a week, up from 77, with twice the return on ad spend, 34% higher conversion and 41% lower cost per subscriber, according to Runway. It attributes more than $100M in additional annual recurring revenue directly to its performance marketing.

“Claude balances intelligence, speed and cost very strongly,”
Anthony Maggio Chief Product Officer, Runway

The outcome

More ambitious creative work in hours instead of days

With Runway Agent, work that took customer teams days across tools often comes together in hours, according to Runway. The agent is now where new users land and where most creation on Runway happens. In the four weeks after Claude Sonnet 5.5 became its default, weekly Agent tasks rose about 23% with the same cohort of users. Users were handing the agent more work because they were satisfied with the output. It also became cheaper to run.

The number Runway cares about most is how much of their work people trust the agent with over time. New users try it on a single shot or a quick idea, and the sign that they rely on it for real work is when they come back with bigger, more important projects, such as full ads, multi-shot films and campaign variations. Since July, the share of Agent video sessions that become a finished piece, with multiple shots plus voice, music or an edit, is up about 20%.

Time saved is only part of the change. Because a finished piece costs far less to produce, teams can take on creative work that was out of reach before.

Next, Runway plans to let the agent carry jobs forward on its own, starting with ads that refresh on a schedule. Runway also expects the agent to get better with every advance in media models, including the ones it builds. As models get faster, the agent becomes more of a live collaborator that creates a shot in seconds, so users can try an idea and change direction on the spot. As models hold the same character, product or style across every shot, it can take on bigger work.

“Teams are saying yes to the even more ambitious ideas, the ones that used to die in the planning meeting because nobody had the time or budget to make them.”
Anthony Maggio Chief Product Officer, Runway