Case Study

Re-engineering how a global enterprise builds itself

Results

  • +151%: Effective output per developer year over year
  • 18x faster: API migration (231 days of work in 13 days)
  • 2x: Quarter over quarter productivity gains (estimated 8.1 million hours annualized)
  • 99%: Salesforce employees using Slackbot

Background

Salesforce was early to embrace AI, rebuilding how it develops software with Claude Code, extending Claude to teams beyond engineering, and launching Agentforce to help organizations build, deploy, and govern trusted AI agents. Today more than 60% of Salesforce’s 83,000 employees use Claude, and the company is making Claude Code and Claude Enterprise available to all of its developers and knowledge workers as its preferred AI assistant and productivity tools.

Impact

Salesforce made Claude Code the primary AI agent across engineering for its ability to reason reliably over the company’s enormous codebase. Over the last year, pull requests merged per developer rose 79%, lifting effective output per developer 151%. One product team used a Claude-based rule framework to migrate 33 API endpoints in 13 days, work it had estimated at 231 person-days. Quality rose alongside productivity: incidents fell 5% even as pull request volume climbed. Claude is also the default coding model inside Agentforce Vibes, Salesforce’s own development environment.

Beyond engineering, Claude powers Slackbot, the AI assistant built into Slack. Nearly every Salesforce employee uses it, and it is driving 8.1 million hours of annualized productivity gains, up more than 2x quarter over quarter. Slack was also the launch partner for Claude Tag, which lets teams hand work to @Claude in any channel, and the Slack MCP in Claude Enterprise lets employees pull Slack context into Claude and act on it directly.

In October 2025, Salesforce named Claude a preferred model for Agentforce 360 and the first model fully contained inside its trust boundary. Claude traffic stays within Salesforce-managed virtual private clouds under its existing security controls, which is what lets regulated customers in financial services, healthcare, and life sciences run agents on Claude. In August 2026, the companies deepened the partnership with Claudeforce, bringing Salesforce’s data, workflows, business logic, and governance directly into Claude. This positions Claude as the preferred model for third-party AI experiences built on Headless Toolkit, which exposes the full capabilities of the Salesforce platform so humans and agents can build, act, and deliver experiences on any surface. It launched with Salesforce in Claude, a plugin with 37 prebuilt sales skills that lets sellers and agents reason over the full revenue cycle, automate pipeline updates, and take governed action from within Claude.

Story originally published Oct 26 2026

ā€œBy fusing Claude’s extraordinary reasoning with the trusted data, workflows, and governance every enterprise runs on, we’re delivering a dynamic interface that thinks, reasons, and acts. This is how every business will run.ā€
Marc BenioffChair & CEO, Salesforce