Case study | Claude Code

How Satispay’s engineers write 75% of their code with Claude

Industry:
Financial services
Company size:
Medium
Location:
EMEA

75%+ of code committed each month

is generated with Claude

10x faster core payment service modernization

from a four-week estimate to under four days

Satispay is Italy’s leading independent payment network, with 6 million consumers and more than 450,000 merchants using its app to pay in stores, send money, and manage everyday finances. Behind the product is an engineering organization maintaining a mature Java and Spring estate that processes every payment on the network. Claude Code now runs on every engineering laptop, and Claude Cowork has spread organically across several business units.

With Claude, Satispay:

  • Generates over 75% of code committed to Satispay’s repositories each month
  • Achieved 10x faster modernization of the core transaction service, safely completing a Java 8 to Java 21 and major Spring upgrade in under four days against a four-week estimate
  • Cut data transformation lambdas from three to five days to under an hour
  • Completed an 18-month code update roadmap in 7 months
  • Saw over 90% Claude Code adoption across engineering, with full rollout in 30 days managed by IT support

The challenge

A junior team on a mature payments codebase

When Chief Technology Officer Fabio Rapposelli joined in 2025, the team was weighted toward earlier-career engineers and the codebase had some legacy services that were hard to maintain. With much of the work focused on maintenance and incremental development, early-career engineers spent more time reading than writing and senior review had become the bottleneck.

“A junior engineer facing an unfamiliar service needs help understanding the system, not help finishing a line of code,” Rapposelli said. Earlier experiments with autocomplete-style AI coding tools had stayed in pockets and never addressed that gap.

The default workflow showed the strain. An engineer would pick up a ticket, spend significant time orienting in a service they had never touched, draft a change, and wait for a senior to review it. That review was carrying three jobs at once: teaching, quality gate, and context transfer. Roadmap velocity suffered, and senior time was going to enable others rather than building.

Claude Code

Anthropic's agentic coding tool. Claude Code understands your codebase, edits files, runs commands, and helps you ship faster.

Read more

The solution

Making Claude available from day one

Satispay ran a structured 30-day evaluation in mid-2025 comparing Claude Code against another AI coding tool on real tickets across its Java and Spring services. The rubric covered code generation quality, refactoring, adherence to internal patterns, multi-file context understanding, test generation, and documentation. Claude won on every dimension except IDE integration. “Claude Code’s output, both the code it wrote and the reviews it produced, was considered best across the board,” explained Rapposelli. “Claude’s reviews caught real issues, with real explanations, at a quality our engineers recognized as genuinely useful,” Rapposelli said. “Other tools weren’t playing in the same league.”

Rollout took 30 days from decision to full coverage and was handled by IT support. Claude Code ships to every engineering laptop through Satispay’s managed device fleet, so it is available on an engineer’s first day with nothing to configure. Engineers use it to write new code, modify existing services, navigate unfamiliar parts of the codebase, and run a Claude review pass before human review. They reach for Opus or Sonnet depending on the task, with full access to the 1M-token context window. Spend is managed at the budget level rather than per seat, so no one pauses mid-task to justify reaching for a more capable model.

The cultural work mattered as much as the rollout. Satispay added AI proficiency to its engineering performance framework, and the operating rule is explicit: engineers own what lands in the repository. “The model is an accelerator, not an authority,” Rapposelli said.

Beyond the default tooling, the team builds reusable assets. Standard Java scaffolding for new services and tests starts from an encoded pattern instead of a blank file. Modernization approaches get packaged into subagents so the next team inherits the work. The most concrete example is data transformation: AWS Lambda functions that engineers used to write by hand are now generated from a specification by an internal subagent connected to an MCP server. “Lambdas would routinely take over three days to build,” Rapposelli explained. “Now it takes less than an hour.”

The expansion beyond engineering surprised even Rapposelli. Once Claude skills became visible internally, requests came in at a rate of roughly 20 a day from finance, legal, marketing, and operations, including the CFO asking for access to financial analysis skills he had spotted himself. “People across the company knew they had AI-shaped problems,” Rapposelli said. “When the tool showed up, they didn’t need permission to solve them.”

Claude Code on the web

Delegate coding tasks directly from your browser. Kick off multiple sessions in parallel across repositories, with real-time progress tracking.

Read more
“Claude Code’s output, both the code it wrote and the reviews it produced, was considered best across the board.”
Fabio Rapposelli Chief Technology Officer, Satispay

The outcome

Updating the system behind every payment

The clearest single proof point is the evolution of Satispay’s core transaction service, the system that runs every payment on the network. The team took it from Java 8 to Java 21 and through a major Spring upgrade in under four days, when the original estimate was four weeks. The broader update program tells the same story at a larger scale: goals the team had set for an 18-month horizon were complete in 7, fast enough that an external consulting engagement brought in for the work was no longer needed.

Across the organization, more than 75% of code committed each month is generated with Claude, and adoption sits above 90% of engineers. Senior engineers are spending more of their time on architecture, and early-career engineers are operating with far more independence on a codebase that used to slow them down. The team is now planning to ship roughly 50% more features in the first half of the year..

“We’re moving to a model where the engineer becomes an engineering manager of agents,” said Rapposelli. “Individual engineers are operating above their years because the agents close the gap.”

Looking ahead: From task automation to agentic workflows

Two pilots already running point to what comes next. Issue-to-PR automation has Claude draft pull requests from tickets filed by other teams, with engineers owning the review and the merge. Agentic fraud investigation moves a workflow tied directly to financial loss from human-in-every-step to agent-led, with people kept in the loop on the decisions that warrant it. “Right now we’re focused on automating the task and keeping a human in the loop for critical decisions,” Rapposelli said. “The work ahead is understanding which decisions genuinely need a person, and which ones we’ve simply been used to making ourselves.”

“We’re moving to a model where the engineer becomes an engineering manager of agents. Individual engineers are operating above their years because the agents close the gap.”
Fabio Rapposelli Chief Technology Officer, Satispay