Case study | Claude Platform

Scribd, Inc. boosts content discovery and engagement with Claude

Industry:
Entertainment
Company size:
Medium
Product:
Claude Platform
Location:
North America

70% of content

improved with AI-generated metadata

7% increase

in user sign-ups and subscriptions

Scribd, Inc. uses Claude to generate high-quality metadata for millions of user-uploaded documents, improving content discoverability and driving user engagement across its global platforms.

  • Helped address 70% of user-uploaded content that lacked quality metadata
  • Richer content descriptions significantly increased user signups and subscriptions
  • Scaled to process over 100 million documents

Enhancing a platform of user-generated content

Scribd, Inc., a multinational technology company focused on the written and spoken word, offers a massive collection of user-generated content across two of its products: Scribd and Slideshare. With hundreds of millions of documents and more, these platforms faced a significant challenge: a large portion of the content lacked quality metadata, making it difficult for users to discover relevant material.

“When a creator uploads a document to Scribd or a deck to SlideShare, they’ve already done the work of creating the content,” explains Steve Neola, Senior Director of Product at Scribd. “Attaching metadata like titles, descriptions, or categories is extra work for them.”

The company found that approximately 70% of user-uploaded content had low-quality or missing metadata, primarily descriptions. This gap presented an opportunity to improve the user experience and content discoverability across these two Scribd, Inc. platforms.

Leveraging AI to scale metadata generation

To address this challenge, Scribd, Inc. turned to generative AI, specifically Claude, to automatically create high-quality metadata for their vast user-generated content library. The project began with careful scoping and experimentation, led by John Strenio, a Data Scientist on Scribd’s Applied Research team.

“We started by testing language capabilities and summarization abilities across various models,” Strenio recalls. “One of the difficulties in that experimentation phase was evaluating the quality of the models and the prompts we were using.”

The team conducted extensive human-led evaluations, relying heavily on their content operations department to assess the quality of AI-generated metadata. As they narrowed down their options, the focus shifted to scaling, throughput, and cost considerations.

Choosing Claude for performance and support

While Scribd, Inc. initially explored other options, including open source alternatives, they ultimately chose Claude for its combination of quality, cost-effectiveness, and scalability.

“Claude was the right mix of everything,” says Strenio. “It was competitive in our experiments, and from the data scientist’s perspective, one of the big factors was the ability to perform a large volume of inference in a very short amount of time.”

Scribd, Inc. also appreciated the support they received from Anthropic. “The support interaction was really impressive,” Neola notes. “We had a Slack channel where we could ask questions in real time and get feedback, which enabled faster turnarounds and implementation efficiency.”

For an enterprise like Scribd, Inc., trust and reliability were crucial factors. “Claude’s Constitutional AI and all the ethical considerations that go into the model makes Anthropic a really exciting long-term partner,” Neola explains. “We want to make sure we’re building trust around our AI choices internally as well as with our customers.”

Driving engagement and subscriptions

The impact of implementing Claude-generated metadata has been significant for Scribd. By adding AI-generated descriptions to document pages, the company saw a substantial increase in users who view content and ultimately sign up as subscribers.

Scribd product screenshot

“Having the content right there at first glance gives the user more context about the particular document versus having to read through the whole thing,” Neola says. “We saw a 7% increase in the users who are viewing it that ultimately come to the site and then sign up and become subscribers.”

Scribd, Inc. is now expanding the use of this enhanced metadata across its user-generated platforms. They’ve seen similar improvements when incorporating the descriptions into recommendations on their homepage, and are preparing to integrate them into search results.

Looking to the future

As Scribd, Inc. continues to refine and expand its use of AI-generated metadata, the company is developing a playbook that can be applied to other types of metadata and content enhancements. They value Anthropic’s commitment to continually improving Claude’s capabilities.

“As a company, we want to stay on the bleeding edge of AI technology,” Neola emphasizes. “Having a partner that’s at the bleeding edge helps us serve customers today and continually bring new AI capabilities to them as they’re developed.”

With Claude’s ability to process and enhance millions of documents efficiently, Scribd, Inc. is well-positioned to continue improving content discovery and user engagement across its global platforms, making it easier than ever for users to find the information they need.