Case study | Claude Platform

Section helps companies navigate AI transformation with Claude

Industry:
Professional services
Company size:
Small
Product:
Claude Platform
Location:
North America

82% adoption

of team members use Claude vs 5% workforce benchmark

50% productivity

gain achieved by half the team

Section, an AI workforce transformation company, uses Claude to help companies and individuals get proficient, confident, and effective with AI. Section uses Claude to inform and develop AI upskilling programs, advise clients on AI transformation, and power its new AI coach, ProfAI.

Section’s AI transformations start with having a fully AI-powered workforce internally—and extend to integrating AI in all products and services. By partnering with Anthropic, Section has seen:

  • 82% of team members use Claude, compared to a 5% benchmark for the overall workforce
  • 50% of the team achieving at least 10% productivity gains

Helping organizations build AI-powered workforces

Section was founded nearly six years ago as a leadership training provider building the business school of the future. In early 2023, the company pivoted to focus on AI upskilling after Section’s CEO Greg Shove started exploring generative AI.

“I quickly realized that AI was a technological shift akin to the early internet, which at the time was a huge boon to my career,” says Shove. “I told the team, ‘We’ll be infusing AI into every aspect of our business, from optimizing internal operations to completely reimagining our learning experience.’”

In the last two years, Section has evolved to help companies build their AI transformation plans, upskill their workforce on AI, and redesign high-impact workflows to leverage AI.

“AI is crashing into the workforce, but the workforce isn’t ready. According to our data, less than 10% of workers are AI-proficient,” says Taylor Malmsheimer, COO at Section.

Choosing Claude as a strategic thought partner

Section’s journey with Claude began with a spontaneous experiment. As Shove and Malmsheimer prepared for an upcoming board meeting in August 2023, they decided to test how AI might help. They uploaded their board materials to several AI platforms—asking each to role-play as a board member and provide potential questions and feedback.

The results were eye-opening. “Claude blew us away,” said Malmsheimer. After the board meeting, they compared their notes against Claude’s predictions. “Claude identified 92% of the feedback the board brought up.” This moment was a catalyst for Section, revealing AI’s potential beyond simple automation to serve as a genuine strategic thought partner.

Claude stood out for its ability to engage in nuanced, strategic conversations. Malmsheimer said, “When I upload a document to ChatGPT versus Claude, Claude feels more true to how a business person would respond.” While Section uses multiple AI models, they consistently turn to Claude as their strategic thought partner. The impact extends beyond metrics to boosting confidence. Malmsheimer shared, “I’m a relatively new executive. I haven’t been in many board meetings. It’s valuable to feel more prepared and confident going into those conversations.”

This experience transformed Section’s view of AI’s role in business. Malmsheimer explained, “Before that, most of the use cases we shared internally were on our operations team. They were great, but very much ‘automated this process that took me forever.’ As leaders developing IP, this was a moment of ‘My God, this can be a partner in developing that IP, in this thinking and preparation.’”

Measuring ROI

Since then Section has rolled out Claude for teams to its 25-person team. Internal use cases include:

  • The marketing team using Claude Projects to build a “voice of the customer” repository where they’ve uploaded survey data and market research, and work with Claude to hone the company’s positioning and ideal customer profile
  • The education team uses Claude to develop the framework and flow of presentation decks for live lectures in Section bootcamp programs
  • The leadership team uses Claude as a strategic thought partner, getting feedback on new initiatives and strategic plans

Section’s use of Claude has fundamentally changed the company’s operations. Malmsheimer said, “If I took it away, there would be a clear impact on our productivity and efficiency.” The ROI is clear—with half the team achieving at least a 10% productivity gain.

The company spends about $20K per year on AI accounts for their 25-person team, including Claude. With half the team getting a 10% productivity gain already, they estimate they’re saving $150-200K a year, or 1-2 headcount.

“We’re seeing the results already in our business model,” Malmsheimer said. “We’ll 8X the number of employees we upskill this year, yet we’re spending less on delivery and administration costs than we did last year.”

Building the future of AI workforce transformation

Section envisions transforming how organizations and individuals adapt to AI. Through their partnership with Anthropic, they’re launching ProfAI, an AI-powered coach that delivers personalized, contextual learning at scale.

“With AI, we’ve been able to recreate the value of a personal, 1-on-1 tutor for every single student,” says Malmsheimer. While Section initially prototyped ProfAI with GPT-4, they ultimately chose Claude for its superior performance as a strategic thought partner. “We’ve found that Claude’s feedback and tone better aligns with what we need to create an engaging user experience.”

With plans to upskill 100,000 employees on AI this year and one million the next, Section and Anthropic are empowering a generation of confident workers to thrive in an AI-powered future.