Case study | Claude Platform

How Semgrep delivers AI-powered code security with Claude in Amazon Bedrock

Industry:
Cybersecurity
Company size:
Small
Product:
Claude Platform
Location:
North America

20% reduction

in false positive security alerts

92% user agree

rate on safe-to-ignore labeling

Semgrep, a leading cyber security company, leverages Claude in Amazon Bedrock to power many of its AI-assisted features for customers, helping developers detect, filter, and fix code vulnerabilities more effectively—while minimizing false positives that waste engineering time.

With Claude, Semgrep:

  • Confidently labels 20% of security findings as safe to ignore, with a 92% user agree rate and 96% security researcher agree rate
  • Achieved 16% higher accuracy identifying false positives than a prior version powered by GPT-4o
  • Delivered 17% better performance in component tagging (compared to their previous model, GPT-4o)
  • Processes and analyzes thousands of security findings for customers daily

How Semgrep is solving security’s false positive problem

Software development teams face an overwhelming volume of security alerts, many of which are false positives that consume valuable time and resources. “Security tools are notorious for generating high volumes of alerts. This is a widespread problem across the industry,” said Bence Nagy, Staff Engineer at Semgrep.

Semgrep recognized this pain point and saw an opportunity to apply AI to dramatically reduce alert noise.

Semgrep’s fast, deterministic code analysis engine and LLM-friendly rule syntax made it the perfect foundation for AI-powered AppSec—retaining the benefits of precise pattern matching while taking advantage of AI’s ability to understand code context.

Nagy explained their first breakthrough with a practical example: “We tested if an AI model could distinguish between actual leaked passwords in code versus harmless placeholders like ‘password=REPLACE_PASSWORD_HERE’.”

Traditional security tools blindly flag both as vulnerabilities, but we discovered that AI could accurately determine which alerts represented genuine security risks and which were false alarms. This initial success proved AI could solve a fundamental problem in security scanning—distinguishing real threats from noise—prompting Semgrep to explore how AI could transform their entire security platform to help teams focus exclusively on legitimate security issues.

Choosing the best model for every task

Semgrep’s AI features rely on a variety of prompt chains and evaluation loops that reference both project-specific inputs (dependencies, prior fixes, dataflow traces) and inputs from Semgrep’s non-AI analyses.

To compare how different models perform on these prompt chains, Semgrep relies on a rigorous evaluation process that ensures they are always using the best LLM across a multitude of security tasks—from filtering false positives to generating accurate remediation guidance.

“Our goal is to make sure developers only see the security issues that matter. We benchmark models against real-world data, constantly monitor performance across over 1000+ customers and let the results guide us,” said Bence Nagy, Staff Engineer at Semgrep.

Claude was unique in that it was a top performing model (top 3) across every single one of Semgrep’s unique, task-specific evals.

“Claude 3.7 Sonnet demonstrated remarkable code analysis capabilities with deeper contextual understanding,” said Nagy. “It was the only model that recognized a vulnerability in an auto-generated file, advising developers to fix the generating source rather than editing the output file directly.”

In two of the most important evals, false positive detection and component tagging, Claude outperformed GPT-4o, the previous top performing model, by 16% and 17% respectively.

“Operating at the application layer, we see model benchmarking and selection as our responsibility—not the customer’s. While anyone can request the use of a specific model, customers generally trust us to optimize and choose for them on a per-task basis,” said Chushi Li, Product Marketing Manager at Semgrep.

Claude enhances Semgrep’s security capabilities

Semgrep uses a variety of large language models—including Claude—to power features that help security teams cut noise, automate routine tasks, and generate fixes:

  • Noise filtering: Analyze security alerts to separate true issues from false positives, reducing alert volume by 20% out of the box, and up to 40% over time.
  • Memories: Learns and stores critical, security-relevant context about an environment as users triage findings and fix issues, eliminating future false positives.
  • Autofix + Remediation guidance: Suggest one-click code fixes to remediate vulnerabilities, and give developers the context they need to understand and feel confident merging the changes.
  • Breaking change analysis: Analyze dependency upgrades for breaking changes, and automatically create upgrade PRs that tell developers if the version bump is safe or if they need to refactor.
  • File sensitivity classification: Assess the criticality of files, elevating issues in high-risk components like auth or payments over low-risk ones.
  • Rule-writing: Write deterministic Semgrep rules based on instructions in natural language

One of the security tools that developers don’t mind

Semgrep’s AI-powered features have improved productivity for security and development teams, and extend beyond noise reduction. Claude’s contextual understanding also helps developers implement more comprehensive fixes. “Claude provides additional detail on what developers need to check after implementing a fix and how to adapt other parts of their project,” said Nagy. This approach prevents the common problem where fixing a vulnerability breaks existing functionality.

Semgrep’s benchmarking approach ensures optimal AI performance for each security task. Nagy explained, “For our noise filtering feature, we’ve built evaluation suites containing thousands of pre-classified security findings to measure accuracy precisely.”

This testing revealed important insights about model configuration, including a counterintuitive discovery: “We found that giving Claude more tokens for ‘thinking’ actually made it overly cautious about security issues, becoming too conservative in its assessments.” These insights allow Semgrep to fine-tune Claude’s parameters for security tasks, maximizing its effectiveness for real-world operations.

Claude in Amazon Bedrock: Enterprise security, privacy, and performance

Semgrep frequently works with customers in industries with strict data governance requirements. Amazon Bedrock provides a secure way to access powerful foundation models like Claude within private environments, such as an organization’s Amazon Virtual Private Cloud (VPC).

“Security and privacy are non-negotiable for us and our customers,” said Drew Dennison, Semgrep co-founder. “The ability to access Claude through Amazon Bedrock—within a secure, compliant setup—gives us the flexibility we need without compromising on performance.”

This availability makes Claude a compelling choice—not just for its technical excellence, but for how seamlessly it fits into real-world enterprise environments.

MCP and the future of AI-powered development

Semgrep envisions a future where AI both creates and secures software. “As software development becomes more accessible, less experienced engineers will generate more AI-written code. How do we keep that code secure?” asked Dennison. “We need security tools embedded directly in the AI’s generation process, plus verification systems to audit code in the chain of thought.”

This vision drove Semgrep to develop an open-source Model Context Protocol (MCP) tool that enables AI assistants like Claude to scan their generated code for vulnerabilities before delivering it. Since Semgrep’s core SAST engine is fast, transparent, and source-based, an MCP server makes it possible for LLMs to dynamically call Semgrep as a tool. Nagy said, “We want to create a world where you can build an entire project with AI and be confident it’s secure and functional.”

The company is also developing organizational memory features to enhance contextual security. “We’re building systems that learn from developer comments and decisions to understand non-obvious facts about a codebase,” explained Nagy. By capturing this institutional knowledge, security assessments become more intelligent over time.

Through these innovations, Semgrep aims to ensure AI accelerates development while maintaining security—benefiting the entire software industry with both speed and safety.