Case study | Claude Managed Agents

How Sentry built end-to-end bug fixing with Claude Managed Agents

Industry:
Software
Company size:
Medium
Product:
Claude Managed Agents
Location:
North America

Weeks instead of months

to ship end-to-end fix automation with Managed Agents

Over 1 million RCAs

(Root Cause Analysis) efficiently processed a year

Claude Managed Agents: Get to production 10x faster

We're launching Claude Managed Agents, a suite of composable APIs for building and deploying cloud-hosted agents at scale.

Read more

Sentry is a software monitoring platform that ingests billions of events daily, giving development teams the context they need to debug production issues. Their AI debugging agent, Seer, already used Claude to identify root causes accurately. But telling developers what’s wrong wasn’t enough. They wanted Seer to fix it, too.

With Claude Managed Agents, Sentry built the infrastructure to go from bug detection to merge-ready pull request, without building a custom agent runtime from scratch.

With Claude, Sentry achieved:

  • End-to-end automation from bug detection to pull request, powered by Claude Managed Agents
  • Ability to efficiently process over 1 million RCAs (Root Cause Analysis) a year
  • Near immediate reviews provided on over 600k pull requests a month
  • Initial Managed Agents integration shipped in weeks instead of months by a single engineer
  • Elimination of the ongoing operational overhead of maintaining custom agent infrastructure

The challenge: A gap between knowing what’s broken and fixing it

Sentry provides deep context for every error: stack traces, profiling data, trace connections, logs, spans, and metrics. When Seer launched, it used Claude to analyze all that telemetry, identify root causes, and suggest code fixes. Developers at every level got faster.

“Developers are often overwhelmed by the amount of context they need to reason through to debug a problem,” said Indragie Karunaratne, Senior Director of Engineering, AI/ML at Sentry. Seer helped junior developers navigate that complexity and gave senior engineers quick summaries so they could apply their expertise to validation rather than investigation.

But even with a diagnosis and a suggested fix in hand, developers still had to context-switch into their codebase, plan the implementation, write the code, and open a pull request. That handoff from diagnosis to resolution is where time and momentum were lost. Sentry wanted to close the loop: take Seer’s root cause analysis and turn it into a finished PR automatically.

Building that capability meant running a coding agent. And running a coding agent meant building sandboxing, lifecycle management, and an agent runtime. For a team focused on debugging, that was a significant detour.

The solution: Why Sentry chose Claude and Managed Agents

Sentry had already selected Claude for Seer after evaluating multiple AI models. Security factored heavily: running Claude through Vertex AI let Sentry minimize data shared outside Google Cloud. “We were able to preserve data residency for our customers and avoid having to add a new subprocessor by using Claude through Vertex AI,” Karunaratne said.

When it came time to extend Seer from diagnosis to automated fixing, Claude Managed Agents was a natural fit. It provided the secure agent runtime, sandboxing, and lifecycle management that Sentry would have otherwise spent months building. And there was pull from Sentry’s customer base: many were already using Claude Code for local and cloud-based development and wanted an experience that bridged Sentry’s debugging capabilities with Claude’s coding strengths.

Managed Agents let Sentry focus on what differentiated their product, the handoff between Seer’s diagnosis and the coding agent, rather than building generic agent infrastructure.

“Managed Agents not only allowed us to build the initial integration in weeks instead of months, but has also eliminated the ongoing operational overhead of maintaining bespoke agent infrastructure.”
Indragie KarunaratneSenior Director of Engineering, AI/ML, Sentry

How the Seer-to-PR workflow runs on Managed Agents

Seer root causes and fixes the most actionable bugs in the background, while also helping developers in real time, both on the same Managed Agents infrastructure.

Here’s what happens when an issue is detected: Seer queries source code and telemetry to build a comprehensive root cause analysis for the issue, drawing on Sentry’s rich context of errors, logs, spans, and metrics. Once it has a diagnosis, Seer hands it off to a Claude agent running on Managed Agents. That agent plans a solution, implements the code change, and creates a pull request. The developer’s job shifts from writing the fix to reviewing it.

“Turns out telling developers what’s wrong with their code isn’t enough: they want you to fix it too,” Karunaratne said. “Customers can now go from Seer’s root cause analysis straight to a Claude agent that writes the fix and opens a PR.”

Without Managed Agents, Sentry would have needed to build their own sandboxing capabilities and agent runtime from scratch. Instead, a single engineer shipped the initial integration. The team didn’t have to build a coding agent or the infrastructure to support one. They could put that energy into building the best debugging experience and designing the handoff between Seer’s analysis and the Claude agent.

“We chose Claude Managed Agents because it gives us a secure, fully managed agent runtime, allowing us to focus our efforts on building a seamless developer experience around the handoff,” Karunaratne said. “Managed Agents not only allowed us to build the initial integration in weeks instead of months, but has also eliminated the ongoing operational overhead of maintaining bespoke agent infrastructure.”

What changes for developers

The original Seer experience already made debugging faster across the board. Junior developers got support navigating complex issues that would typically require extensive system knowledge. Senior engineers skipped hours of context review and jumped straight to validating Seer’s analysis.

“Seer leverages Claude’s ability to quickly and accurately extract relevant patterns out of multimodal telemetry data,” Karunaratne explained. “Developers can stay focused on using their domain context to validate the analysis rather than manually combing through events.”

With the Managed Agents integration, that benefit compounds. A developer no longer just gets a diagnosis and a suggested fix. They get a pull request they can review, test, and merge. The workflow moves from “Seer tells you what’s wrong” to “Seer tells you what’s wrong and proposes the code to make it right,” Karunaratne added.

Looking ahead

Sentry is building toward a workflow where the most actionable bugs are detected, diagnosed, and fixed automatically, with developers reviewing proposed changes rather than writing them. With Managed Agents handling the agent infrastructure, the team can focus on expanding what Seer covers and pushing the boundary of what automated debugging can handle, without the operational overhead of maintaining a custom runtime.

How security teams use Claude
How security teams use Claude

Claude helps security teams investigate threats, validate findings, and resolve issues faster.

Read more
“Customers can now go from Seer’s root cause analysis straight to a Claude agent that writes the fix and opens a PR.”
Indragie KarunaratneSenior Director of Engineering, AI/ML, Sentry