Case study | Claude Platform

Sett scales gaming ad production with Claude

Industry:
Software
Company size:
Small
Product:
Claude Platform
Partner:
AWS
Location:
EMEA

1 week to 75 minutes

Time to produce a single playable ad dropped from approximately one week to 75 minutes

50% less

Refinement needed to bring AI output to production-ready quality

Sett builds AI-powered playable ads—interactive mini-games used to acquire users for mobile games. The 45-person company based in Tel Aviv serves nearly 50 game studios, from mid-size publishers to top-grossing enterprise studios, helping them overcome creative fatigue and find winning ad concepts faster.

With Claude, Sett:

  • Reduced playable ad production time from one week to 75 minutes
  • Cut refinement effort within their agentic system by 50%
  • Built Claude as the orchestrator agent managing their entire creative pipeline
  • Achieved creative coding that understands abstract concepts like “taste” and user appeal
  • Laid the foundation for a fully autonomous user acquisition agent

The problem

Mobile game studios face a tough market: you can’t predict which ad creative will win. The only solution is to explore widely, testing dozens of concepts to find the few that drive performance. But creating high-quality playable ads—interactive mini-games that showcase a game’s appeal in seconds—is slow and expensive. A single playable ad can take a month or more to produce manually.

Sett’s customers are studios spending hundreds of thousands to millions of dollars monthly on user acquisition. They’ve tried agencies. They’ve tried scaling internal teams. Neither solved the core problem: producing enough creative diversity to consistently find winners. These studios run campaigns across Meta, AppLovin, Unity, and Google, and need dozens of playable ads monthly just to discover which concepts perform well enough to scale ad spend behind them.

“We needed a model that could go beyond pure logic to understand abstract concepts like ‘taste’ and create an end product that is genuinely attractive and fun for users,” said Yoni Blumenfeld, CTO and Co-Founder at Sett.

Sett uses Claude for creative coding and workflow orchestration

Opus 4.5 serves as the core model at the heart of Sett’s architecture, handling the planning and creative coding that brings playable ads to life. Beyond generating content, Claude functions as an orchestrator agent. That means managing the entire production workflow and intelligently delegating specific tasks to other specialized diffusion models, using them as tools to achieve the best possible outcome.

Choosing Claude through rigorous evaluation

Sett’s decision to build on Claude came from comparative testing against other leading models. The company developed an internal metric called the “Last Mile”—measuring how much human work remained after AI completed its portion of a task.

“In our comparative tests against other leading models, Claude demonstrated a superior ability to handle our creative coding tasks,” said Blumenfeld. “Our ‘Last Mile’ metric confirmed that Claude’s output required the least amount of refinement to reach a finished state.”

The results were decisive. Before implementing Claude in their agentic system, producing a single playable ad required about a month of human planning, design, creative coding, and iteration. The last-mile work for a single ad is about one week. With Claude as the core model, that dropped to 75 minutes. Sett’s system still requires a human in the loop to QA and polish output for maximum production quality, but Claude’s higher-quality output means far less refinement within that process.

Implementation moved quickly once the decision was made. Sett invested significant effort in building evaluation systems, breaking down the complex creative task into component sub-evaluations to measure performance at each stage. The teams at Anthropic and Amazon Bedrock provided support on operational aspects, helping resolve scaling challenges efficiently.

The outcome

The impact shows up directly in customer results. For one game studio, 90% of ad spend is now driven by Sett-generated ads powered by Claude. The two leading ad concepts command about a quarter of all spend and drive the highest return on ad spend.

“Creative is the fuel for growth, and Sett makes sure you never run out,” said Daniel Fridman, Performance Lead at Papaya, another Sett customer. “It helped us test bold ideas, adapt to new trends, and stay ahead of the game. What used to take weeks or even months now takes days.”

The real advantage is volume and diversity. When studios can produce massively more creative diversity, they find more winners faster. Creative performance in user acquisition is a numbers game, and Sett lets game studios play that game with confidence.

Looking ahead, Sett is building toward a system that achieves autonomous user acquisition and creative performance. The current architecture already orchestrates creative generation and production. The next evolution connects that to performance data and contextual signals about how players engage with playable ads. Early versions are already in development, with some components in production. The system can already identify when parts of an ad aren’t working, such as a puzzle that’s too difficult for players to complete, and automatically ideate simplifications for the next iteration.

“The trust we’ve built in Claude’s capabilities and consistency has led Sett to make foundational architectural decisions based on its technology,” said Blumenfeld. “We believe that Claude is the way to win.”

“In our comparative tests against other leading models, Claude demonstrated a superior ability to handle our creative coding tasks.”
Yoni BlumenfeldCTO and Co-Founder at Sett