Case study | Claude Code

How Shopify uses Anthropic’s Claude on Google Cloud to supercharge Sidekick

Claude Code

Anthropic's agentic coding tool. Claude Code understands your codebase, edits files, runs commands, and helps you ship faster.

Read more (opens in new tab)

Shopify powers commerce for millions of businesses worldwide, from first-time entrepreneurs to enterprise brands. The platform makes it simple for anyone to start, run, and grow a business through online stores, brick-and-mortar locations, and everything in between.

They built Sidekick, an AI-enabled commerce assistant, to make it easier for merchants of all sizes to get more done faster. Sidekick draws on comprehensive Shopify knowledge, context, and data to provide highly personalized support across a wide range of tasks. It uses conversational AI with advanced reasoning capabilities to bring expert-level commercial guidance.

A look at Claude on Google Cloud for conversational commerce

Claude’s advanced reasoning capabilities paired with Google Cloud’s infrastructure helps ensure that merchants have access to expert-level guidance around the clock. Google Cloud hosts multiple Anthropic models, which helps ensure Sidekick remains available 24/7. The combination delivers sophisticated multi-step analysis while maintaining the sub-second response times essential for natural conversation. “The reasoning capabilities are great and the trade-off between latency and quality is the perfect sweet spot for us,” said Andrew McNamara, Vice-President & Head of Machine Learning at Shopify.

The merchant support challenge

Shopify serves everyone from first-time business owners launching their first store to enterprises managing complex operations. Each group arrives with unique backgrounds and challenges. Some need guidance beginning with basic setup, while others need the ability to run sophisticated analytics queries that typically require deep knowledge of Shopify’s query language (ShopifyQL).

These diverse needs require technology that can meet merchants where they are. “A lot of merchants would have to really learn how to use ShopifyQL and get pretty deep into it to get insights they needed,” McNamara explained. This created a significant barrier between merchants and the data-driven decisions that could transform their businesses. That’s where Sidekick comes in.

How Sidekick leverages Claude

Sidekick acts as an always-available partner that helps merchants succeed:

  • Translates natural language into complex ShopifyQL analytics queries, combining multiple data sources for contextual insights
  • Guides new merchants from store setup through SEO optimization to their first sale
  • Provides sophisticated multi-step reasoning that pulls in product information, analytics, and business context
  • Maintains conversation quality while executing multiple tool calls per interaction to get merchants the best answer
  • Scales expertise across millions of merchants without compromising response quality

Sidekick transforms merchant empowerment

When merchants log into their dashboard, they discover a knowledgeable partner who understands their business. McNamara describes Sidekick as “a co-founder” that merchants can lean on, particularly valuable for small shops just getting into commerce, who typically have only one employee. Sidekick now leverages Claude Sonnet 4.5 to orchestrate complex reasoning chains that would typically require technical expertise.

“Merchants are getting huge unlocks from analytics,” McNamara noted. “Now they just ask Sidekick and it can combine other aspects of Shopify—look up certain products, write analytics queries, then use that information to write an even better or more contextual analytics query.” This agentic loop continuously pulls in relevant context to craft the perfect response.

The transformation extends beyond analytics. “There’s been a lot of merchants that we’ve talked to that say Sidekick ‘feels like a lifeline for small businesses’ and helps them ‘come out on top’” McNamara shared. These merchants aren’t just reaching their first sale faster—they’re building sustainable businesses with AI-powered expertise from day one.

When a merchant asks a question requiring multiple pieces of information, Sidekick orchestrates parallel and sequential tool calls, each benefiting from Google Cloud’s reduced latency. Every hundred milliseconds saved per tool call compounds into natural, flowing conversations that keep merchants productive.

The outcome

Sidekick has fundamentally changed how merchants run and scale their businesses. Complex data analysis that once required technical training now happens through natural conversation. New entrepreneurs can achieve their first sales in days rather than weeks.

“Resiliency and uptime are so critical,” McNamara emphasized. “If we’re delaying a merchant’s first sale because Sidekick isn’t there for them, we take that very seriously.” The strong combination of Claude’s capabilities and Google Cloud’s infrastructure is critical toward ensuring Sidekick maintains the availability merchants depend on while continuously improving through rapid model updates.

For millions of merchants worldwide, Sidekick represents more than technological progress—it’s the trusted partner they never had, available any time to help them build their business.

How Shopify uses Claude Code reflexively

While Sidekick transforms the merchant experience, Claude Code is a key driver shaping how Shopify employees build and deploy internal tools. The entire organization has embraced reflexive AI usage, with engineers and non-engineers alike creating sophisticated applications in minutes rather than days.

“Claude Code has transformed how we build internal tools at Shopify,” McNamara explained. “It’s pretty heavily used across the company because it integrates directly with our platform for standing up tools. The speed is just crazy—I can build things so much faster now.” This integration has helped democratize tool creation across the company—employees who aren’t front-end developers can now build professional interfaces and workflows that previously required specialized expertise.

As McNamara adds, observed, “Everyone is way more efficient just from using these models—not just in terms of coding but also content creation, email writing, and countless other use cases.”

“Claude Code has transformed how we build internal tools at Shopify.”
Andrew McNamaraVice-President & Head of Machine Learning, Shopify