Case study | Claude Platform

How Shortcut uses Opus 4.6 to tackle complex spreadsheet work for enterprises

Industry:
Software
Company size:
Small
Product:
Claude Platform
Location:
North America

100,000+ users

Shortcut scaled from a consumer app to supporting more than 1,000 companies

Benchmark accuracy from 7.29 to 8.08

out of 10 after swapping to Opus 4.6 with no prompt changes

Introducing Claude Opus 4.6
Introducing Claude Opus 4.6

We’re upgrading our smartest model. The new Claude Opus 4.6 improves on its predecessor’s coding skills. It plans more carefully, sustains agentic tasks for longer, and features a 1M token context window.

Fundamental Research Labs is a two-year-old research lab focused on building more human-like AI. Their first commercial product, Shortcut, is an AI-powered spreadsheet tool that works across Excel, Google Sheets, and a standalone web and desktop app.

With Claude, Fundamental Research Labs achieved:

  • Benchmark accuracy from 7.29 to 8.08 out of 10 after swapping to Opus 4.6 with no prompt changes
  • Almost half a trillion tokens processed through the platform in January 2026
  • 100,000+ users at 1,000+ companies, spanning consumers, ad agencies, hedge funds, and management consulting firms
  • Users report saving multiple hours per day on tasks like financial model buildouts, data extraction, and formula auditing
  • Multi-agent architecture running 10+ Claude sub-agents simultaneously to analyze complex multi-sheet workbooks

The challenge: Making AI work for spreadsheets

Spreadsheet tasks are deceptively complex for AI agents. A single financial model can contain hundreds of thousands of related cells across multiple sheets, and lacks the typical scaffolding afforded to coding agents to do the job. Nico Christie, who leads Shortcut at Fundamental Research Labs, previously worked in financial consulting where a team could spend weeks iterating on a single model before getting client sign-off. “AI is coming for spreadsheets now the same way it did for coding,” Christie said.

The work involves data extraction from documents, formula creation across interconnected cells, error detection, and model auditing. Tasks that involve finishing or auditing these models require both accuracy and an understanding of how sheets relate to each other.

Fundamental Research Labs built a benchmarking infrastructure to measure AI performance on these tasks: realistic, difficult Excel problems with verifiably correct answers. When they first launched their product Shortcut, the best models they tested scored in the 4-to-5.5 range out of 10. With other model providers, Christie reported that tasks failed roughly 70% of the time.

Selecting Claude for spreadsheet complexity

After testing multiple model providers against its benchmark pipeline, Claude became the only model in production for Shortcut.

A key factor in the selection was how little adaptation Claude required. Other models required rounds of prompt engineering and benchmarking to work around model-specific behavior. Swapping in Opus required none. “There’s very little Claude-specific prompting we have to do,” Christie said.

Each subsequent Claude release has reinforced that decision. When Anthropic released Opus 4.6 in February, the score went from 7.29 to 8.08 out of 10.

“It was a step change in improvement,” Christie said. “Hard tasks that were impossible became doable. Medium tasks became easy. Easy tasks were just completely saturated. It was a total change, in the same way it was for coding.”

The results: Multi-agent architecture for complex tasks

Shortcut’s architecture uses Claude in a multi-agent pattern. When a user asks Shortcut to audit a complex workbook, the system spins off multiple Claude sub-agents to explore each sheet in parallel, similar to how Claude Code operates. For a ten-sheet financial model, that might mean six to ten agents running simultaneously, each analyzing a different tab for errors, structural issues, and missing data. These agents gather context and feed findings back to a main agent.

Before executing changes, the system enters planning mode where Claude reviews the workbook, identifies issues, and asks clarifying questions. Once the plan is approved, Shortcut hands execution to a fresh Claude agent, which keeps the execution context clean and focused.

Looking to the future

Each Claude model upgrade has delivered measurable gains for Shortcut without requiring engineering work. For Christie, that pattern shapes how the team thinks about its roadmap: as Claude’s capabilities improve, so does what Shortcut can offer its users.

“Excel is used by a billion or so people, spreadsheets by two billion,” Christie said. “Shortcut’s mission is to give the feeling we get when using Claude to a billion Spreadsheet users around the world.”

‍

“Shortcut’s mission is to give the feeling we get when using Claude to a billion spreadsheet users around the world.”
Nico Christie Co-founder, Fundamental Research Labs