Case study | Claude Platform

Skillfully transforms hiring through AI-powered skill simulations with Claude

Industry:
Recruiting
Company size:
Small
Product:
Claude Platform
Location:
North America

10x more likely

to convert to full-time hires vs traditional methods

50% reduction

in hiring cycle time and 70% decrease in cost

Skillfully uses Claude to transform traditional hiring, complementing conventional resumes with AI-powered simulations that let candidates demonstrate their real abilities in action, making true skills-driven hiring both more equitable and effective for employers and job seekers alike.

With Claude, Skillfully:

  • Generates a large volume of AI-powered job simulations weekly without requiring complex model fine-tuning
  • Partners with leading employers like Ernst & Young and Athena to transform their hiring practices
  • Opens doors for historically underrepresented talent through partnerships with CUNY, America Needs You, and American Student Assistance
  • Identifies candidates on the basis of demonstrated skills are 10x more likely to convert to full time hires than conventional resume-driven methods
  • Helps employers on average realize a 50% reduction in hiring cycle time, and a 70% decrease in the total cost to hire

The broken state of resume-based hiring

Traditional hiring practices face a credibility crisis. In today’s digital age, candidates can automatically generate and submit hundreds of perfectly tailored applications with the click of a button, making it hard for employers to identify genuine talent beneath punched up paper credentials. “Employers are frustrated by resume-driven hiring because applicants can use AI to rewrite their resumes en masse,” said Brett Waikart, CEO of Skillfully. Instead of fixing this broken system anchored to traditional credentials, Skillfully developed a revolutionary approach: interactive simulations that let candidates demonstrate their actual skills in realistic workplace scenarios. This shifts employer focus from reviewing what people claim they can do to observing what skills they can actually bring to the job.

Revolutionizing talent evaluation with AI

Skillfully creates realistic job simulations that let candidates demonstrate their capabilities rather than just describe them. These interactive scenarios are powered by two core components: a sophisticated backend for designing and deploying customizable simulations, and an assessment engine that evaluates candidate behavior to generate objective proficiency scores.

After evaluating several AI solutions to power this platform, Skillfully selected Claude for two key reasons. First, while other solutions required extensive fine-tuning for each new simulation, Claude delivered superior performance immediately. This fits Skillfully’s innovative “Lego LLM” infrastructure perfectly, which combines multiple AI models acting in concert to create a seamless simulated experience without additional model training. “Employers need a solution that’s flexible enough to meet the unique skill requirements of any given role, but also one that’s fast and easy to deploy,” explained Waikart. “So we built our own solution with just that in mind. With Claude and Lego LLM, we can create just about anything our employers ask for—it’s just like building with Legos.”

Second, as a public benefit corporation dedicated to creating a more meritocratic job market, Skillfully found a natural partner in Anthropic. “We’re dedicated to inclusivity and accessibility of opportunity—that’s in our DNA,” explained Waikart. “It’s not a small thing that Anthropic is also a public benefit corporation. We focus on human-centric hiring, they focus on human-centric AI.” This shared commitment to responsible innovation made Claude the clear choice for powering their platform.

Skillfully product screen
Skillfully product screen

Transforming lives through fairer hiring

Skillfully’s impact extends beyond improved hiring efficiency. Their platform opens doors for talent that often goes unrecognized by traditional hiring practices, particularly benefiting job-seekers like first-generation college students. “We love our community college and workforce development partners like CUNY and America Needs You. They’re preparing some of the most talented, skilled, aspiring workers in the country and we’re fortunate to play our part in that work” said Waikart.

Major employers like Bloomberg use Skillfully to transform campus recruiting at HBCUs and other diverse institutions. By giving candidates access to job simulations before recruiting events, students can experience potential roles firsthand and receive constructive feedback. This creates a more inclusive, empowering experience that helps surface hidden talent that might be missed in traditional resume screening.

Making hiring more human through AI

Skillfully envisions a fundamental transformation in how organizations evaluate talent. Their roadmap includes expanding Claude’s role in providing personalized feedback and coaching to job seekers, helping candidates understand their strengths and potential growth areas, plus powering new automations that help employers deliver a brand-positive candidate experience at a global scale.

Through their partnership with Claude, Skillfully aims to make hiring both more efficient and more human. “Instead of reducing candidates to checkboxes on a resume, we want to create rich, dynamic interactions where people can truly showcase their abilities and feel seen for who they are,” explained Waikart. By combining Claude’s advanced capabilities with their commitment to human-centric hiring, Skillfully is working to create a future where everyone has the opportunity to demonstrate—and benefit from—their true potential.