Case study | Claude Platform
SK Telecom enhances customer support for millions of Koreans with Claude in Amazon Bedrock
SK Telecom, which has maintained the top position in the National Customer Satisfaction Index (NCSI) for 27 years, is leveraging Claude in Amazon Bedrock to further enhance its renowned customer service operations.
With Claude, SKT achieved:
- The quality rating of LLM responses by human agents in in-call assistance increased by 34%
- The proportion of low-quality responses in the Telco fine-tuned model decreased by 68% compared to the base model
- The response quality in post-call processing is approximately 89% of that of human agents
Meeting the unique demands of Korean customer service
In Korea’s fast-paced culture, customer service expectations create unique challenges that extend far beyond typical support requirements. Eric Davis, Head of AI Tech Collaboration Group at SKT, said, “Korea is a very urgent society. If you’re one minute late, you’re ten minutes late.”
SKT, Korea’s #1 customer service provider for 27 consecutive years, built their reputation on rapid response times and personalized support through regional call centers that accommodate different dialects and cultural nuances. However, they face mounting pressure to maintain this excellence while bridging critical gaps: their traditional call centers only operate 9-6 Monday through Friday, older customers prefer phone support while younger ones gravitate toward chat.
“If I call in, I can probably talk to a person within minutes versus having to wait on hold for 30 minutes,” Davis explains. But maintaining this level of service excellence requires innovative solutions as customer expectations continue to rise.
Why SKT chose Claude
After evaluating multiple LLMs, SKT selected Claude based on three critical requirements essential for their market leadership. Brand safety came first. “ For us, brand safety is crucial—anything that tarnishes the brand is just a no-go. Anthropic’s huge focus on safety really stood out,” said Davis.
Second, Claude’s natural communication abilities set it apart from competitors. “Claude is more relatable and creative,” said Davis. This warmth and emotional intelligence proved especially valuable in Korean customer service, where cultural nuance and empathy are essential. While other AI models generated formal, detached responses, Claude demonstrated the cultural sensitivity needed for natural conversations across regional dialects.
The final breakthrough emerged through the Amazon Bedrock integration. “We dedicated a lot of effort with Bedrock in terms of getting the performance there,” said Davis. “Performance wasn’t just about model accuracy—the throughput and latency had to meet our standards.”
Amazon Bedrock enabled the seamless serving of SKT’s custom models while rapidly scaling resources to ensure a stable launch of large-scale LLM services. Additionally, the close collaboration between AWS and Anthropic facilitated swift issue resolution and an efficient deployment process.
By integrating its in-house RAG model with Claude for end-to-end retrieval-augmented generation, SKT created what Davis calls “a killer combination.” This integration significantly enhanced service capabilities, boosting the performance of the Telco LLM from 3.3 to over 4.3. This marks a major achievement in the Korean market, where efficiency and customer service standards are exceptionally high.
How Claude powers intelligent customer support
SKT deployed two key solutions:
In-Call Assist
- Provides agents with real-time document search and answers
- Reduces cognitive burden on overwhelmed agents
- Delivers relevant information automatically
Post-Call Processing
- Automates routine post-call processing, including summarization, topic classification, to-do list generation, and sentiment analysis
- Maintains human oversight of results
- Streamlines workflow while ensuring quality
Transforming agent and customer experiences
Claude-powered solutions transformed agent wellbeing and service quality at SKT. Claude-powered solutions greatly improved agent wellbeing and service quality at SKT. Agent evaluation scores increased significantly from 3.3 to mid-4s, meeting SKT’s rigorous standards for service deployment. “We recognized that our customer service agents are stressed, overwhelmed. We wanted human-in-the-loop technology to make their lives better,” said Davis.
SKT’s approach, which Davis calls “IA” for intelligence augmentation, emphasizes enhancing rather than replacing human capabilities. “This is not meant to replace jobs—it’s meant to augment the experience,” said Davis. This philosophy helped SKT maintain their 27-year leadership in customer service while preserving the human touch of their regional support network, where local agents provide service in customers’ preferred dialects.
Building the future of human-centered AI support
SKT is working to develop more sophisticated AI solutions that support a human-centered vision. “We’re going to build a way more multilingual, way deeper model,” said Davis. While automation will increase from today’s levels due to workforce shifts, SKT remains committed to using technology to enhance rather than replace the personal connections that distinguish exceptional customer service.
By partnering with Anthropic to pursue this vision, SKT aims to create a blueprint for how companies worldwide can harness AI’s power while preserving the irreplaceable human elements of customer care.
