Case study | Claude Platform

How Slack, a Salesforce company, unlocks organizational knowledge with Claude

Industry:
Software
Company size:
Large
Product:
Claude Platform
Location:
North America

97 minutes per week

Saved by the average user through summarization and recap features

Extensive context window

Claude excels at processing lengthy discussions and providing personalized tone and format for user interactions

Claude Code

Anthropic's agentic coding tool. Claude Code understands your codebase, edits files, runs commands, and helps you ship faster.

Read more
Introducing Agent Skills

Claude can now use Skills—folders with instructions, scripts, and resources—to become a specialist at specific tasks when you need it.

Read more

Slack, the agentic work operating system, has teamed up with Anthropic as a key AI collaborator to fundamentally change how teams communicate and access knowledge. By leveraging the advanced capabilities of the Claude models, Slack is delivering a powerful suite of AI features that unlock organizational knowledge, accelerate workflows, and provide measurable impact for enterprise customers.

Through this collaboration, Slack has:

  • Saved the average user 97 minutes per week through summarization and recap features
  • Processed lengthy discussions with extensive context window capabilities
  • Delivered search results that locate relevant content with clear, rapid results
  • Respected content and channel permissions for enterprise security
  • Provided personalized tone and format for user interactions
Slack’s AI delivers prompt conversation summaries of channels and threads, highlighting key decisions and action items, tailored to the user.

Powering intelligent communication with Claude’s foundational strengths

Slack selected Claude for its exceptional capability in human-like understanding and nuanced conversation analysis. Claude’s models are uniquely equipped to process the billions of messages and files flowing through the Slack platform daily, transforming this wealth of unstructured data into accessible and actionable knowledge.

Technical advantages that power this transformation include:

  • Extensive Context Window: Claude excels at processing lengthy discussions and providing personalized tone and format for user interactions due to its industry-leading, extensive context window capabilities.
  • Safety and Compliance: Anthropic’s commitment to safety and compliance solidified the partnership, ensuring that Slack’s AI solution meets the paramount security and data protection needs of all customers, especially large enterprises.

“Anthropic has been instrumental as we’ve built our AI solution” said Ananya Helmich, VP of Software Engineering at Slack. “The exceptional quality and high performance of Claude models empower us to build AI-driven solutions that truly make a difference for our customers.”

Robert Ansel, Staff Site Reliability Engineer, said the team uses Claude Code to fix bugs and power teams to move faster.

Transforming how teams work with Slack’s AI features and Claude

Claude models enhance a range of Slack’s AI features, provide intelligent assistance across everyday tasks, and make organizational knowledge readily accessible and actionable. Here’s how:

  • AI-Powered Search: Slack users ask questions in natural language to search for relevant information across all content - conversations, threads, and files. Search results locate relevant content and deliver clear, rapid results.
  • Instant Summaries: Slack’s AI delivers prompt conversation summaries of channels and threads, highlighting key decisions and action items, tailored to the user.
  • AI-Generated Recaps: This capability streamlines work by prioritizing important messages and unread mentions, providing a concise overview of priority discussions across channels.
  • Productivity-Boosting Tools: Slack’s AI acts as an intelligent assistant, helping users build workflows and create detailed meeting notes from huddles, providing real-time advantages within the platform.

“Slack’s close collaboration with Anthropic has helped our Engineering and Product teams accelerate prototyping and model testing,” said Samuel Messing, VP of Engineering for search and AI at Slack. “By leveraging Claude’s advanced AI capabilities, we’ve been able to create meaningful improvements across the Slack platform.”

By focusing on these deep-seated technical and efficiency improvements, Slack and Anthropic are not just accelerating workflows—they are co-inventing the future of work.

‍

“Slack’s close collaboration with Anthropic has helped our Engineering and Product teams accelerate prototyping and model testing.”
Samuel Messing VP of Engineering, Slack