Case study | Claude Platform

Smartsheet builds conversational AI into work management with Claude

Industry:
Software
Company size:
Large
Partner:
AWS
Location:
North America

1.76 million MCP tool calls

in the first 30 days of launching the Smartsheet connector for Claude

31% more pull requests merged by engineers

than peers on the same teams

Smartsheet is a work management platform used by more than 120,000 organizations, including over 85% of the Fortune 500 work in Smartsheet. In early 2026, the company deployed Claude across three surfaces: a conversational AI layer for customers, Claude Code for its engineering team, and Claude Enterprise for every employee.

With Claude, Smartsheet achieved:

  • 1.76 million tool calls in the first 30 days to the Smartsheet MCP Connector for Claude, with 1,400+ organizations utilizing the new integration during that time.
  • 500+ engineers using Claude Code ship 3x more code and merge 31% more pull requests than peers on the same teams
  • 49% of employees actively using Claude Enterprise within 2.5 weeks of the company-wide launch
  • 48% of MCP connector usage goes beyond asking questions: users create new sheets, update rows, and flag risks through conversation, not just query existing data
  • 30% of IT helpdesk tickets are now handled automatically by Claude-powered agents, reducing the ticket queue for the support team
  • 60% operational cost reduction through prompt caching across the API integration

The challenge

Bringing conversational AI to 120,000 organizations

Smartsheet’s customers run business critical projects on its platform and need to extract insights from their data, while ensuring that governance, auditability, and security of that data persist. Many enterprises operate across multiple systems, data warehouses, and project repositories, creating silos that make a unified view of work difficult to achieve.

“Here’s the thing most companies get wrong about AI adoption: they think it’s a tools problem,” said Drew Garner, SVP of AI & Data Platform at Smartsheet. “It’s not. It’s a knowledge problem.”

Inside the company, the engineering team faced its own version of the same challenge: existing AI coding tools stopped at line-level code completion, and data sat fragmented across Snowflake, service databases, and internal APIs. Any AI deployment, whether customer-facing or internal, would need to work across those boundaries.

“You have to change your culture to be OK with letting the tool write code for you, and then go further: teaching it your team’s patterns so it gets better at the team and org level, not just individually,” Garner said.

Claude Code

Anthropic's agentic coding tool. Claude Code understands your codebase, edits files, runs commands, and helps you ship faster.

Read more

The solution

Selecting Claude for conversational quality

Smartsheet evaluates models individually for each use case. For the customer-facing surfaces, Claude won. The team tested multiple providers and found Claude’s output quality strongest for the conversational, action-oriented work their product required. Claude Sonnet now powers both new AI features within Smartsheet and the Smartsheet MCP Connector.

“When we made the decision to deploy AI company-wide, the question wasn’t just which model performed best. It was whether we could govern it the way we govern everything else,” said Ravi Soin, Chief Information & Security Officer. “Routing through Amazon Bedrock meant Claude inherited our existing controls: auditability, data residency, and the access policy as code our enterprise customers already rely on. That’s what made a company-wide rollout something we could stand behind.”

The same infrastructure gives the team full visibility into how AI is being used, connecting token consumption directly to engineering output.

“We didn’t just deploy an AI tool,” Garner explained. “We built dedicated reporting that links token usage to code written, PRs merged, and code deployed—the full cycle. That’s how we surface what patterns are working and share them across the org.”

Claude across the product, codebase, and company

The Smartsheet MCP Connector for Claude lets users view, create, and manage their Smartsheet work directly from a Claude conversation. Launched in March 2026, it reached 1,400+ organizations within the first 30 days. The connector supports 36+ operations, and users discovered 27 distinct capabilities with zero documentation or training, finding them through natural conversation alone. The signal that stood out to the team: 48% of all connector usage went beyond querying data. Users were not just asking questions about their work. They were creating sheets, updating rows, and flagging risks through Claude. “That’s not chat,” Garner said. “That’s execution.”

Inside engineering, Claude Code became central to what Garner described as “a mental model shift from writing code to directing an AI team.” The team built a 9-agent SDLC template covering architecture planning, implementation, code review, merge request processing, and accessibility remediation.

“The best thing about Claude Code is that it works the way engineers already think,” Garner noted. “Engineers picked that up organically, which tells you the tool design is right.”

Code documentation that previously took two weeks now takes four hours. The team built an AWS cost management analysis tool in 30 minutes that is projected to save hundreds of thousands of dollars annually.

Claude Enterprise launched company-wide on the same day as Smartsheet’s fiscal year kickoff, with 272 employees completing training on Day 1. Within 2.5 weeks, 49% of the employee base was actively using the platform. Use cases emerged across functions: a technical account manager built a predictive churn scoring pipeline connecting Snowflake health data to Smartsheet, sales teams scaled personalized outreach, and routine IT requests are now handled by Claude-powered agents, reducing helpdesk volume by 30%.

“Once a few early adopters started shipping at 5x their previous rate, demand pulled itself,” said Soin. “This stopped being an individual productivity story. It’s a team-level and now a customer-facing capability.”

Claude on Amazon Bedrock
Claude on Amazon Bedrock

Build innovative AI applications with safer systems from Anthropic, supported by secure infrastructure from AWS.

“The best thing about Claude Code is that it works the way engineers already think. Engineers picked that up organically, which tells you the tool design is right.”
Drew Garner SVP of AI & Data Platform, Smartsheet

The outcome

3x more code shipped

Across engineering, Claude Code users ship 3x more code and merge 31% more pull requests than peers on the same teams. The highest-performing engineers reach 5 to 7x their previous output. Cycle time across the org dropped 28%.

On the API side, prompt caching reduced operational costs by 60% and improved response latency by 20%, with cache hit rates reaching 70% overall and 90% on follow-up queries.

One unexpected use case surfaced on its own: Smartsheet’s corporate social responsibility team used the MCP connector to evaluate 3,200+ nonprofit applications in under an hour, a use case nobody had planned for that appeared within days of the connector’s early access launch.

Looking ahead

Smartsheet is expanding its MCP server toward parity with what users can do inside the product, and growing its internal connector ecosystem from five to more than 20. The engineering team continues to deepen agent-first workflows across 52 teams. “Most AI integrations start from zero every time. Ours doesn’t,” Garner said. “Smartsheet is where our customers’ business logic, project structures, and institutional knowledge already live. When you connect Claude to that, the AI already knows your business.”

Soin added: “The endgame is simple: every corporate system, reachable through Claude. MCP is how we get there.”

“Routing through Amazon Bedrock meant Claude inherited our existing controls: auditability, data residency, and the access policy as code.”
Ravi Soin Chief Information & Security Officer, Smartsheet

Enterprise

Security, compliance and admin controls for your whole team.

US$20 + tax

Per seat / month, billed annually.
Usage is charged at API rates, based on what your team uses. Annual commitment required. Minimum 20 seats.

Need help with your rollout? Contact sales

Usage limits (opens in new tab) apply. Prices shown don’t include applicable tax. Price and plans are subject to change at Anthropic's discretion.