Case Study

Solve Intelligence delivers quality and efficiency gains in patent work with Claude

Industry:
Legal
Company size:
Medium
Product:
Claude Platform
Location:
North America

~60% average efficiency gains

reported by customers across patent workflows

Days to minutes

to compare a patent with earlier inventions and products

Solve Intelligence builds AI for every stage of a patent’s life, from drafting the application and answering office actions in prosecution to charting claims in litigation and mapping portfolios against the competitive landscape. More than 700 law firms and in-house teams use it, including thousands of patent attorneys, and Claude handles much of the reading, reasoning and drafting so those attorneys can focus on judgment and clients.

With Claude, Solve Intelligence:

  • Delivers efficiency gains averaging around 60% across patent workflows, with some customers reporting more than 90%
  • Compares a patent with earlier inventions and products in minutes instead of days
  • Matches each attorney’s and firm’s drafting style through templates, prompt libraries and custom skills
  • Runs invalidity searches overnight, so attorneys spend the day checking results and advising clients

The challenge

Meeting patent law’s exacting standards for accuracy

A patent is only as strong as the document behind it, and before AI tools that document was written by hand. An attorney read disclosure materials, interviewed inventors to pin down what made the technology novel and scoped the claims to capture it. Litigation ran on the same labor, and a single claim chart, the table that maps each element of a patent claim against earlier inventions or products, took days of reading, citing and formatting. Every hour spent poring over documents was an hour not spent with the client, and one missed detail could weaken a client’s patent.

By 2023, language models could read long technical documents and draft claim language. Whether attorneys could rely on what a model produced was a harder question, because the bar is unusually high and partly a matter of professional judgment. “Patent work is not an area where 80% or even 90% is good enough,” said Angel Wang, Partnerships Lead at Solve Intelligence. “It has to be legally accurate, otherwise trust erodes.”

The solution

Choosing the right AI model for patent work

With legal accuracy as the bar, Solve Intelligence couldn’t choose a model based on reputation, so it tested candidates on real patent work with known answers. More than a third of its team are registered patent attorneys and professionals, so the grading came from people who had done the work. Claude had to find one claim limitation buried in hundreds of pages of earlier patents and build a response to a 103 rejection, the examiner’s objection that an invention is obvious. A model earned its place only by getting it right, and every new model still faces the same tests.

Two qualities stood out. “Claude has consistently performed well across multiple tasks, particularly on long-context, reasoning-heavy requirements,” Wang noted. “We also find that it tends to be appropriately measured rather than overconfident or making promises it cannot substantiate, which is important when building trust in high-stakes patent work.”

Trust also covers the inventions. Solve Intelligence has never failed a security review. It guarantees no model training, holds zero data retention agreements with its sub-processors, encrypts data in transit and at rest, is SOC 2 Type II certified, and runs independent penetration testing, so firms trust it with confidential inventions.

An assistant that adapts to each attorney

Writing a patent application in Solve Intelligence starts from whatever the attorney already has, such as interview notes or a recording of a client call. Claude, working inside Solve Intelligence’s chat assistant, takes in that material whole and builds the application with the attorney. It uses specialized tools for figures, chemical structures and sequence listings, so attorneys start from what they hold instead of reformatting it.

The harder problem was that good attorneys draft the same patent differently. “Two excellent attorneys can look at the same invention and make very different choices about claim scope, drafting style, level of detail, or how aggressively to distinguish the prior art,” Wang explained. Solve Intelligence built that judgment into the product through templates, prompt libraries, project instructions and custom skills. Claude follows them at every step, so the draft comes back already reading like that attorney’s work.

The same approach runs through Charts, Solve Intelligence’s litigation tool, which builds claim charts for invalidity, infringement and freedom-to-operate work. Whether attorneys upload references or Claude finds them, a first-pass chart comes back in minutes. Every conclusion links to its source through a clickable citation, so the attorney checks the reasoning rather than redoing it.

In invalidity work, where a team must show a patent’s claims aren’t new, Claude interprets the claims, generates search strategies, reviews candidate references, traces citation networks and tests each document against individual claim limitations. Teams schedule that run off-hours, compressing it, in Wang’s words, “into hours when you don’t even need to be awake.” The attorney returns to cited analysis and spends the time deciding what holds up and what to tell the client.

“Claude has consistently performed well across multiple tasks, particularly on long-context, reasoning-heavy requirements,”
Angel Wang Partnerships Lead, Solve Intelligence

The outcome

More capacity across the patent lifecycle

Solve Intelligence customers report efficiency gains averaging around 60%, and some report more than 90%, depending on the workflow and how each team uses the platform. Comparing a patent with earlier inventions and products took days; a strong first pass now takes minutes. Firms put that capacity into higher matter volume, faster turnaround and more time with clients.

Quality improves as well. Drafting becomes a conversation with the assistant, and customers report better translations, fewer miscommunications and often stronger drafts because the assistant works from a much richer body of context.

Claude does the heavy reading, searching and drafting, and the attorney makes every call. “There is zero margin for error in the patent world, so we need to have extremely high trust in Claude to perform,” Wang said. “And Claude delivers.”

“There is zero margin for error in the patent world, so we need to have extremely high trust in Claude to perform and Claude delivers.”
Angel Wang Partnerships Lead, Solve Intelligence