Case study | Claude Platform

Solvely.ai transforms global learning with Claude

Industry:
Education
Company size:
Medium
Product:
Claude Platform
Location:
North America

#1 education

app on App Store with 4.8/5 star rating

8x faster

research and creative brainstorming processes

Solvely.ai has created an AI learning platform that serves 5+ million students across 120+ countries. By developing Claude-powered interactive learning companions, Solvely delivers personalized instruction that guides students through complex concepts with step-by-step instruction rather than just providing answers.

Key results:

  • Ranks #1 education app on the App Store with a 4.8/5 star rating
  • Increases pair-coding productivity by 5x through advanced AI-assisted collaboration
  • Accelerates research, product design, and creative brainstorming processes by up to 8x
Solvely product screen 1

Breaking down barriers to personalized education

Richard Zhang, co-founder of Solvely, says the education system faces a supply challenge. Despite schools spending half their budgets on teaching staff, personalized education remains out of reach for most students - particularly those balancing competing demands with family, work, and their studies.

Solvely was founded to address this challenge. Zhang recognized that LLM technology offered the first real opportunity to provide personalized education at scale. Their mission became creating AI learning companions that guide students through the learning process, helping them develop genuine understanding while making education more accessible and enjoyable.

Why Solvely.ai chose Claude

Solvely’s evaluation found that Claude offered unique advantages essential for educational applications. The team initially discovered Claude’s superior language capabilities, which delivered more personalized interactions crucial for effective tutoring.

“When you talk to some other models, it’s rigorous but feels more like a chatbot. Claude feels very personalized—like you’re actually talking to someone,” said Dr. Nick Yuan, co-founder and AI Lead at Solvely. “Claude’s communication style is super important for social science and humanities tutoring because those questions require helping students understand concepts in a more humanized way.”

As their platform evolved, Solvely also discovered Claude’s exceptional coding abilities. This enabled them to build innovative features like real-time interactive visualizations. Claude Sonnet 3.7’s improved performance accelerated these capabilities, reducing generation time from minutes to seconds—critical for maintaining engagement with their young user base.

Beyond technical capabilities, Solvely discovered a fundamental alignment with Anthropic’s vision and values. Yuan explained, “What really resonates with us is Anthropic’s broader mission. Working with Claude feels like a true partnership in pursuit of something meaningful—we’re not just using a tool, we’re collaborating with a team that shares our commitment to making education more accessible and equitable for everyone.”

How Claude powers personalized learning companions

Solvely leverages Claude to create an all-in-one learning companion that supports students throughout their educational journey:

Homework Support with Understanding: Solvely guides students through problem-solving with step-by-step explanations. Their “Study Mode” walks students through each step of the solution as a tutor would, fostering genuine understanding rather than just answer-checking.

Interactive Learning Visualizations: Claude Sonnet generates real-time interactive visualizations that transform abstract concepts into dynamic experiences. Students can manipulate variables—such as shifting supply-demand curves by changing input values—creating a more effective learning experience than a static textbook.

Study Guide, Flashcard, and Quiz Generation: Solvely leverages Claude to create study guides, flashcards, and quizzes, gamifying learning experiences. Instead of passive memorization, students engage with content through playful interactions and immediate feedback, enhancing retention and making studying enjoyable.

Writing and Research Support: Solvely helps students develop crucial academic skills by assisting with research, paper formatting, and proper citations, helping students build the skills needed for academic success.

Test Preparation: Solvely offers personalized exam preparation that adapts to each student’s learning style and knowledge gaps so they develop stronger testing strategies and deeper subject mastery.

Solvely Product screen 2
Solvely product screen 3

Measurable impact on learning outcomes

Claude’s integration into Solvely’s platform has led to better educational and business performance outcomes. Students report significant improvements in understanding and grades. One physics student progressed from a 62% on their first midterm to a B average, noting, “Instead of copying answers, I’m learning to solve problems on my own. The best part is being able to ask ‘but why?’ when I don’t understand something, and it explains in different ways until it clicks.”

For AP Calculus students, Solvely transformed challenging topics like integration. “The breakdown of each step and explanation of WHY we do each part made everything click,” said one student who improved from C to B+ within two months.

The interactive learning features powered by Claude Sonnet have also improved comprehension speed. Zhang shared, “Users say they’re learning concepts that usually take three to five days to understand from textbooks. Now with our interactive features, they grasp these concepts instantly.”

This deeper understanding translates to stronger engagement metrics for Solvely as a business. Zhang explained, “Today we see users spending significantly more time on our platform. When they interact with visualizations, they not only spend more time but feel empowered to learn anything. This naturally leads them to ask more questions and seek additional support, driving engagement and retention.”

Solvely’s development team has also experienced efficiency gains, with product managers and designers reporting tasks that took five days now complete in one or two, allowing for rapid iteration using Claude’s feedback.

Most importantly, Solvely has made quality education accessible to underserved students like Dion C., who described the platform as “an ideal solution due to its affordability and accuracy” that allowed her to pursue cybersecurity education while balancing work and family responsibilities.

Building a future where learning is joyful again

Solvely envisions a future where educational AI makes learning globally accessible while restoring its inherent joy. “Learning is a fundamentally enjoyable human experience. We’re born to learn,” Zhang reflected. As Claude advances and becomes more affordable, the startup plans to expand their platform globally, with the ambitious goal of eventually offering it free to users worldwide.

Through their collaboration with Anthropic, Solvely is realizing their vision that education should be a right, not a privilege—available to everyone regardless of circumstances. With Claude, they see the opportunity to provide personalized, adaptive, and genuinely enjoyable education to every child—restoring the natural joy of discovery that makes us human.