Case study | Claude Platform

Sourcegraph enhances the intelligence and speed of their AI-powered coding assistant with Claude

Industry:
Software
Company size:
Small
Product:
Claude Platform
Location:
North America

75% increase

in code insert rate

2x speed

improvement over previous model

Sourcegraph’s AI coding assistant, Cody, uses Claude 3 Sonnet as the default large language model for the free plan, delivering suggestions twice as fast with increased accuracy for developers.

Creating a faster, intelligent AI coding assistant

Sourcegraph is a code intelligence company that builds tools for developers to search and navigate code across an entire codebase. In 2023, it introduced Cody: an artificial intelligence (AI) coding assistant designed to help developers write and understand code faster. By analyzing the entire codebase, Cody provides context-aware chat and other valuable tools that take into account the full project scope rather than relying on isolated code snippets, significantly accelerating software development.

“Cody accelerates the inner loop of software development,” says Beyang Liu, Chief Technology Officer and Cofounder of Sourcegraph. “It has features like inline completions, codebase-aware chat, inline editing, and tools that alleviate some of the day-to-day burdens that developers experience. This accelerates the pace at which they’re able to write code.”

From its initial release, Cody has allowed developers to select Claude as the large language model powering its features. In 2024, Sourcegraph made the entire Claude 3 model family—Haiku, Sonnet, and Opus—accessible to developers on every Cody plan.

“Claude 3 models excel at following instructions, generating production-ready code without requiring manual intervention or code snippets,” says Philipp Spiess, Software Engineer at Sourcegraph. “We’re confident that it effectively meets developers’ needs and propels their projects forward.”

App screen in the Sourcegraph platform

Improving developer workflows with the Claude 3 model family

Optimized for different levels of speed and intelligence, each Claude 3 model excels at different functions within Cody while helping Sourcegraph keep its costs low without compromising quality.

Claude 3 Sonnet serves as the default model for the free version of Cody, with improved coding abilities and two times the speed of Anthropic’s previous model, Claude 2.1. Pro and Enterprise users can take advantage of Opus, Anthropic’s most powerful model with industry-leading coding abilities and long-context recall accuracy. Devs also have the option of using Haiku—Anthropic’s fastest model—for use cases where rapid responses are critical.

The Claude 3 model family is integral to Cody’s chat and custom command features. Developers can ask questions and receive answers related to their entire codebase, which helps quickly resolve issues and understand complex code interactions. They can also request Cody to perform specific tasks, such as refactoring code or generating documentation, with the custom commands feature. With the near-perfect recall accuracy of Claude 3 Opus, Cody gives developers even better results because it can understand large amounts of code context without missing key information.

App screen in the Sourcegraph platform

“We’ve decided to use Claude as our default chat model in Cody,” says Liu. “It’s fantastic at incorporating the context we provide into accurate answers about a user’s private codebase and writing code that fits within the context of your code. The family of models, from Opus to Haiku, provides several great points along the frontier of speed and intelligence that power multiple Cody features.”

Achieving more accurate results for developers

Sourcegraph’s AI assistant, now enhanced by Claude, has transformed the coding experience for developers. Since rolling out Claude 3 Sonnet as the default model to Cody Free users, Sourcegraph has seen an approximate 75 percent increase in code insert rate; Cody users are taking almost twice as much code from Cody’s suggestions and inserting it directly into their files, which indicates an increase in code quality.

Claude 3 Sonnet delivers chat and command responses at twice the speed of its predecessor, which further accelerates the coding process. Sourcegraph also saw that roughly 55 percent of Cody Pro users switched their default model to the new Claude 3 models in the month following the launch.

Sourcegraph plans to expand Cody’s capabilities even further. The company has launched an experimental project to bring more context sources into its integrated development environment, such as system monitoring metrics, to enhance the accuracy and relevancy of the code suggestions. This improvement will take advantage of the large 200K context window available in every Claude 3 model, which will set the stage for even more sophisticated AI interactions. “Our users will soon have the ability to reliably generate code changes, especially with the Claude 3 Haiku model,” says Spiess. “Before, no model offered the latency required to make code edits. We’re now prototyping features with this use case so that we can make the most out of these capabilities.”

These advancements will help solidify Cody as an essential tool in a developer’s repository, and Anthropic is working closely with Sourcegraph to make these upgrades possible. “We’re very happy with our partnership with Anthropic,” says Liu. “The team has been absolutely a delight to work with—super helpful and super sharp. We’re looking forward to continuing to build with Claude to push the frontier of AI coding capabilities.”