Case study | Claude Enterprise

Sourcegraph streamlines product and community insights with Claude

Industry:
Software
Company size:
Small
Product:
Claude Enterprise
Location:
North America

95% feedback

accuracy in identifying board meeting issues

Community insights

accelerated feedback analysis for product development

Sourcegraph is a code intelligence company that builds tools for developers to search and navigate code across an entire codebase. Sourcegraph uses Claude to power its AI Coding assistant, Cody. And now, Sourcegraph is using Claude for Work to transform community feedback into actionable insights for their product team.

With Claude, Sourcegraph efficiently:

  • Accelerates community feedback analysis
  • Increases product team’s responsiveness to user needs
  • Simplifies competitor sentiment analysis

Synthesizing community feedback for product development

Sourcegraph helps developers search, understand, and automate changes across large codebases. With a focus on open-source sustainability and community engagement, the company needed to efficiently process and action feedback from their diverse user base.

Justin Dorfman, Open Source Community Manager at Sourcegraph explains, “there was a disconnect between the community and our product team. To reduce churn and increase retention, we need to listen to our customers. They’re crucial for gauging developers’ use of AI, which informs our enterprise offerings.”

Choosing Claude

Sourcegraph chose Claude for its superior output quality, comprehension, consistency and reliability. “Claude has been an absolute game-changer. It just feels and listens better. All we need to do is choose a Project, upload a PDF, and Claude outputs a structured report in seconds. Claude gets it 95% of the way there, and then our team adds final refinements before sending the report to the product managers,” says Dorfman.

Sourcegraph uses Claude to synthesize and analyze the vast amounts of community feedback they collect. They’ve incorporated Claude into key workflows:

  • Weekly community feedback reports: Claude processes data from various sources to generate comprehensive reports for the product team.
  • Competitor sentiment dashboard: Sourcegraph created a dashboard using Claude to track and compare user sentiment across competitors.

Dorfman elaborates, “With Claude, we can condense data down to make sure we’re not missing anything. It gives our teams a high-level view while still allowing us to link directly to specific feedback sources. This makes our work more strategic and enables our teams to create higher impact work.”

Accelerating time to value

By integrating Claude into their feedback analysis workflow, Sourcegraph has made improvements across multiple areas of their business. By automating much of their feedback process, Claude has freed up employees to focus on high-value tasks and take action on insights quickly, increasing overall productivity.

With Claude’s analysis, Sourcegraph is able to identify and address regional performance feedback, leading to more tailored solutions for their global user base. This approach has contributed to improved customer satisfaction and retention through faster issue resolution.

Claude has also created a feedback loop between community input and product development. This cycle ensures that Sourcegraph’s products continue to evolve in line with user needs and expectations.

Looking ahead

Sourcegraph plans to further integrate Claude for Work across their teams and into their workflows. They seek to explore new AI capabilities, strengthen their partnership with Anthropic, and continue focusing on open-source sustainability and community engagement.

When reflecting on what’s next, Dorfman adds, “we look forward to pushing the limits of Claude 3.5 Sonnet to deliver high-value action items for our product team. This will improve the chat-oriented programming experience for Sourcegraph customers.”