Case study | Claude Platform

Spellbook runs 530,000 contract reviews a month with Claude

Industry:
Legal
Company size:
Medium
Location:
North America

530,000 contract reviews per month

run by Spellbook’s Claude-powered review agents

10x faster agreement turnaround time

for contracts, after cutting from 10 hours of lawyer time to one

By the time a lawyer opens a contract in Spellbook, the AI has often already pulled it in from email, Slack, or Salesforce, flagged the risks, and drafted the redlines. Spellbook’s Claude-powered agents draft and review contracts inside Microsoft Word and compare their terms against the market, and its new autonomous contract management moves agreements through a company before anyone opens them. Since launching in 2022, Spellbook has grown to 5,000 customers across 80 countries, from law firms to in-house legal teams at companies like LG, Dropbox, and eBay.

With Claude, Spellbook:

  • Runs its Claude-powered review agents across about 530,000 contracts every month
  • Cuts the time to complete an agreement 10x, from roughly 10 hours of lawyer work to about one
  • Handles more than 700,000 chat messages from practicing lawyers each month
  • Applies each legal team’s own review standards automatically, at a volume of thousands of contracts a year
  • Orchestrates roughly 15 Claude agent configurations on its review surface alone, matched to the complexity of each subtask
  • Grades production models against Claude Fable 5, the oracle model in its evaluation pipeline, with criteria vetted by legal experts
  • Runs its own engineering fully on Claude Code, with Fable writing the plans and reviewing the results before a cheaper model executes

The challenge

10 hours of review per agreement

Before large language models, contract work meant reading every line by hand. “Lawyers would be reviewing 50-page contracts in Microsoft Word, reading every line to find issues and mistakes, manually editing, copying and pasting between agreements,” said Scott Stevenson, CEO and co-founder of Spellbook. A single agreement could absorb 10 hours of a lawyer’s time, and at a top firm where a partner bills $1,000 an hour, that made it a $10,000 document.

The load never stops arriving: in-house legal teams see thousands of contracts flow through them every year, and, at that volume, the cost is more than time. “AI is really good at issue spotting, and humans are not very good at it,” Stevenson noted. “These APIs are incredibly good at dealing with free-form text. No one could have built this before large language models.”

The solution

Selecting Fable as the domain expert

Spellbook selected Claude for the document editing at the center of the product, and runs a full suite of mostly Claude models on the Claude Platform. Roughly 15 agent configurations just for reviewing contracts, from Opus 5 on the most complex subtasks down to Opus 4.6 and Sonnet 4.6 where speed and conversational tone count for more. “For every suggestion we provide, we measure how many actually get accepted by a user,” Stevenson explained. “We think that’s better than an eval, because it measures the subjective preferences of the user and whether we’re meeting them.”

Successive releases kept that decision compounding. “Opus 4.6 last year was absolutely groundbreaking,” said Jordan Weir, Senior Engineer at Spellbook. “There have been many times in the last three years that Anthropic was substantially ahead of anything anyone else was doing, so I pushed a lot of features into the Anthropic bucket.”

To decide which model goes where, the team measures candidates against Fable. “We’ll use Fable as an oracle model to generate a set of criteria, do manual review with our legal engineers and domain experts, and then see which other models come closest to achieving similar behaviors,” Weir explained.

One check runs the same contract review, same prompt and contract ten times in a row and scores how consistently issues get flagged, because a lawyer only trusts a review they don’t have to repeat. Earlier this year Spellbook moved the review surface from Sonnet 4.6 to Opus 4.6, after customers told the team, in effect, “I feel like I have to run it three or four times to find everything.” Fable pulled further ahead. “Fable calls out more important issues, and for the issues it calls out, it calls them out far more consistently than any of the other Opus models,” Weir said. “It has a lower time to first issue, and it’s just generally a better result.”

Claude Code, but for contracts

One part of the product that lawyers see is a Word add-in that Stevenson describes as “kind of like Claude Code, but for contracts”: Spellbook’s agents spot issues, negotiate terms, and revise agreements directly in the document, so lawyers keep their file format, formatting, and habits.

Playbooks turn those reviews into enforced policy. An in-house team codifies how it reviews master service agreements and NDAs, what it negotiates and what it concedes, and Spellbook’s agents apply that standard to every contract that follows. Around the add-in, a drafting tool retrieves language the team has used before, and chat answers questions with citations a lawyer can check. Spellbook Associate goes further, making complex edits across many documents at once, so one changed term ripples correctly through an entire deal. That scale is where the difficulty lives. “If you’re editing five documents, it’s easy,” Weir explained. “If you’re editing 20, it’s harder. If you’re editing 20 with a thousand other documents in context, it’s harder still.” The same logic runs through Spellbook’s library and repository features, which index a firm’s contracts and the questions it always asks of them, so a team holding 10,000 signed agreements can find exactly which ones to re-evaluate when the law changes.

None of that runs on a model of Spellbook’s own. The team tried fine-tuning early and abandoned it, betting instead on the engineering around foundation models. “Most of the value we add is in the harness that goes around the models,” Stevenson said, and much of that work goes to surviving Microsoft Word, whose formatting specification runs over 5,000 pages of comments, section numbering, and tables. “If you mess up a lawyer’s document formatting at all, they just won’t use the product,” he added. Zero data retention applies across the product, and the agents’ reach is deliberately narrow, with edits confined to specified paragraphs so a customer’s contract can’t leak.

Fable writes the plan

Inside Spellbook, Claude runs well beyond what customers see. “We use it for everything,” Stevenson said. “Our engineering team is all in on Claude Code. Opus 5 is good, but in practice Fable is even wiser.”

The team mostly leans toward Fable for writing code. The economics work because Fable touches the steps where judgment deeply concentrates. “Fable is a large model, so we have it write the plan, then a smaller model, such as Sonnet, executes the plan,” Weir said. “After that, we have Fable review the results and flag the five or six things that need to change. The plans are far better than anything we would get before the Fable and Opus 5 era, and because you’re only using it for those discrete steps, the additional cost is small. The end result is far better.” The pattern has spread well past engineering: Spellbook’s partnerships lead uses Fable to assemble project plans that keep a long list of potential partners moving.

“Fable calls out more important issues, and for the issues it calls out, it calls them out far more consistently.”
Jordan Weir Senior Engineer, Spellbook

The outcome

530,000 contracts assisted per month

Spellbook’s Claude-powered agents now run hundreds of thousands of contract reviews every month, and lawyers send the product more than 700,000 chat messages on top of them. “Every single one of those is a lawyer,” Weir noted, “a high-value professional whose time is worth a lot of money.”

Behind the volume, an agreement that took 10 hours of work now takes about one, what Stevenson calls “a true 10x efficiency improvement.” The recovered time allows lawyers to focus on why they got into law: judgment, negotiation, and strategy. “I think it’s the best time ever to be a lawyer,” Stevenson said. “A lot of my lawyer friends were really not that happy with their jobs before AI. They would spend 10 hours a day copying and pasting documents. Now they’re like, ‘I actually love my job.’”

Spellbook has grown to 5,000 customers and 250 employees, with growth accelerating after the Claude-powered features launched. In-house legal teams are adopting fastest, because every contract they automate makes the businesses they support faster. “They were just waiting for something that actually worked,” Stevenson noted.

Looking ahead, the team wants Claude to move from reviewing agreements to actually running them. Spellbook recently launched autonomous contract management, which moves agreements through an organization from the moment a salesperson requests one, through triage, review, and negotiation, to storage and long-term monitoring. Each new model has pushed the ceiling higher, and Spellbook is built to capture whatever comes next. “We’ve built an incredibly differentiated product by building on top of foundation models and capturing the gains of their continued improvement,” Stevenson said.

“There have been many times in the last three years that Anthropic was substantially ahead of anything anyone else was doing.”
Jordan Weir Senior Engineer, Spellbook