Case study | Claude Agent SDK

Spotify cuts migration time by 90% with Claude Agent SDK

Industry:
Software
Company size:
Large
Product:
Claude Agent SDKClaude Platform
Location:
North America

Up to 90% time savings

of engineering time on complex code migrations

650+ pull requests per month

generated by the background coding agent and merged into production

Building agents with the Claude Agent SDK

The Claude Agent SDK is a collection of tools that helps developers build powerful agents on top of Claude Code.

Read more
Claude Code

Anthropic's agentic coding tool. Claude Code understands your codebase, edits files, runs commands, and helps you ship faster.

Read more (opens in new tab)

Spotify, the world’s most popular audio streaming subscription service, serves more than 713 million users across 180+ markets with access to over 100 million tracks, 7 million podcast titles, and 350,000 audiobooks.

With Claude Agent SDK, Spotify:

  • Saves up to 90% of engineering time on complex code migrations
  • Merged 650+ agent-generated pull requests into production per month
  • Automates fleet-wide transformations that were previously too complex to script
  • Enables hundreds of engineers to trigger autonomous code changes via Slack

The opportunity

Spotify has a massive codebase that requires constant upkeep: language modernization, framework upgrades, dependency updates, and configuration changes across thousands of repositories. With the rapid adoption of AI tooling, that codebase is growing faster than ever.

To tame its sprawling software ecosystem, Spotify relies on Backstage, its homegrown internal developer portal (IDP). By standardizing how components are built and ensuring clear ownership, Backstage provides a more consistent, predictable engineering environment for both your developers and your tools: You can’t safely automate what you don’t understand.

That foundation enabled Spotify’s first major step toward large-scale, automated code changes. In 2022, the company introduced Fleet Management, a framework for applying code changes across dozens, hundreds, or thousands of repositories at once. To date, around half of Spotify’s pull requests are being driven through this system.

But Fleet Management had a ceiling. Each transformation required engineers to write deterministic scripts using abstract syntax tree (AST) manipulation or regex patterns. This approach demanded specialized expertise, which limited most automated changes to simple modifications. Complex semantic migrations—the kind that require understanding context and making judgment calls—remained manual, labor-intensive work.

Spotify needed a way to automate sophisticated code changes that traditional scripting couldn’t handle: transformations that required understanding the meaning of code, not just its structure.

Claude Agent SDK enables autonomous, high-quality migrations

Spotify integrated Claude Agent SDK into their Fleet Management infrastructure in July 2025 as a background coding agent that operates autonomously from natural language prompt to merged pull request. The agent handles complex migrations that were previously challenging to automate, for example converting Java AutoValue classes to Records, managing framework upgrades with breaking changes, and making configuration updates that require codebase awareness. Before sending a pull request, the agent runs formatting, linting, builds, and tests in a verification process to ensure its changes are valid, shippable code — reducing manual review and repetitive engineering work.

From text instructions to production code

The shift from AST manipulation to natural language instructions changed what’s possible. Engineers who previously needed specialized scripting expertise can now describe transformations in plain text and let Claude Code execute them across the fleet. For large-scale migrations, prompts are version-controlled in Git. Spotify’s internal orchestration then triggers the Claude Code agent to execute transformations across repositories. For individual tasks, engineers interact with an internal Slack bot that triggers the agent in the background.

“Our engineers are now able to execute fleet-wide migrations at a pace that simply wasn’t possible before,” says Max Charas, Senior Staff Engineer at Spotify. “It’s a promising sign of how AI can reduce the complexity of maintaining large code bases and a clear signal of how AI is reshaping development velocity.”

Throughout the process, Spotify’s engineering team collaborated with Anthropic’s Applied AI team to ensure best practices. The architecture was a great fit due to Spotify’s focus being automated background coding over interactive development, eliminating the need for custom user interfaces. Plus, Claude Code’s flexible hooks system allowed extensive customization, enabling deterministic pre- and post-agent actions that seamlessly integrated with Spotify’s existing workflows.

“Claude has consistently delivered the strongest performance for large-scale code transformation work, which is why it has become our model of choice over the past six months,” said Niklas Gustavsson, Chief Architect and VP of Engineering at Spotify. “As we raise the bar again, we’ve adopted Sonnet 4.5 as our new default, because it currently leads on the metrics that matter for fleet-wide engineering at scale.”

The team selected Claude Code specifically because it proved easy to prompt, effective at navigating codebases, and straightforward to integrate with existing infrastructure.

The outcome

Hundreds of engineers now interact with the background coding agent at Spotify. The agent is already generating more than 650 monthly pull requests merged into production, saving engineers up to 90% of the time they’d spend writing migrations manually.

Platform teams are now starting to take on projects that previously were too costly and complex to undertake. One example includes a tech standardization effort enforcing explicit context propagation for all Java gRPC services throughout the company. This is a complex and breaking change that in many cases would take several hours and deep gRPC knowledge to implement per service. Now Claude has automated a majority of the implementation and engineers only have to review. The opportunity ahead, the team notes, is less about raw tooling and more about capability building — helping engineers learn to craft prompts that make AI a force multiplier in their workflow.

Looking ahead, deeper integration of Claude Code into Spotify’s Continuous Integration infrastructure is expected to enhance both success rates and code quality. Additionally, Spotify plans to extend the background coding agent to macOS and iOS codebases, aiming to accelerate client engineering velocity.

“The engineering teams at Spotify and Anthropic share a similar approach to building great products”, said Charas. “We’re eager to explore how we can push the boundaries together, using AI to help our teams move faster and ship even higher-quality products.”

“Claude has consistently delivered the strongest performance for large-scale code transformation work, which is why it has become our model of choice.”
Niklas Gustavsson Chief Architect and VP of Engineering, Spotify