Q&A | Spotify

Office Hours: Asynchronous coding and the end of the IDE with Spotify

Office Hours with Boris Cherny
Office Hours with Boris Cherny

The best engineering teams are rethinking how they work with AI. Boris Cherny talks with technical leaders to uncover what's changing for their teams, from how they’re building with Claude Code to organization design, and the shifting workflows that come with it.

Read more

At Spotify, 73% of pull requests are now AI-authored, and anyone with an idea can have a working prototype in an hour or two. Boris Cherny sat down with Chief Architect and VP of Engineering Niklas Gustavsson to talk about life after the IDE, throwing agents at 20 million lines of code, and why the fundamentals still apply.

Read the full transcript:

Boris Cherny, Creator of Claude Code, Anthropic: Niklas, thanks for joining me for this conversation. I wanted to start with: how did you get into coding?

Niklas Gustavsson, Chief Architect and VP of Engineering, Spotify: My formal background is actually in biology, so I’m a molecular biologist by training. In that area, when I was doing my PhD studies, we started having what was then considered big data. We had a lot of data from genome sequencing. So I felt that I needed to improve my ability to do programming essentially. So I switched over — what was intended to be a sabbatical year ended up being, I guess, now close to 30 years of being in this industry. That then led into working primarily with backend distributed systems type of engineering for a bunch of companies around where I live, and then joined Spotify in 2011. And yeah, I’ve been there since then.

Boris: So fast forward to today, with all the change right now with agents and LLMs, I feel like your personal usage—and Spotify’s usage—is on the frontier of what I see in the industry. What was your first “fueled AGI moment” personally?

Niklas: I think I have had a few, depending a little bit on the problem that we were trying to solve. We started pretty early as LLMs came about to try to use them to automate code changes, and that was a real struggle to begin with. But after a while, as we started figuring out how we can use LLMs and judges and whatnot, we started getting some pretty inspiring results from that.

Boris: And this was like a few years ago.

Niklas: It was pre-Claude. It was like early GPT days, something like that. We were struggling. But after a while we started figuring out how to tack pieces together. And yeah, that was super inspiring. And again, the results we got then weren’t like—we can fix all our problems—but it was giving an insight of where this is heading in the future. So that was certainly one. For my own personal coding, the real breakthrough moment was probably Opus 4.5, back in November/December. It went from being this smart autocomplete to something that I could actually throw real problems at. And I didn’t have to do all that much prompt engineering. It was just: tell it roughly what I wanted it to do, and it was able to do a pretty damn good job at it.

Boris: It felt like a pretty fast shift.

Niklas: Yeah, I actually remember talking to you back in, I think, September last year, and you said something like, “I don’t think at the end of the year anyone is going to be using an IDE.” And I didn’t say this out loud, but in my head I was thinking—that’s crazy. That’s never going to happen. I could imagine that happening on maybe a two year timeframe, something like that. But two months seemed a little bit extreme. And then two months later I found myself not using an IDE anymore. And the way that I was working had completely changed. A change that I had not seen in, again, the 30 years that I’ve been doing this.

Boris: The biggest thing for me was also just not having to edit code anymore. My workflow up to then was — I have the model write, like, maybe 80% of the code or 70% of the code depending on the model. And then I always had to go into an IDE to do the last mile edits, and I just stopped having to do that. And that was crazy. Yeah. But I think that’s a big part of the reason that it felt like such a—

Niklas: Yeah, it completely inverted the way I work. It’s been very initially strange. But now it feels very strange to go back.

“I found myself not using an IDE anymore. The way that I was working had completely changed. A change that I had not seen in the 30 years that I’ve been doing this type of work.”
Niklas Gustavsson Chief Architect and VP of Engineering, Spotify

Boris: I think that’s right. What’s your workflow like today? How do you use Claude Code? How does Spotify use Claude Code?
‍
Niklas: I use it in a—I’m going to say fairly vanilla way. I run it in a bunch of Max sessions in a terminal, usually have a bunch of agents running in the background whenever I do some work.

Boris: How many terminal tabs?

‍Niklas: I will have anything between 5 and 10 tabs, and then I use some panes because I like to have a terminal where I can actually get diff and whatnot. So I have this setup with a matrix of Claude sessions and matching terminals in a set of work trees that I work in. The way that we’re set up is that we have a few very large monorepos which we’re gradually moving towards, but we still have thousands of small polyrepos—that remains. So most of my work happens in those monorepos, so I usually have a few Claude sessions and terminals going on there. And then when I need to dip into one of our polyrepos, I will open up a more temporary Claude session.

Boris: Do you feel like a monorepo is a better fit for Claude, or—

Niklas: I was a bit worried, to be honest, about the monorepo setup and agents originally, because I think with some of the prior tools we’ve been using, we’ve been seeing issues with indexing and things like that, and these are fairly large repositories—our backend is more than 20 million lines of code. But turns out it works amazingly well in those repositories. And I think one of the things we found is how good Claude is at looking at other code in the repository to get, I guess, inspiration for the problem you’re trying to solve. It has required iterating on our CLAUDE.md files and whatnot to get it to understand the tooling we use and whatnot. But generally speaking it works really well.

Boris: Yeah. I wanted to ask about some of the infra that you built. Obviously you built Honk. Feel like from the earliest days of experimenting with models, to building Honk, to building background agents on the Claude Agent SDK—you see the future before other people do. What is it about the culture or the people working on it that kind of leads to this? Just tell me that story. How has it been going?

Niklas: 5 or 6 years ago now, we identified that our code base was growing much, much faster than the number of engineers we had to support it—like seven times faster. The statement was that over time, we just had more and more code that we needed to maintain. And Spotify, as a company that has an endless source of ideas of things we want to ship to our users—being bogged down by maintenance was not a good place to be.

We started automating, trying to automate as much of that maintenance as possible. A lot of that was pretty dull work, like migrating to the latest Java version or a library update or whatever, and a lot of it was moving from some API to some other API across all our code.

So we built out this infrastructure that we call fleet management, which is all about—instead of imagining before that, when we were doing a migration, we would send out the migration description or tutorial to all our teams and ask them to do that migration manually for all their components—instead of doing that, we imagined: can we find ways where we can do mutations towards our entire code base, living in thousands of repositories?

Boris: Because every team was kind of doing the same thing.

Niklas: Yeah, yeah—hundreds of teams doing the same operation manually over thousands of components. So each of these migrations took months and months and months to complete. We could maybe do ten of them a year, and we were barely keeping up with being on the supported version of the framework that we’re on. And in our internal surveys, migrations was top of the list of all the things that people were annoyed by.

So again, we started automating this. We built out all of this infrastructure to do this. We’ve merged millions and millions of those types of PRs, but they all relied on these deterministic scripts that you would apply and that would make those code changes or configuration changes. And one of the things we found pretty early was — code has an enormous API surface, so trying to make changes to code gets very complicated very quickly. We pretty quickly ran into a ceiling of how complex the changes we can do were. Even switching out a method in an API becomes pretty complicated when you can call that in five different ways—like if it’s a lambda or a call in different types of ways depending on what the code looks like.

Boris: So doing this with just traditional static analysis—like AST transformation.

Niklas: Exactly.

Boris: Because let’s say there’s an API and you alias it to a variable or something. Now you need variable and state tracking. That’s exactly right. It’s messy.

Niklas: So each script that we had to migrate code turned into thousands of lines of taking care of every edge case in that code. So that inspired us—pretty much as soon as the early LLMs came along, of like, hey, can we apply these to this problem? And early on it didn’t work all that well, partly because the models weren’t good enough, partially because we were very naive in how we were trying to do it. We were basically just putting the code in front of the model and trying to get it to one-shot that change.

So that didn’t work. Over time, models improved and our thinking about how to do this improved. We started applying LLMs as judge to make sure that the output was as intended. We started breaking down the problem, decomposing the problem in various ways. So many, many, many iterations of this and many internal hacks to try to take on this problem in different ways. We started consolidating that, and that then became what we now call Honk. And it was a very different beast originally. It was not on top of Claude, it was more a bunch of homegrown things. But it was the first sort of light in the tunnel of like, yeah, this is actually a problem that we can solve.

Then we’ve done many, many iterations on Honk. So today we released what we call V2. But I think in reality it’s V8 or something like that. We just didn’t keep track of the iterations we did on it. And it started out as this ‘automate these code changes, schedule and orchestrate over all our repositories.’ But pretty quickly engineers figured out that, hey, this is useful for other things as well. I want to mention this thing on Slack and have it do a task for me, or all of those types of things. So today, Honk has grown into being a much more ubiquitous tool for us.

Boris: Tell me about the architecture of Honk. What are the big pieces? You talked about: there’s the agent that codes, and this is just built on the Claude Agent SDK. And then you also have a verification step, like an agentic verifier. Tell me more about that.

Niklas: So we used to have a judge in Honk. But we actually removed that because we found that the agent and models — going back to Claude 3 or 4 — got good enough that we didn’t need the judge anymore. The judge was very important in the first iterations of it. It made us go from, if I remember the numbers correctly, roughly 20–30% success rate on PRs to 80% success rate. So it was a big, big change. But then again, as we talked about, the models caught up and the agent harness caught up. So we have now eliminated that judge from Honk.

Honk architecturally is fairly simple. It’s the Claude Agent SDK running in a Kubernetes pod. It has access to a set of tools. It used to be prior to V2 that those tools were predefined: an allowlisted set of tools that we trusted to give to that agent. Now users can add their own tools, just those tools. So now the agent can use any of our internal tools.

And one of the most important tools that it has access to is that it can run verification—like, run CI builds—and it can run those both on Linux and macOS. macOS is particularly important to us because iOS development, for example, needs macOS builds.
‍
Boris: And is this just building, or are you doing a full — like, open up the iOS simulator, have the model start the app — how deep does it go?

Niklas: It can do those types of tests. We definitely have cases where we integrate the simulator and Claude to automate things like going directly from designs in Figma to UI implementations, and we’ve been using that for porting, for example, our TV apps from our iOS apps. So it’s been a very effective way for us to work.

Boris: I feel like verification is one of these things that we talk about a lot, but I think when you’re doing this kind of closed-loop development where it’s an agent that’s given a task and then has to maybe fan out and break down the task, and just needs to do a lot of work without a human in the loop—yes, it’s just the single most important thing. And I feel like one of the common mistakes I see is companies under-investing in how well that verification loop works.

Niklas: I think that’s very true. And I think it’s true for us as well. One of the major changes that we did in our engineering practices as part of that was to strengthen our test automation, because part of that fleet management was prior to that.

So we have a very strong notion of software ownership within Spotify. We have divided our code base into many thousands of components. Each of those components has well-defined ownership—it’s owned by a particular team, and that team is fully responsible for it. They probably designed it originally, implemented it, and they operate it.

And part of that, prior to the investments we did in fleet management, was around—that team was in the loop for every change that got merged to their code base. And that meant that in some cases, we could be a bit sloppy on test automation, because that team could always check every PR if they needed to. But with starting to automate PRs towards our source code, one of the things was — we needed to change the expectations for teams: you might no longer be in the loop for these changes, we’re going to be auto-merging most of these changes without you ever seeing the PR. So that meant having to build out much better test automation to make sure that all our software could survive those types of automated changes. Now, zooming into where we are today, that’s been very, very helpful for us, because now we can throw agents at that and use the same verification that we had in place before. That being said, we are still improving our test automation because—I agree with you—it’s one of the most important aspects we’ve found to make agents effective, but also for us to feel comfortable throwing agents at our source code.

Boris: One of these trade-offs that people talk about all the time in engineering: reliability and quality on one side and speed on the other side. And to me, it feels kind of like a false dichotomy, because if you want to go faster, the thing that you need to do is automate your quality practices so that they’re better encoded. It’s not in someone’s head. It’s actually in a skill, or in a CLAUDE.md, or in some set of instructions. It’s something that Claude can do. And that’s ultimately what lets you go faster. And this is just another example of how in engineering, productivity is always about investing in infrastructure. It’s not about working more hours, it’s about just making the infrastructure better and better. And that sounds like what you were talking about.

Niklas: But you need to be very conscious about both the quality aspects while you’re trying to get the speed. And I think there is a real risk of slipping up on the quality if you’re not very actively investing into it. And we’re seeing that we’re keeping our quality metrics neutral while significantly improving our speed. But that does not come for free. We’ve needed to make these investments into test automation that—as we talked about—I think we’re going to have to continue our investments into our reliability practices as well. Some of those are changing as part of this transition.

Boris: And I guess as you try to go faster and faster and faster, you have to invest even more in reliability just in case.

Niklas: That’s exactly right. We make something like 4,500 production deployments every day. So there’s a lot of opportunities for things to go wrong. We need to have good practices around making sure that everything that ships into production has the quality that we want.

Boris: What’s the story with doing this many deployments? Is it kind of—in the past it was just continuous deployment and now maybe it’s faster signal for the agent? Or how are you thinking about it?

Niklas: This is something we’ve always been optimizing for, for as long as Spotify existed. I think we want to be able to have a developer take an idea and ship it into production as quickly as possible. That used to be weeks or months back, a few years ago. And we’ve continued to try to optimize that. And now it’s an hour or something like that. As I mentioned before, we have lots of ideas. We want to validate and explore those ideas. And the faster we can get feedback on that — in some cases that might be feedback from our internal users, in some cases it might be feedback from our external users. But in both of those cases, the faster we can iterate, we’ve found that we both build better products and we’re able to ship them faster to our users. Not every idea ships in an hour. Many ideas take lots of exploration before we’re able to ship them. But the notion of being able to get that quick validation is super important. And yeah, agents are certainly part of that loop as well.

Boris: So for Spotify, the engineering org is very big, it’s like thousands of engineers, right?

Niklas: Yeah, it’s 2,900 engineers.

Boris: 2,900 engineers. How do you think about ROI and measurements, just making sure you’re moving in the right direction?

Niklas: So in terms of measuring ROI, it’s been relatively easy and we’ve seen very clear signals in that space. We’re seeing a 75% plus improvement in PR frequency, for example, that we can directly attribute to AI tooling. And I think by now 73% of PRs are directly attributed to being AI-authored. So those types of metrics we’re doing pretty well on. But then of course, we want to connect that to user value and revenue.

Boris: And how do you measure something like that? Is it an A/B test or some kind of holdout, like case studies? How are you thinking?

Niklas: Yeah. So we want to basically be able to connect the deliverables that engineers do—PRs, deployments—into what we call a work item. Basically the planned work that we have. And then that connects to A/B tests and rollouts. And then we’re able to, from that, attribute back and say this PR contributed to this DOD that we have, and that contributed to this user value. That’s the idea, and we’re trying to build those connections right now.

Boris: Yeah. I feel like back in the day. like we’ve worked in developer productivity for a while, when you have a big team, you want to make them more productive. And back in the day, a big win was like a few percentage points. Exactly, exactly. If you were lucky enough to be able to measure that. And with improvements nowadays, it’s just so obvious to everyone. Yeah. As engineers, we still want to measure it.

Niklas: Yeah. The discussion initially was fairly easy because we could see such large improvements. But as the maturity is getting there and the costs have been improving, I think the precision around those ROI estimates—the expectations on the precision—is going up as well. So that’s why we’re trying to improve how we can do that type of measurement.

Boris: Part of it is about the improvement in productivity. And then part of it is how much does it cost to get that improvement. And now people are seeing these like many dozens or hundreds of percentage points of improvement. And now you really want to attribute it — figure out how many tokens did it take, how many hours did it take? What was the productive output?

How Anthropic teams use Claude Code

From debugging production issues to navigating unfamiliar codebases to building custom automation—here's how teams across Anthropic use Claude Code.

Read more
“You need to have the same engineering practices that we had before. There’s a new actor in your code base, but the fundamentals seem to apply equally well.”
Niklas Gustavsson Chief Architect and VP of Engineering, Spotify

Boris: I want to end on maybe one question. What advice would you give your peers? What advice would you give to other CTOs and engineering leaders, like VPs of engineering at other companies?

Niklas: What we found is that these investments in foundational capabilities—we talked about test automation and verification—I’m going to say the same is true for another aspect that we’ve seen, which is standardization. So we’ve been driving more consistent code bases, more alignment on the tools that we use, the frameworks that we use. And we’ve seen, this was originally an investment we did to simplify things for humans and make humans more productive. But we’ve seen the same thing transition really well to agents as well. So as I mentioned before about Claude being able to find inspiration from other pieces of code in our repos, if they look ten different ways, Claude is going to be more confused. So we’ve been seeing the more consistency we have, the better our agents work. So I think if there’s one piece of advice I would give, it would be to not ignore those types of investments. You need to have the same engineering practices that we had before. They still apply in this new world, they might look different. There’s a new actor in your code base, but the fundamentals seem to apply equally well. At least that’s been the case in our environment.

Boris: What’s your advice for engineers that maybe have been doing engineering work for a while? I know Spotify has talked about engineers shipping on the subway, which is really cool. Obviously engineering is changing. What’s your advice to everyone that’s in the middle of it and trying to figure it out?

Niklas: Yeah. Let me talk about this from a more personal angle. I’m someone who’s always truly enjoyed the problem-solving part of coding. This is going to sound as nerdy as it is, but in my spare time I will do competitive programming at times because it’s just a fun mental exercise. In the back of my head, I was always a bit worried, like we were talking about before. about how this was completely changing the way we were working. And I was pretty worried about that from just my personal point of view. Like, am I not going to get that part of the hard mental challenge of solving problems?

Now I find myself having five agents working in the background, and my way of interacting with them is very different from the way that I was working a year or two ago. And for me, it’s turned out that I was wrong. The thing that I like to do is solving problems. And the way that I solve those problems turns out to not be the most critical piece for me. This is always going to be personal—different people are going to have to make that transition in different ways. But I think: focus on the types of problems that you’re able to solve. I find myself both more productive in that I can bring more value from the work that I do, and I can also solve problems that I really couldn’t solve before. I can jump into code bases that would have taken me days or weeks to get into before and be contributing things that I just could not do before. So for me, that’s been amazing. And again, it’s going to look different for different people. But I think give it a shot and find a way that you can use those tools in the way that you like.

Boris: I feel like for me, I’ve seen this big shift from implementation time—because now Claude Code does it in the background while I do other stuff. And instead, what’s filled up that time for me is thinking about what’s next, talking to customers, and also actually much more prototyping than I expected. Some of it is for external products, some of it is for internal automations. How has that change worked for you?

Niklas: I think it’s been similar for me. And we didn’t talk about this, but one thing that we’re making a big investment in is prototyping in particular. And this is targeted both towards engineers but also the non-engineering cohort.

One of the things that Claude and similar tools have unlocked is to allow anyone to take their idea, whatever that idea is, express that in natural language and have Claude go implement that. So as folks started figuring this out, including non-engineers, they started trying to do this in our real apps. And they’re pretty complex beasts of code. But they were starting to see signs that they could do it. So we started, a few months ago, basically building out the infrastructure to make that simple. So today we have a very simple way to get going and build an end-to-end prototype in our mobile apps and our backend. We have an internal app store for those prototypes where you can share them and take a look at someone else’s prototype or try your app.

And that’s been a real unlock for folks that—maybe before, including engineers that maybe weren’t super familiar with how to build something in our mobile apps—to be able to express ideas that used to take motivating a bunch of engineers to try to build that for you. And now you can go in and within an hour or two, you have a working prototype that you can start sharing with people to show what that actual idea looks like in real life, with real users, real data, and so on. So yeah, those types of things were unimaginable a year ago, and now we’re doing them every day.

Boris: Yeah, I love that. Have you seen a shift in who’s producing this? Is it like engineers doing it, or is it mostly coming from designers and product managers? How has that changed?

Niklas: It’s everyone, up to our co-CEOs, who have prototypes in that app store at the moment. So it’s actually been a bunch of our senior execs have built prototypes that are good. An idea that they always had in the back of their head. They have an entire engineering team that could build that out, but that team is focused on other things. So for them to then be able to try something out more quickly than they could before and get a touch and feel for what this thing is going to look like. It allows you to test out an idea in a day instead of weeks or months.

Boris: Niklas, thank you so much.

‍

Claude Code

Anthropic's agentic coding tool. Claude Code understands your codebase, edits files, runs commands, and helps you ship faster.

Read more