Spring.new empowers business application development with Claude on Google Cloud's Vertex AI

Industry:
Beneficial Deployments
Company size:
Small
Product:
Claude Platform
Location:
North America

95-99%

time savings on R&D projects

200+ integrations

to existing business systems

Spring.new, a platform that enables business teams to build custom applications through natural language prompts, uses Claude on Google Cloud's Vertex AI to eliminate traditional development bottlenecks. With Claude, anyone can build sophisticated applications without coding expertise.

Key results with Claude:

  • Achieves 95-99% time savings on R&D projects
  • Serves customers with 200+ integrations to existing business systems
  • Enables business users to build production-ready tools independently

Breaking down barriers to internal tool creation

Organizations face a tension between business agility and development capacity. Marketing needs dashboards. Sales wants lead management systems. Operations require workflow automation. Each request joins the development backlog, competing with dozens of other "urgent" requests. What should take days stretches into months.

"Every time we mentioned 'internal tools,' we saw pain points that make their organization inefficient," said Amitay Gilboa, CEO at Spring.new. "Business teams want their tool by end of day, then R&D tells them it takes three months."

This cycle frustrates everyone. Business teams compete for limited development resources while developers are pulled from core product work. Most go without needed tools or cobble together spreadsheet workarounds.

Spring.new recognized that AI models could generate functional code, but existing solutions still required technical expertise. Gilboa said, "We believe that people who are not developers still have a lot to say about what tools they need. If we allow them to make their imaginations a reality, we can unlock so much potential for businesses."

Why Spring.new chose Claude on Google Cloud's Vertex AI

After evaluating multiple AI models, Spring.new selected Claude on Google Cloud's Vertex AI for three critical reasons.

  • Reliable code generation and tool execution: Claude consistently delivered functional code for complex, multi-step development tasks and also executed tool calls accurately. Gilboa said, "With Claude it was about the alignment of the model to the user input and the stability we have with building code and executing tool calls."
  • Enterprise security and compliance: Running Claude on Google Cloud’s Vertex AI provided the enterprise-grade security that Spring.new’s customers required. Gilboa explained, "Google Cloud helps us gain trust with enterprise customers. It's about building trust and allowing them to know they're doing something new but in a safer environment."
  • Performance and scalability: Infrastructure performance also influenced their decision. Samuel Stankiewicz, Spring.new's CTO, noted that "Vertex AI improves every day in terms of tokens per second. It's amazing." This combination creates the responsive user experience essential for natural language-to-app workflows.

How Claude transforms business tool creation

Spring.new built a platform to automate application development, leveraging Claude's agentic capabilities:

  • Context Analysis: Claude examines prompts and gathers context from integrated sources like Google Sheets
  • Architecture Planning: Creates detailed blueprints with component flowcharts and data flows
  • Multi-Integration Development: Connects with 200+ business tools including CRMs and project management platforms
  • Iterative Enhancement: Users refine applications through natural language while Claude maintains functionality
  • Error Resolution: Claude identifies and fixes application errors automatically

Claude operates autonomously throughout this process whether that is gathering data, examining files, or building components based on user needs.

Real impact for businesses and their teams

Organizations report time savings on internal tool development, with projects that previously required three-person teams working two months are now completed by business users in 1-2 hours.

The empowerment effect has greatly benefited business professionals who previously depended entirely on development teams. One notable example involved an SVP of investor relations at a bank who had never coded before. He independently built a competitive sales system for his 20 sales representatives, getting 90% complete before needing minimal assistance with final integrations. "This is a person that’s the furthest away from technology in the organization," said Gilboa. "That's exactly the kind of impact that we want to have—to allow more people to have this form of creativity of building software."

The platform's transparency features build user confidence by showing each development step. This visibility is crucial for enterprise adoption, allowing organizations to maintain security standards while empowering business users. Claude on Vertex AI's reliable performance ensures these complex processes complete successfully.

Building the future where imagination drives innovation

Spring.new envisions a transformation where business insight and creativity drive innovation instead of technical barriers. In their future, marketing teams won't wait months for dashboards—they'll build them in hours. Sales operations won't depend on developer availability—they'll create exactly what they need.

The technological trajectory supports this vision. Gilboa noted, "Claude and Vertex AI improve all the time, and every few months we have new models that increase performance." As Spring.new enhances their platform with Claude's advancing capabilities on Google Cloud's Vertex AI, they're building a future where anyone with a business need can transform ideas into functional applications—a democratization of the digital economy where the best ideas win regardless of who can code them.