Case study | Claude Platform

Steno helps attorneys find the critical insights in legal transcripts with Claude

Industry:
Legal
Company size:
Small
Product:
Claude Platform
Location:
North America

1200+ law firms

using Steno services

200K context

window enabled transcript analysis

Steno uses Claude 3 Opus to streamline deposition preparation for attorneys. Claude helps lawyers quickly find relevant information across vast transcripts, saving them from manually gathering and reading thousands of pages at a time.

Steno provides legal support services, such as court reporting and remote depositions, to more than 1200 law firms across the United States. These legal proceedings are captured in transcripts. Attorneys often look at previous transcripts to understand, for example, how an expert witness responds to certain types of questions or whether a witness has been inconsistent in their testimony in the past.

For firms that don’t use Steno, these transcripts are often stored on attorneys’ desktops or Google Drives. Finding a transcript requires sending an email to colleagues (“Has anyone deposed this expert witness before?”). Then, someone must scour several individual transcripts—each of which might be hundreds of pages long—for relevant information.

Steno solved this problem by offering firms centralized storage for all of their Steno transcripts. But founders Dan Anderson, Greg Hong, and Dylan Ruga saw an opportunity to go much further with generative AI.

“When we asked attorneys what other technology we could build for a better litigation experience, they frequently mentioned the time-consuming and tedious nature of reading and analyzing transcripts,” explains Co-Founder Greg Hong. “When we saw what Claude could do, building Transcript Genius was a no-brainer.”

Steno chose Claude 3 Opus to drive Transcript Genius, its AI-powered transcript analysis platform. Steno had explored AI solutions in the past, but at first, legal transcripts were too long for the available LLMs to handle. Once Claude’s 200K context window hit the market, the team knew they had the tools they needed to realize their product vision.

“We had a proof of concept up within a week,” says Dan Anderson, Co-Founder and Chief Technology Officer at Steno, noting that they were able to build everything needed with one and a half engineers on the project.

App screen from Steno platform

A solution attorneys can trust

With Transcript Genius, attorneys can easily search, analyze, and interrogate their firm’s entire repository of transcripts.

“I’m litigating a legal malpractice case right now, and I asked the model to find all evidence of legal malpractice in a particular transcript,” says Dylan Ruga, President and Chief Legal Officer at Steno. “The model was able to understand four things you need to prove legal malpractice and find specific evidence relevant to those four things, which is super impressive, because there was nothing in the transcript itself that talked about the elements of proving a legal malpractice case.”

App screen of the Steno platform

In the legal world, attorneys need to trust in a system before they can rely on it, and the legal world has been rightfully skeptical of many players in the generative AI space. “We’ve heard horror stories of other models citing cases that don’t actually exist. We want to build trust with our customers, and working with a high-integrity model like Claude helps preserve that trust,” Dan says.

Steno used prompt engineering to ensure that Transcript Genius gives accurate results and provides a hyperlink to the exact location it’s citing within a transcript. This is especially useful to legal professionals, as formatting is inconsistent across different types of transcripts. By giving Claude plenty of guidance on how different transcripts were formatted, Steno was able to achieve the level of accuracy that attorneys demand.

Exposing attorneys to the power of AI

Transcript Genius streamlines a previously time-consuming, error-prone workflow. Historically, attorneys have been limited by their own capacity to find and read transcripts. Thanks to Claude and the Steno engineering team, attorneys can bypass searching and analysis and focus their attention on building the strongest case possible.

“Most attorneys aren’t following the latest advancements in the AI world,” Dan adds. “For a lot of them, this is their first time being exposed to a model of Claude’s caliber. And it’s kind of mind-blowing for them.”