Case study | Claude Code

Stripe deploys Claude Code to 1,370 engineers with zero-configuration enterprise rollout

Industry:
Software
Company size:
Large
Product:
Claude Code
Location:
North America

1,370 engineers using Claude Code

enabled company-wide

10,000 lines of code migrated in 4 days

A Scala-to-Java migration using Claude models that would have taken an estimated 10 engineering weeks by hand

Claude Code

Anthropic's agentic coding tool. Claude Code understands your codebase, edits files, runs commands, and helps you ship faster.

Read more
How enterprises are building AI agents in 2026

New research from 500+ technical leaders reveals how enterprises are deploying AI agents—and why 80% already report measurable ROI.

Read more

Stripe builds financial infrastructure for the internet, powering payments for millions of businesses worldwide. The company’s developer infrastructure team ensures that Stripe engineers have the most productive experience of their careers through tooling and platform capabilities.

With Claude, Stripe:

  • Deployed Claude Code to 1,370 engineers with a zero-configuration setup that works immediately on every developer’s machine
  • Migrated 10,000 lines of Scala to Java in four days, a project estimated at ten engineering weeks without AI assistance
  • Collaborated with Anthropic to produce a signed enterprise binary, solving security concerns that had initially blocked deployment
  • Created an education program that reframed AI assistants as capable new engineers who need context, not replacements who work autonomously
  • Built a foundation for AI-powered agents focused on maintaining Stripe’s 5.5 nines of reliability

The challenge

Stripe needed a CLI-native coding assistant that met enterprise security requirements. For Stripe’s developer infrastructure team, led by Scott MacVicar, the challenge wasn’t choosing a single winner; it was enabling engineers to find the tools that fit their individual workflows while maintaining enterprise-grade security.

“Things are rapidly evolving here,” said MacVicar, who runs Stripe’s developer infrastructure group. “We’re really just going broad and haven’t started doing any consolidation.” The team enabled six different coding assistants, recognizing that different engineering personas gravitate toward different interaction models. Infrastructure engineers prefer command-line tools. Product engineers want in-editor experiences. Forcing everyone into one tool would mean leaving productivity on the table.

But breadth created its own problems. Enterprise security requirements meant Stripe couldn’t simply let engineers install whatever they wanted. Supply chain attacks are a real concern, and random JavaScript packages on corporate laptops posed unacceptable risk.

Claude Code enables zero-friction adoption

The path to deployment required collaboration. MacVicar worked directly with Anthropic to produce an enterprise binary version of Claude Code, a process that took two to three months of testing and iteration. The result was a signed binary that could be deployed safely across the organization, bypassing the npm dependency chain that had posed security concerns.

Treating AI assistants like capable new engineers

“We came up with our internal distribution mechanism,” MacVicar explained. “It’s pre-installed on everyone’s laptop. It’s pre-installed on everyone’s development box. It’s pre-configured with the rules, the tokens, the authentication. It just works out of the box so no one has to go make an account or read all the configurations.”

This philosophy extends to all of Stripe’s developer tooling: engineers shouldn’t spend time reading manuals or figuring out ideal configurations. The infrastructure team handles that complexity so developers can focus on building. Claude Code found its niche among developers who wanted a capable assistant that fit into their existing command-line workflows without requiring them to switch editors.

The biggest challenge hasn’t been technical—it’s been educational. Engineers initially approached AI assistants with unrealistic expectations, treating them as replacements rather than collaborators.

“People think it is a replacement for themselves and then don’t quite give it the right amount of context,” MacVicar said. The team developed a mental model that resonated: think of AI as a “new, capable engineer that knows all the programming languages but lacks business context, doesn’t understand your codebase, and doesn’t know the Stripe way of doing things.”

This framing changed how engineers prompted their AI assistants. Instead of expecting magic, they learned to provide context: point to documentation, show example code, explain architectural patterns. The team reinforced this through engineering all-hands presentations, dedicated training sessions, and strategically placed “hint buttons” throughout internal tools. Local examples proved more effective than centralized training. Teams that discovered effective prompts for their specific codebases shared those patterns within their groups, creating organic knowledge transfer. For MacVicar’s team, this education work is as important as the tooling itself. This approach to onboarding, treating AI as a collaborator that needs context rather than a replacement, reflects how Stripe and Anthropic see the future of AI-assisted development.

The results: Building towards AI agents for reliability

Engineers report higher satisfaction with their tooling. While the team hasn’t isolated metrics attributable to any single AI assistant, the signals are positive across the board. One concrete example: a team used Claude models to migrate 10,000 lines of Scala to Java in four days, a project estimated at ten engineering weeks by hand. The migration enabled a newer version of the JDK, enabling performance improvements that had been stuck behind the manual effort required. “Sentiment’s up,” MacVicar said. “People like it. The vibes are good.”

The real ambition lies ahead. Stripe maintains 5.5 nines of reliability, and MacVicar sees AI agents as the path to even higher standards. “If we rely on a human doing something, those are measured in minutes. If we have an agent doing it, we can measure that in seconds.”

The team is exploring Claude’s agent SDK to build specialized tools focused on incident detection and resolution. In a business where downtime directly impacts customers’ revenue, shaving minutes off response times translates to real value.

MacVicar frames the opportunity in four quadrants: humans only, humans with agents, agents with humans, and agents only. “We’re pushing things into humans with agents and agents with humans,” he said. “The desire is to get to that top quadrant of agents only.”

For now, Stripe continues learning what works across its suite of AI tools. The investment in broad enablement, secure deployment, and developer education has created a foundation for whatever comes next in this fast-moving space.

‍

“Claude Code is pre-installed on everyone’s laptop. It just works out of the box.”
Scott MacVicar Developer infrastructure team lead, Stripe