Case study | Claude Platform

StubHub transforms live event ticketing with Claude

Industry:
Entertainment
Company size:
Large
Product:
Claude Platform
Location:
North America

20 minutes

to near-instant response for customer wait times

30% cost

reduction in customer service operations

StubHub, the world’s leading marketplace for live events, uses Claude to transform customer experiences by delivering instant, accurate support that resolves complex ticketing issues in seconds—improving satisfaction scores while optimizing operational efficiency.

Key results with Claude:

  • Customer wait times dropped from over 20 minutes to near-instant responses
  • Optimized customer service operations to decrease costs by over 30% while improving response quality
  • Claude consistently outperformed other AI models in resolution rate and customer satisfaction

Meeting the demands of time-sensitive ticketing

StubHub is the world’s leading destination for live events—if you’ve ever searched for a ticket to a concert, game, or show anywhere in the world, chances are you’ve landed on StubHub.

“We are redefining what it means to be a ticketing platform. What sets us apart is our ability to use technology to turn complex customer journeys into simple, delightful experiences,” said Timothy Addison, Engineering Org Chief of Staff at StubHub.

Serving millions of fans meant confronting a unique operational challenge: customer support at scale. Unlike traditional e-commerce, ticketing operates on unforgiving deadlines. When customers contact support, they’re often just hours or minutes away from their event, where every delayed response could mean a missed concert or ruined special occasion.

Traditional support models couldn’t meet these demands. StubHub needed to maintain exceptional service quality while dramatically reducing response times—all while handling increasingly complex issues around order tracking, ticket access, and last-minute policy questions.

Selecting Claude through data-driven testing

StubHub’s decision to build with Claude came from data-driven results. The team conducted rigorous A/B testing with multiple AI models, measuring performance across key metrics.

“The decision to choose Claude was entirely data-driven. We tested multiple model providers side by side, and Claude consistently delivered the best results for case resolution rates and customer satisfaction scores,” Addison explained.

What set Claude apart was its ability to understand nuanced customer intent and retrieve relevant internal policies and context in real time. “We needed an AI model that could understand complex customer requests, pull the right information from our internal systems instantly, and deliver resolutions that match our human agents’ quality,” said Addison.

How Claude powers instant ticket support

Claude connects to StubHub’s internal systems through a RAG (Retrieval-Augmented Generation) pipeline, pulling real-time knowledge base data, customer details, and order context for comprehensive support. StubHub’s AI virtual assistant handles an increasing share of customer issues end-to-end—from tracking orders and retrieving event information to assisting with ticket access and resolving policy questions, supporting customers in any language around the clock.

“Our chatbot helps customers track orders, get event updates, and access tickets before events. These tasks previously took 20 minutes and required multiple calls,” Addison shared. The transformation happened quickly—StubHub launched their first use case within six weeks, demonstrating effective collaboration with Anthropic.

“It evolved into a continuous improvement loop—constantly refining, expanding, and optimizing the experience,” Addison noted. “The Anthropic team’s support, expertise, and responsiveness helped us move quickly and confidently.”

Transforming cost centers into strategic advantages

Claude’s impact on StubHub’s operations has been profound. Claude works alongside human agents to provide fast, accurate, and policy-compliant support at scale—24/7 in any language.

“Claude has fundamentally changed how we view customer service. It’s now becoming a core part of our product experience that enhances customer satisfaction,” Addison explained. “Claude handles the full customer journey for routine cases, from inquiry to resolution. This goes beyond automation to streamline our entire support ecosystem.”

While customer support is StubHub’s primary use case, the company is expanding Claude’s impact company-wide. Their engineering team is trialing Claude Code to help developers write, edit, and fix code—demonstrating StubHub’s dual AI approach that increases employee productivity while transforming customer experiences.

Building the future of intelligent event experiences

StubHub envisions AI transforming how fans discover and experience live events. Their roadmap includes intuitive search that understands user intent, AI-powered event discovery, dynamic pricing tools, and intelligent buying assistants.

“We see our collaboration with Anthropic expanding across our entire business,” Addison shared. “We’re excited about the potential and enjoy working with the Anthropic team. This is just the beginning.”

As live events bring people together worldwide, StubHub ensures the technology connecting fans to experiences is as seamless and delightful as the events themselves. With Claude foundational to their AI strategy, they’re redefining ticketing platforms in the digital age.