Case study | Claude Cowork

Supermetrics lets marketers manage ad campaigns from a conversation with Claude

Industry:
Software
Company size:
Startup
Location:
Europe

250% average month-over-month growth in active users

since Supermetrics’ Claude connector launched in February

10-hour reports done in 20 minutes

when agency customer Layer runs client reporting through the connector

Answering a marketing question once meant exporting data from a half-dozen platforms and rebuilding the report by hand. Now a marketer can ask Claude why a campaign underperformed and get an answer pulled live from their ad and analytics platforms. With approval, Claude can then pause or adjust the campaign in the same conversation. Supermetrics builds the infrastructure behind that answer, for more than 200,000 businesses.

With Claude, Supermetrics:

  • Grew active users of its Claude connector 250% month over month on average since its February launch
  • Turned one agency customer’s 10-hour client reports into 20-minute tasks through the connector
  • Recorded zero hallucinations in that agency’s multi-week validation of live marketing data
  • Runs campaign creation and edits across Google Ads, Meta, Microsoft Advertising, TikTok, Linkedin and Snapchat with human approval before anything goes live
  • Serves normalized data from hundreds of marketing sources, with source and timestamp attached to every figure
  • Uses Claude company-wide, with Claude Code as the engineering default and Cowork for internal workflows, reporting, and research

The challenge

The questions dashboards can’t answer

Supermetrics customers had no shortage of dashboards. “Dashboards are fixed: they answer the questions their designer anticipated, and nothing else,” said Mikael Thuneberg, Founder and co-CEO of Supermetrics. Anything a dashboard didn’t anticipate meant waiting on a technical colleague, or doing the export-and-reconcile work by hand. Layer, a 25-person Norwegian agency and Supermetrics customer, quoted a client 10 hours of billable work for one report that pulled from five different sources. AI assistants could have closed that gap for Layer, but a wrong number in a client report is expensive: someone spends real budget on it. That risk kept many agency teams from trusting AI with client-facing work.

The solution

Matching how marketers work

Because of that risk, Supermetrics put accuracy and consistency first in every round of model testing. The company shipped its MCP server across the major AI assistants, and it invested most heavily in Claude, where the experience matched how marketers work. Claude Cowork renders charts inline in conversation, so a marketer can read a report instead of parsing raw numbers, and Claude’s connector marketplace was far enough along for the team to build on with confidence. Supermetrics accesses Claude Sonnet 5 and Opus 5 through Google Cloud’s Agent Platform, and holds zero-retention agreements with its model and cloud providers.

The company held itself to the same standard first, testing Claude on its hardest internal problems. The hardest of those was its own monolith, years of accumulated code for realtime data crunching. “We can now use Claude against a very custom monolith with a fair amount of accuracy,” explained Duleepa Wijayawardhana, Supermetrics’ CTO. “Claude reasons over a sprawling code base where a small change in one part might have unexpected effects elsewhere.”This is good for our customers and the sanity of our product team.”

For the engineering team, Claude is also the first call during an incident, combing metadata and logs to find what broke and where. Elsewhere in the company, teams use Cowork for reporting and research. “If we’re asking marketers to trust AI with their decisions, we have to prove we trust it with ours first,” said Duleepa.

From answers to actions, with a human in the loop

For customers, a marketer asks a question, Claude calls the relevant Supermetrics tools, and the server returns normalized data with a source, timestamp, and transformation logic. Claude reasons over the answers and recommends what to do next. “Combine our understanding of marketing with our clean data, and Claude went from being a passable marketing intern to a full-blown marketing data assistant,” noted Mikael.

Where most data platforms stop at reading campaign data, Supermetrics also built write actions. Marketers can now create and edit campaigns on Google Ads, Meta, Microsoft Advertising, TikTok, Linkedin and Snapchat by having a conversation with Claude.

Importantly, the guardrails were designed up front rather than patched in after testing. “The system should never take an action that could surprise the user,” Mikael added. “Campaigns get created in a paused state, not live, so nothing goes to market without a human actively choosing.” Customers can set approval levels per account, and an approval page lays out each change rules for stakeholders to approve or reject.

“If we’re asking marketers to trust AI with their decisions, we have to prove we trust it with ours first”
Duleepa Wijayawardhana CTO, Supermetrics

The outcome

250% growth month-over-month

Since its February launch, Supermetrics’ Claude connector has averaged 250% month-over-month growth in active users. “Our Claude product has gained popularity faster than anything we’ve launched before,” noted Mikael.

Before rolling the integration out to clients, Layer’s Morten Kleven, a digital marketing strategist, spent weeks validating Claude’s output. “When using AI for client reporting, trust is everything,” said Kleven. “I have not found a single hallucination or incorrect data point.” With that confidence, client reports that took 10 hours of manual spreadsheet work now take 20 minutes, and 17 of those minutes go into dropping the finished data into the client’s Google Sheet. Annual media plans, once too time-consuming to build thoroughly, are now standard practice: Claude pulls historical cross-channel results directly into Layer’s templates.

Supermetrics sees the same shift across its customer base: daily pacing checks arrive in Slack instead of marketing or data teams facing a monthly scramble, and anomaly alerts catch a click-through drop before a client asks. Teams that optimized weekly now optimize daily, freeing time for strategy and creative work. Solo marketers and small teams, who never had a data specialist to turn to, get the same capabilities as everyone else. Retention and expansion have followed, and customers now consistently ask Supermetrics how and where else they can take advantage of these capabilities.

Their recent product release Supermetrics Studio turns the same analysis into something clients can share and edit. Next, their customers will also have the ability to monitor performance across every channel, form recommendations, and act within guardrails that the marketer sets, rather than Claude waiting to be asked. “That’s the expansion from insight to action we’ve been building toward,” Mikael explained.

“Our Claude product has gained popularity faster than anything we’ve launched before”
Mikael Thuneberg Founder and co-CEO, Supermetrics