Case study | Claude Enterprise

How Syracuse University deployed Claude to every student, faculty member, and staff

Industry:
EducationBeneficial Deployments
Company size:
Large
Product:
Claude Enterprise
Location:
North America

394% growth in student daily active users

and 214% growth in staff month over month

Donor queries reduced from two weeks to minutes

through Claude-powered search across institutional data

Syracuse University, a private research university in New York with more than 20,000 students, has provided every student, faculty member, and staff member with access to Claude as part of a university-wide digital transformation. At a time when many institutions are still debating whether to adopt AI at all, Syracuse moved past the adoption debate and into implementation: how to change the way professors teach and assess, how to bring skeptical faculty along, and how to connect Claude to the university’s own data. The latest result is Clementine, an AI-powered course search that queries millions of rows of institutional data in real time.

With Claude, Syracuse University achieved:

  • 80-90% weekly active usage rate among licensed users, with the majority of conversations including file uploads rather than text-only prompts
  • 394% growth in student peak daily active users and 214% growth in staff from October through April, with steady increases across all categories
  • Donor query turnaround reduced from two weeks to instant results, giving advancement staff immediate access to filtered, personalized reports
  • 123 of 139 university leadership team members actively using Claude, signaling top-down institutional commitment
  • Class selection transformed from keyword search to natural language queries through Clementine, a new tool built on Claude Opus 4.6
  • Data preparation time for AI projects cut from three months to six weeks between first and second implementations
  • Claude Code adopted by non-technical staff within one week of pilot launch

The challenge

Changing how a university teaches and operates

Jeff Rubin, Senior Vice President and Chief Digital Officer, has taught at Syracuse for 30 years. The classroom model he wants to change has been in place, largely unchanged, for over a century: a professor lectures, students take notes, and assessments measure what students have learned. “Whether there are 200 students or 15 students, the problem is always reaching every student, where they are,” Rubin said. “Some students believe the content is moving too fast, some too slow. You can’t individualize it.”

The rollout took two forms, each with its own challenge: on the adoption side, convincing faculty that AI belonged in the classroom. On the data side, preparing decades of institutional information so Claude could actually work with it.

In October 2025, Syracuse gave every student, faculty member, and staff member a Claude license and focused on training, governance, and the integration of AI into the classroom. At the same time, the data and AI team began building custom applications using Claude’s models, connecting them to institutional data to support advising, fundraising, and operations. “AI is now at the center of our digital transformation,” Rubin said. “I’m not sure there’s anything we plan to do where AI doesn’t play a role.”

Q&A with Syracuse's Chief Digital Officer
Q&A with Syracuse's Chief Digital Officer

Why Syracuse University gave Claude to 30,000 students, faculty, and staff

Read more

The solution

Selecting Claude for ethics and safety

Syracuse evaluated multiple AI providers for more than a year before choosing Claude, and model quality was only part of the decision. “The ethical side, the safety, the values, those align with what we want to do within higher ed,” Rubin said. “From the beginning, Anthropic looked at us as a partner, not a standard vendor relationship.”

Andrew Joncas, the university’s Assistant Vice President of Enterprise Data and AI, cited Anthropic’s open publication of the MCP standard and its willingness to share unflattering test results as evidence of that alignment. When the team raised a need for enterprise-scale Claude Code quotas, Anthropic responded within a week with a beta program. “It’s one thing to be heard and written down on a piece of paper,” Joncas said, “and another where someone comes back and actually gives you a solution.”

Making the university-wide rollout work

Once every student and faculty member had access to a Claude license, the question on the adoption side became how to make sure it was used well. Rubin started in his own classroom. He built a practice exam with multiple-choice questions, but students who used it scored only marginally above average. When he consulted experts at the School of Education, they told him multiple choice wasn’t testing recall. Students were clicking through answers without engaging with the material.

So he redesigned the assessment. Similar to a flash card, students now receive a term and type in an answer. Claude grades their response and identifies where they could be stronger, based on actual words Rubin has used in class. Exam scores jumped 12 points, the highest first-exam results in his 15+ years of teaching the course. “It wasn’t the tool,” Rubin said. “It was how I was using it.”

To bring the broader faculty along, the university launched voluntary AI workshops that now regularly draw 200 to 500 participants per session. They also created Communities of Practice: open forums where faculty and staff discuss concerns ranging from academic integrity to mental health. One faculty member who initially described AI as “ruining education” recently sent a note saying she was excited about the future. “I think it’s because she was heard,” Rubin said. “People are so focused on the students, they’re forgetting: we’ve got to educate the educators.”

Connecting Claude to institutional data

The second challenge was technical. The university’s digital transformation touches everything from donor relations to class search to campus security. To support that, Syracuse’s data and AI team built an agentic platform for higher education, where the user might be a faculty member, a staff member, or a student on the same day. The platform runs on Opus 4.6, which the team found reliable across complex workflows requiring more than ten sequential steps. Claude orchestrates specialized agents that run Data Analysis Expressions (DAX) queries against Microsoft Fabric or retrieve data through custom MCP connections.”

The most visible product of this work is Clementine, a natural language class search tool that launched this semester. The old system was keyword-based: a student typing “AI” would get painting classes because the letters appear in the word. Clementine uses Claude Opus 4.6 to query millions of rows of enterprise data, so a student can ask for an AI class on Wednesday afternoons and get results contextualized to their schedule and career goals. Later phases will integrate transcripts and graduation requirements. “Your data is what makes AI yours,” Joncas said. “It differentiates your organization’s abilities to do things that other organizations can’t.”

Building the platform was the straightforward part. Getting the university’s data ready for it was not. Few people fully understand the data relationships and rules that have accumulated over decades. “The groups we’re working with have never been asked to define the university through its data and through its processes before,” Joncas said. His team addressed this by recording departmental meetings where staff debated the rules governing their own data and feeding the transcripts into Claude so it could learn the governing logic.

One soon-to-be-released project gives deans access to donor reports filtered by geography and giving history in just minutes, and it took about three months of data preparation. Another project connects Claude to the university’s security infrastructure, which ingests roughly a terabyte of log data daily. “We’re just taking all the data, putting AI in front of it, and getting results in minutes,” Joncas said.

Education
Education

Trusted, responsible AI tools for students and educators, from personalized learning to research assistance.

Read more
“Anthropic looked at us as a partner. The ethical side, the safety, the values, those align with what we want to do within higher ed.”
Jeff Rubin Senior Vice President and Chief Digital Officer, Syracuse University

The outcome

Growing adoption across the institution

On the adoption side, every category of user showed steady growth from October through April, with student peak daily active users up 394%, staff up 214%, and faculty up 146%. Adoption reached the top of the organization as well: 123 of 139 university leadership team members are active users. Ryan Elstad, Senior Director and Architect for the Data and AI team, pointed to the rapid adoption of Claude connectors like Microsoft 365, Confluence, and Jira. The majority of conversations now include file uploads.

On the technical side, the tools are spreading faster than expected. Claude Code saw immediate uptake from both developers and non-developers upon release. One classroom development specialist with no Python experience used it to prototype control system software. “I went by the conference room, and the monitor outside said ‘Claude Code session on writing Extron control system software,’” Joncas recalled. “It had been one week.”

A budget planning officer told Elstad that work that had previously taken hours now took minutes with Claude. “I asked, ‘So did you go home early?’” Elstad said. “His answer was, ‘No, I got more work done.’” Another staff member commented, “I can now make my vision happen,” describing their ability to convey an idea directly rather than waiting for an IT team to implement it.

Looking ahead, the class search and registration project has five more phases planned, and each major project is making the next one faster as departments across the university articulate their data rules for the first time.

For Rubin, the momentum reinforces the original bet: that preparing students to work with AI is as important as any single product the university builds on it. “AI is going to be a life skill,” Rubin said of the university’s decision to push forward with Claude. “When a professor redesigns an exam and scores jump 12 points, when a budget officer finishes in minutes what used to take hours, when a dean pulls a donor report that used to take two weeks; that’s when you know it’s working. AI isn’t just a tool we hand our community, it’s a skill we teach them to use well. That’s what we’re building toward across the university.”

“AI isn’t just a tool we hand our community, it’s a skill we teach them to use well. That’s what we’re building toward across the university.”
Jeff Rubin Senior Vice President and Chief Digital Officer, Syracuse University