Q&A | Claude Enterprise

Why Syracuse University gave Claude to 30,000 students, faculty, and staff

Education
Education

Trusted, responsible AI tools for students and educators, from personalized learning to research assistance.

Read more

Over the past two years, Jeff Rubin, Senior Vice President and Chief Digital Officer at Syracuse University, has led a rollout of Claude to every student, faculty member, and staff member at the university. Syracuse is now launching a new way for students to search for classes. Instead of keyword searches, students can ask questions in natural language and get answers that support and align with the pursuit of their career goals. The system runs on Claude Opus and queries millions of rows of enterprise data in real time.

We talked to Rubin about the class search launch, what he’s learned from redesigning how professors teach, and why he’s optimistic about AI in education.

You’ve been teaching at Syracuse for 30 years. How did you end up leading AI adoption for the whole university?

Jeff Rubin: About five years ago, I started working with the chancellor on a digital transformation strategy. Then, two years ago, I was appointed the university’s inaugural Chief Digital Officer. In this role, I oversee enterprise security, applications, academic computing, research computing, and the newest area: data and AI. As we started building out that strategy, it was clear that AI was central to every one of our endeavors. I’m not sure there’s anything we plan to do where AI doesn’t play a role in some way.

I said early on: we’re not just going to adopt AI. We’re going to equip our people to use AI effectively. That meant giving everyone access to this tool. Just like we do with Microsoft Office or any other operating system.

Why did you choose Claude and Anthropic?

Rubin: What stood out about Anthropic was, first, the quality of the models. But perhaps more importantly, it was mission alignment with higher education. When you look at who Anthropic is, the high ethical standard, the safety, the values—those align with what we want to do. We understand you’re a corporation, but the way you’ve gone about it to date is impressive and distinguishes you in the marketplace.

From the beginning, Anthropic looked at us as a partner, not a customer. That was a big deal, because we believe Syracuse is on the leading edge of implementing AI, and we wanted somebody who would listen to us and align their offerings with our evolving needs.

And they have. My team told Anthropic we needed help with Claude Code quotas at an enterprise scale. There wasn’t a way to set individual spending limits. Within a week, we were in a beta program. And we implemented it immediately. That’s the difference between being viewed as a partner, not a customer.

What’s the biggest thing you’re trying to do with Claude?

Rubin: Fundamentally change pedagogy. The way teachers teach and the way students learn haven’t changed in over a hundred years. Teachers go into the classroom and lecture. Students take notes, maybe on a computer instead of by hand, but it’s still largely the same classroom experience than when I was a student. Then there’s an assessment: projects, reports, exams. That really hasn’t been challenged.

I teach a class with a couple hundred students. Whether there’s 200 or 15, the problem is always reaching every student, where they are. Some students believe the content is moving too fast, some too slow. This project was too easy; this homework was too hard. You can’t individualize it. But AI is going to let you do that.

So what I’m trying to do is have professors lecture, then put out a case study challenge based on the material. As students respond, Claude assesses where each one is and gives tailored feedback. All of that feeds back into learning analytics, so the professor has a real picture of where students stand. And it changes every class. A student might struggle with one topic and excel at the next. That’s the beauty of it.

How’s that going in practice?

Rubin: Let me tell you about a challenge I had and how Claude helped me identify a solution. I created a Claude-based practice exam for my class: 20 multiple-choice questions. I was excited about it. Then I looked at the data and the results were actually bad. Using the AI-generated practice exam was barely moving the needle on scores. Maybe a point above average.

So I went back to some experts at our School of Education, and they basically told me I wasn’t doing it right. Multiple choice wasn’t testing recall. Students were just clicking through answers without really engaging with the material.

So I changed it. I used Claude to redesign the practice exam so students get a term and have to type in a definition. Based on actual words that I said during class, Claude grades their response, tells them what they got right, and where they could be stronger. I just gave the real exam and scored it. Exam scores were 12 points higher than they’ve ever been. And I’ve been teaching this class for a long, long time.

The problem wasn’t the tool. It was how I was using it. And that’s what I mean by changing pedagogy: we have to change how we teach, not just hand our community a new tool.

“As an educational institution, we can either ignore AI, or we can prepare our students to be successful within this new environment and teach our faculty to use it effectively.”
Jeff Rubin Senior Vice President and Chief Digital Officer, Syracuse University

You’re also about to launch a new class search tool powered by Claude. What problem does that solve?

Rubin: The way students search for classes today is broken. It’s keyword-based. If you type “AI,” you get painting classes because the letters A-I are in the word. There’s no way for a student to say, “I’ve taken these classes, and I have this internship, what’s next?” That just wasn’t possible in our current environment.

This week, we launched a system called Clementine that uses Claude Opus 4.6 to query our enterprise data in real time through custom MCPs. Students ask a question in natural language and get an answer that’s specific to their situation. It’s sitting on top of millions of rows of data.

At the end of the day, we’re concerned about career outcomes. This helps ensure they’re taking the right classes aligned to the careers they want to pursue. It gives you information tailored to the individual, not just a list of course numbers with no context and no “why.”

A lot of educators are worried AI is going to harm learning and education. You clearly don’t share that view.

Rubin: I just got off the phone with somebody at a pretty big institution and they are trying to determine whether to adopt AI at all. And I talked to a senior graduating from another university, a computer science student, who told me his school won’t embrace it. And I think: what are they doing to him? What’s he going to do when he graduates?

We can all look at the clickbait of people who are doom and gloom. Or we can talk to psychologists, education PhDs, and people who’ve studied cognitive behavior. When we started talking to that community, we realized there is a real opportunity here. AI is part of our ecosystem now. We have to learn to work with it.

That doesn’t mean there aren’t risks. There are real concerns, and we need guidelines and guardrails. But as an educational institution, we can either ignore it, which is what a lot of institutions are doing, or we can prepare our students to be successful within this new environment and teach our faculty to use it effectively. Because AI is going to be a life skill. Not just a career skill. A life skill.

A lot of people in education are concerned about AI being used for cheating. How do you address that argument?

Rubin: If you just give a written assignment, “write me a paper on this aspect of World War II,” you are begging for people to use AI to answer it. I don’t mean that as a criticism. We have to show faculty how to change assessment in the age of AI. That’s where our educational series comes in, and I’ve done it in my own classes. It works.

We also created Communities of Practice: open forums where any faculty or staff can come talk about cheating, mental health, sustainability, or whatever concerns them about AI. We have psychologists, education researchers, and technologists. Their charge is to help us create guidance and inform the community.

One of our biggest detractors, someone who was genuinely worried that this would ruin education, recently sent us a note saying she’s excited about the future. I think it’s because she was heard. She realized this is as much about educating her as it is about educating the students. People are so focused on the students, they’re forgetting: we’ve got to educate the educators.

Cheating is not new. It’s been around as long as education. I don’t think we should teach to the group that wants to cheat. We should teach to the students who want to learn. And for those students, AI means they can learn even more, faster. One of our budget planning officers told my team that what used to take him hours, he now does in minutes with Claude. My colleague asked him if he had gone home early. He said no. He got more work done.

What’s next for Syracuse?

Rubin: Claude Code is the number one request we get from our community every single day. We just turned it on for our IT staff as a pilot, and the uptake has been immediate. We’re working with Anthropic on a consumption-based licensing model so the entire university can use whatever Anthropic releases, without having to renegotiate each time something new comes out.

And it’s not just developers using it. One of our classroom development people, who doesn’t know Python, shut his conference room door and started a Claude Code session to prototype control system software. It had been one week since we turned it on. That’s the kind of thing that makes you think: ‘Okay, this is real.’

When I grew up in the late ’70s and ’80s, I had an encyclopedia. That was it. That was the boundary of what you could know about an aardvark or anything else. Then you got Google, Wikipedia, and now AI. In my household, my boys are 20 and 18, and I don’t allow the words “I don’t know” anymore. There’s no reason not to know. You have access to so much more than any previous generation ever had, and I think that’s an incredible thing.

Claude Code

Anthropic's agentic coding tool. Claude Code understands your codebase, edits files, runs commands, and helps you ship faster.

Read more
“From the beginning, Anthropic looked at us as a partner, not a customer.”
Jeff Rubin Senior Vice President and Chief Digital Officer, Syracuse University