Case study | Claude Platform
Tabnine solves developers’ pain points and enhances productivity with Claude
Tabnine, an AI coding assistant, uses Claude to provide explanations, suggestions, and code generation to over 1 million developers every month, while maintaining high customer privacy standards.
With Claude, Tabnine:
- Handles hundreds of thousands of messages per hour, delivering answers up to 50% faster than other models
- Helps with compliance and assures customers their data is safe by using Claude in Amazon Bedrock
- Saw a 20% increase in free-to-paid user conversions
Tabnine helps developers with tasks like debugging and decrypting API documentation. Brandon Jung, VP of Ecosystem, says, “Think of it as delivering the right suggestion at the right time in the right place. It can help you write, explain, and test code.”
Claude’s versatility allows Tabnine to support developers across various aspects of the software development lifecycle. In addition to helping them understand the codebase they’re working with, Tabnine handles tedious tasks like test generation, refactoring, and migrating code to new versions or languages.
Claude’s security and performance meet Tabnine’s high standards
Tabnine prioritizes privacy, security, and personalization. Initially, it used a proprietary in-house LLM, but that was a temporary measure. To improve the developer experience, they searched for a more sophisticated LLM, leading them to Claude.
During evaluation, Jung says the team was impressed by Claude 3.5 Sonnet’s quality of code explanations and accuracy in code completion. Claude also excelled in test generation, covering ticky edge cases buried deep in the code. After evaluating competitors, they found that Claude delivered superior performance in real-world developer scenarios.
But it was Claude’s security posture that sealed the deal. Tabnine has strict criteria around safeguarding customer’ data when evaluating LLMs – a must for users in regulated industries and the EU. Access to Claude in Amazon Bedrock was also key. This enables Tabnine to comply with customers’ security practices, and partnering with a trusted infrastructure provider gives customers additional peace of mind.
Higher conversion rates and lower churn since adding Claude
Tabnine has enhanced the value it delivers to individual developers and engineering organizations by integrating Claude. They measure Claude’s impact through real-world usage data, like generating summaries of code or documentation, which is 50% faster than other models they’ve tested.
Tabnine has seen a 20% increase in free-to-paid user conversions since integrating Claude, as well as a 20-30% decrease in monthly customer churn. Customers have shared stories with Jung and his team about Tabnine’s impact, calling it best-in-class. In fact, once they see the value in the context of coding, they often expand usage into customer service and internal knowledge management, making Tabnine “stickier” within organizations.
Tabnine’s vision for AI in software development
Tabnine envisions a future where development teams use multiple specialized AI models for different coding tasks. They aim to be the intelligent interface orchestrating these models, with Claude playing a central role. Jung predicts, “In a year, big banks and large companies will have 10+ different specialized Claude models.”
Tabnine is excited about using Claude for various development process aspects, from code generation to documentation. They’re particularly interested in exploring Claude’s latest capabilities, such as its enhanced performance in understanding and generating code. With Claude, Tabnine is at the forefront of AI-assisted software development, driving innovation in how developers and teams interact with AI to build better software more efficiently.
