Voice of the CEO

TAMKO puts AI to work on its biggest manufacturing problems with Claude

TAMKO Building Products has made asphalt roofing shingles for 82 years, mostly for homes, from its headquarters in Galena, Kansas, and plants across the country. Since January, active Claude users at TAMKO have grown from 26 to 503, more than half the company. Chairman and CEO David Humphreys talked with us about the production line that convinced him to go big on AI, why the real value is in improving how the plants run rather than in office tasks, and the data work that was necessary to let Claude see across every plant.

With AI and Claude, TAMKO:

  • Cut restarts on a key production line by 95%, avoiding about $60 million in new plant capital
  • Gained 5 points of uptime across its roofing lines in 12 months, without extraordinary capital or added maintenance staffing
  • Grew from 26 to 503 active Claude users this year, after a test group of 10 moved its daily work to Claude within weeks
  • Connected Claude to SAP, Salesforce, plant historians, and 47,000 documents through six enterprise MCP integrations, so Claude sees only what each employee can already see

Anthropic: A roofing manufacturer isn’t the first company people think of when it comes to AI. Where did this start for you?

David Humphreys, TAMKO: It started long before AI. For decades, TAMKO’s culture has been built on the quality teachings of W. Edwards Deming and on Six Sigma. The idea behind both is simple: in manufacturing, variation is the enemy, and data is how you fight it. A line that runs the same way every day makes a good product at a good cost, and a line that drifts doesn’t.

So we didn’t see generative AI as something separate from how we already run the company. In 2022, we set ourselves a goal of plant processes that largely run themselves: you start a process, and it adjusts and corrects itself toward its target. We had years of data and the discipline to use it, but we were missing an engine that could make sense of such complex data. When I saw what large language models could do in early 2024, I knew that was the missing piece. It’s the most powerful tool for fighting variation we’ve ever had.

Was there a moment when you knew this was going to work?

Humphreys: Yes, at our plant in Columbus, Kansas. That plant makes the polyester mat that reinforces our high-end shingles. It melts polyester pellets, pushes them out as thousands of fine filaments, and lays them into a sheet. When a filament breaks, the line must stop and restart. In the winter of 2023 to 2024, we were running as many as 130 restarts a day. It was the most persistent problem in that plant’s history.

The answer was buried in information no one had time to read together: years of process data, engineering drawings, equipment models, and operating manuals, many of them in Italian, because an Italian company built the plant. So, the team gave all of it to AI and changed the question they were asking. We had always found one problem, fixed it, and moved to the next.

This time we asked: what should we do? What are the best settings for this whole line, and what are we missing? Then our people took the best ideas to the floor and did the hard work: optimizing production settings, installing new equipment, and adding automated controls.

AI showed us what we had been missing. For example, we had been watching extrusion pressure in the line, and it turned out pressure was really an analog for polyester characteristics and other key factors. This year, Claude went a step further and found that a pump we already owned could act as a real-time gauge of polyester viscosity, which gives us about an hour of warning before a break.

Today that line runs at 95 percent uptime and faster than before, and restarts have dropped to about one for every 1.2 million square feet of mat. We were running out of capacity there and had planned to build another plant. We don’t need to now, which avoids about $60 million of capital. And AI didn’t replace the people who know that line. Our people made the changes. AI did the heavy lifting of figuring out what to change.

Once you went through a pivotal moment with AI, how did you decide where to point to next?

Humphreys: Columbus taught us that the real value of AI is in improving the processes that run our business, not in office productivity. If you’re using AI mostly to write emails and summarize reports, you’re leaving money on the table. So, we picked four business levers with the biggest payback: reliability, inventory, R&D, and pricing.

Reliability comes first, because every point of uptime on one of our roofing lines is worth about a million dollars a year when we’re sold out. We improved five points in the last twelve months, without extraordinary capital or a meaningful change in maintenance staffing. For example, Claude reads our process data along with the notes operators and technicians type up during each shift, sorts out which alarms actually matter, and gives each plant leader the top three issues every morning instead of making them dig. It also worked out how long each equipment component typically lasts before it fails, something we had wanted for years, in about 24 hours. Outside help would have taken months.

Inventory is the second lever. For example, Claude helped us set smarter reorder points for raw materials than our ERP system could, which cut inventory by $2.5 million in our pilot group, with $5 to $6 million more expected. For maintenance parts, a problem we had tried to solve for more than 50 years, our people analyzed 61,000 part numbers across every plant to find duplicates and items we no longer need. Non-programmers are now building their own tools to move parts between plants and cancel orders we don’t need.

In R&D, Claude acts as a thought partner. When we developed HailGuard, our newest shingle, the team considered two and a half times as many raw materials as it did for the product it replaces, tested 50 percent more formulations, and cut the development cycle in half. Pricing is where we’re headed next.

How did you bring people along, from the plant floor to the lab?

Humphreys: We treated it as a team sport from the start, because our people range from high school graduates running production crews to people with advanced degrees, and we needed all of them. In January 2025, our manufacturing VP gave a simple mandate: use it ten times a day and get used to it. That July we held our first virtual AI Summit, with 16 of our own people presenting real use cases and more than 200 employees dialed in. Every summit asks the same three questions: what was the business problem, how did we apply AI, and what was the value? We’ve run five, and the most recent was our first to feature agents doing real work.

Late last year, we gave Claude to a test group of ten people, and within weeks they had moved nearly all of their daily work to it, so we rolled Claude out company-wide in January. Some people on the floor were nervous about it at first, but now they see how much easier it makes their jobs. I’ve never had so little resistance to a new thing in my life.

The hardest habit to change is how we were all taught to look things up. We learned the card catalog method: go to the library, find the books, take notes, write the outline. With AI, you hand that work to an intern and tell them where to look. The bigger shift is letting AI tell you what to do, instead of assuming you already know.

We also rewarded the people who led the way. I like to say the prize for winning the pie-eating contest is more pie. Columbus had an assistant general manager who was part of that breakthrough, so I took him out of the plant and made him our evangelist. Today he’s leading our AI Operations Task Force, going plant by plant to show people how it’s done.

“Our people made the changes. AI did the heavy lifting of figuring out what to change.”
David Humphreys Chairman and CEO, TAMKO

Beyond the people, what structure did you put in place to make it stick?

Humphreys: We gave AI real owners, the same way we would any other operational priority. An AI Architect inside IT builds and secures the connections to our systems, and an executive steering committee meets monthly to make sure we spend first on the work with the biggest payback. Our Six Sigma black belts, mostly quantitative people, became AI and Six Sigma leads, because they were the best equipped to drive it, and the AI Operations Task Force works with engineers and operators plant by plant.

Training runs from two hours for the basics to about 40 hours for people building with Claude Code, with lunch and learns every two weeks and a monthly session for our most advanced users.

What’s the practical first step you’d recommend?

Humphreys: Data. Because AI is only as useful as what it can see. We connected Claude to SAP, Salesforce, the systems that record sensor data from our plants, and the SharePoint libraries that hold our manuals and procedures, using the Model Context Protocol and Retrieval Augmented Generation. Behind that sits a single knowledge base across every plant, with about 350,000 sensor tags and 47,000 documents. It’s secure by design, so Claude can only see what the employee using it can already see.

We first built those connections one plant at a time, and it became clear that would take too long, because our plants have so much in common. So we built six shared connections for the whole company instead. When AI knows your plants, you stop telling it what to do. It starts telling you.

With all of that in place, how do you know it’s actually paying off?

Humphreys: It shows up in the plants and on the balance sheet: a plant we don’t have to build, five more points of uptime, millions of dollars out of inventory, and a new shingle developed in half the time. We’ve also retired three software tools whose work Claude now does.

We compete against companies many times our size, and we’ve stayed competitive because we’ve used automation and data for 25 or 30 years. This is how we keep competing with scale. Claude lets us analyze complexity in our manufacturing systems that would have taken many people years of work, if we could have done it at all.

What is your advice to other CEOs?

Humphreys: Commit to it, burn the ships, and don’t look back. Put dedicated people on it, connect your data first, and aim it at your most important problems. Don’t automate a bad process; fix the process first. Celebrate the wins loudly and share what works between teams. Then train people, build their trust, and teach Claude the specifics of your business, because that’s when it stops being a lookup tool and starts telling you how to run.

“Commit to it, burn the ships, and don’t look back. Put dedicated people on it, connect your data first, and aim it at your most important problems. Don’t automate a bad process; fix the process first. Celebrate the wins loudly and share what works between teams.”
David Humphreys Chairman and CEO, TAMKO