Case study | Claude Platform

How Tasklet built 24/7 business automation with Claude

Industry:
Software
Company size:
Startup
Product:
Claude Platform
Location:
North America

450,000 agent actions per day

executed across thousands of customer agents

160% revenue growth

month-over-month

Most workflow automation tools require users to think like programmers: map every branch, handle every edge case, start over when something unexpected happens. Productivity startup Tasklet takes a different approach. Users describe what they want an agent to do and the agent reasons through how to get it done. And because everything runs in the cloud, the agents keep working 24x7 even when you close your laptop.

With Claude, Tasklet achieved:

  • 160% month-over-month revenue growth, reaching over $2.5M ARR within five months of launch
  • 450,000 agent actions executed per day across all customer agents
  • 2,000 new agents created daily by users automating everything from email triage to revenue reconciliation
  • The ability to connect to any SaaS product or API via 3,000+ pre-built integrations, MCP, browser use, and an AI-powered feature that dynamically creates API connectors to new services
  • A five-engineer team shipping production code 4+ times per day, supported by Claude Code

The challenge

From email triggers to a general-purpose agent

Tasklet grew out of Shortwave, an AI-powered email client the same team started building in 2022. Shortwave users kept asking for one thing: “Can the AI just run automatically?” They wanted their inbox to trigger a HubSpot update, a Notion edit, or a Slack message, without having to open a chat window every time.

The team started building that, then realized the idea was bigger than email. If an agent could trigger on inbox events, it could trigger on anything: webhooks, schedules, RSS feeds, form submissions. And if it was running unattended in the cloud, it didn’t need to live inside an email client at all. In June 2025 the team started writing Tasklet from scratch. By July they had their first paying customers, and by October they launched publicly.

By the time the team started on Tasklet, they had years of production experience with every major model family. What they found was that most models handle single-turn questions well. The gap shows up when the task requires iteration.

450,000

agent actions executed per day

The solution

Selecting Claude for multi-step reasoning

When the team started building Tasklet, they made a deliberate architectural choice: let the model reason through the workflow rather than constraining it with predefined logic. “What if the workflow goes away and you just let the agent reason about what to do?” said Andrew Lee, Tasklet’s CEO and a co-founder of Firebase. “The argument in the past was that this approach isn’t reliable enough because the models aren’t smart enough. But the models are smart enough now.”

“For tasks where it’s not just one question and one response, but where you need to call a tool, think, and iterate, the other models get off track after a few iterations,” Lee said. “Claude can just iterate a lot longer at a high quality level.”

That difference compounds in practice. A Tasklet agent might make dozens or hundreds of tool calls to complete a single task: reading an email, looking up a contact in a CRM, drafting a reply, checking a calendar, updating a spreadsheet. A small reliability gap at each step becomes a large success-rate gap over a full workflow.

Every LLM call in Tasklet’s product goes to a Claude model. Users working on standard business workflows use Claude Sonnet 4.6; those tackling complex, multi-step reasoning can step up to Claude Opus 4.6 with extended thinking. The team found Claude particularly reliable in unattended operation: taking careful, considered actions when uncertain. “Safety and reliability matter a lot when agents are running autonomously without human oversight,” Lee noted.

Introducing Claude Opus 4.6
Introducing Claude Opus 4.6

We’re upgrading our smartest model. The new Claude Opus 4.6 improves on its predecessor’s coding skills. It plans more carefully, sustains agentic tasks for longer, and features a 1M token context window.

The outcome

The outcome: Connected agents that run overnight

Every Tasklet agent is a long-lived Claude conversation built around three core capabilities. Connections give it reach: 3,000+ pre-built integrations, plus the ability to have Claude read API documentation on the fly and construct a working connector for any HTTP service. Triggers give it autonomy: the agent fires automatically on a schedule or in response to events like a new email, a webhook, or a calendar entry. And computer use gives it a fallback: when no API exists, Claude spins up a browser in a cloud VM and navigates the web interface directly.

That last capability, along with the recently launched Instant Apps feature, is where Lee sees Claude’s latest models pulling furthest ahead. Instant Apps lets agents generate live, interactive web applications on the fly, connected to the user’s real data. A user can ask for a marketing dashboard and get one built in minutes, wired directly to their real accounts. The feature relies on Claude’s code generation capabilities to produce functional UI rather than static output, something Lee says wasn’t possible with earlier models.

The Tasklet team also uses Claude Code for all internal development. With five engineers, the team has shipped major architectural releases roughly every three weeks since launch. “It’s amazing what we can do with five engineers and Claude Code,” Lee said.

Five months in, Tasklet is growing revenue 160% month over month. Customer agents are executing 450,000 tool calls per day, and users are creating roughly 2,000 new agents daily. Use cases include intelligent email triage, revenue reconciliation across tools like Stripe and Ramp, multi-source research, deal desk pipelines, and competitor monitoring. One customer built an entire multi-agent venture capital firm back-office system in under a week.

What stands out in customer feedback is speed to value. Users report working automations in minutes, not the days or weeks a traditional workflow build would take.

Tasklet’s roadmap is shaped by the same bet that started the company: every model improvement from Anthropic makes the product better without a rewrite. Near-term work includes team workspaces, shared agents, and faster & cheaper computer use. The longer-term vision is what Lee calls the “Cloud Agent OS”: a primary workspace where business users consume other software through agents rather than switching between interfaces.

“2025 was the year of coding agents,” Lee said. “We think 2026 will be the year of general purpose knowledge work agents.”

Claude Platform
Claude Platform

Use the Claude API to create new user experiences, products, and ways to work with the most advanced AI models on the market.

Read more
“Claude can just iterate a lot longer at a high quality level.”
Andrew Lee CEO, Tasklet