TELUS, a leading communications technology company headquartered in Canada, is empowering team members by integrating Claude into everyday workflows — unleashing unprecedented levels of experimentation, creativity and productivity across the organization.
“In just a couple of years, we’ve transformed how 57,000 team members work — with teams creating over 13,000 custom AI solutions and engineering shipping code 30% faster. Our partnership with Anthropic has been invaluable. Their commitment to building reliable, ethical AI aligns perfectly with our vision for democratizing AI access while maintaining trust and safety,” said Jaime Tatis, Chief AI Officer, TELUS.
Key AI results at TELUS:
- 13,000+ custom AI solutions created by team members across all departments
- 57,000 team members actively using generative AI to boost their work
- Time savings of 40 minutes per AI interaction by completing work faster, with 500,000+ hours saved to date
- 47 large-scale GenAI solutions that have already driven over $90 million in benefits to-date
- Engineering teams are shipping code 30% faster
Solving the enterprise complexity challenge
As a company serving 20 million global customers across telecommunications, healthcare, agriculture, security and digital solutions, TELUS operates in a complex ecosystem of hundreds of specialized and vastly different technology systems. This fragmentation initially created barriers to innovation and collaboration.
“Imagine trying to orchestrate a symphony where each musician speaks a different language,” explained Justin Watts, Distinguished Engineer at TELUS. “Before generative AI, connecting these systems required complex custom integrations that were prohibitively expensive and time-consuming. AI now serves as a universal translator between systems, understanding their different languages and creating connections that weren’t possible before. This breakthrough has eliminated silos, transforming how our teams collaborate and share information.”
Building Fuel iX
Rather than simply adopting publicly-available AI tools when GenAI first came to market, TELUS built Fuel iX — a proprietary generative AI platform that has become the backbone of the company’s AI transformation. Fuel iX was designed with a “choice-first” philosophy, providing a secure and flexible environment for team members to access and leverage the choice of cutting-edge AI models for different tasks, including Claude models developed by Anthropic.
“When TELUS gave our team access to multiple AI models through Fuel iX, Claude became the overwhelming choice,” said Watts. “The platform processes 100 billion tokens monthly, and Claude is the preferred model for some of our most complex and creative tasks.”
Fuel iX’s internal success was so remarkable that TELUS made it available to customers as well. TELUS’s GenAI Customer Support tool, powered by Fuel iX, became the world’s first to achieve ISO 31700-1 Privacy by Design certification, reflecting TELUS’ commitment to building AI solutions that prioritize data protection and user trust from the ground up.
Why TELUS chose Claude to power innovation
Claude’s appeal came from its seamless integration into existing workflows and its strong instruction-following capabilities. Developers could use Claude within their preferred tools like GitHub Copilot, Cline and VS Code. “Developers don’t want to abandon the tools they already love and switch to something completely new. Claude enhances these existing tools, making them more powerful without disrupting the creative process,” Watts explained.
As a global leader in the ethical and human-centric use of AI, TELUS is proud to partner with other organizations that approach technology with a similar philosophy. Like TELUS, Anthropic understands that success can only be achieved by embedding responsibility into data architecture, governance, and workflows. Earlier this year, both TELUS and Anthropic were among the first in the world to submit to the Hiroshima AI Process (HAIP) Reporting Framework, sharing proven approaches and best practices for safe and trustworthy AI development in alignment with the G7 AI Code of Conduct.
From code assistance to custom AI solutions
TELUS’ Claude implementation spans two key dimensions. Developers use Claude through tools like GitHub Copilot, Cline and Claude Code for software development, while team members across every department create custom AI solutions tailored for their specific needs through Fuel iX.
The results have been remarkable. Team members have built tailored AI solutions for accessing HR policies, real-time translation, brand guidelines and conversation coaches.
This scale of grassroots innovation is powered in part by Model Context Protocol (MCP), which Watts described as “the most transformative technology to impact TELUS in decades.” MCP enables Claude to connect previously incompatible business systems, eliminating the complex integration work that would have made these team-built solutions impossible.
Transforming how team members work and innovate
Claude has turned TELUS’ “everyone should be a builder” philosophy from aspiration into reality. Previously, team members with breakthrough ideas often faced technical barriers that needed months of support from development teams. Now, innovation happens in real time.
With AI, engineering teams are shipping code 30% faster, removing bottlenecks from development to planning and resource allocation. Meanwhile, team members across the company are building their own AI solutions that drive business results and improve the customer experience. Senior leaders who haven’t written code in decades are now creating Slack applications that streamline daily operations—some even include dad jokes.
Watts shared, “This democratized access to AI creates a ripple effect: when every team member can be an innovator, our customers greatly benefit from improved products and services.”
Building the future of enterprise AI
As TELUS expands Claude’s integration into operational areas like finance, planning and program management, it remains guided by a commitment to responsible innovation, which includes deliberately choosing partners aligned with these ethical standards.
“We’re rooting for Anthropic because we believe responsible AI development must win out in the market,” said Watts. This commitment extends beyond its own operations. TELUS is actively shaping Canada’s AI future and driving nationwide adoption by empowering businesses of all sizes with Fuel iX – a safe, secure and flexible solution offering access to cutting-edge models like Claude to unlock their AI potential.
Looking ahead, TELUS envisions Claude enabling seamless information flow across their complex organization, creating unprecedented opportunities for collaboration and empowering team members to be more productive and find new, innovative ways to solve business challenges. With 13,000 custom AI solutions already deployed and growing, the vision is to create a workforce where AI amplifies human creativity at every level, proving that large organizations can embrace transformative technology without compromising on their fundamental values.
