Case study | Claude Platform

Thomson Reuters enhances tax guidance with Claude in Amazon Bedrock

Try Claude
Contact sales
Industry:
Legal
Company size:
Large
Product:
Claude Platform
Partner:
AWS
Location:
North America
3,000+
subject matter experts' knowledge delivered
150 years
of authoritative content leveraged

Read more
Next

Video caption
Next

Read more
Next

Video caption
Next

Prev
Next

Thomson Reuters uses Claude in Amazon Bedrock as part of its strategy to power their AI platform, CoCounsel, helping legal and tax professionals synthesize expert knowledge and deliver comprehensive advice to clients.

With Claude, Thomson Reuters:

  • Powers AI features that deliver expertise from 3,000+ subject matter experts to users across all domains
  • Built a comprehensive Retrieval-Augmented Generation (RAG) architecture for tax and legal analysis
  • Processes complex contracts and tax documents by deploying a secure, extensive, and reliable AWS Global Cloud Infrastructure
  • Maintains rigorous accuracy through expert validation
  • Implements prompt caching for efficient processing

Building AI solutions that exceed professional standards

Thomson Reuters needed an AI solution to leverage their vast professional knowledge base while meeting strict accuracy and reliability requirements. They needed technology to maintain their high standards while making expert knowledge more accessible—empowering users to better discover subject matter expertise from 3,000 domain experts and over 150 years of authoritative content.

"We combine real expert human knowledge with advanced technology," said Joel Hron, CTO at Thomson Reuters. "We have experts across many different domains generating content and workflows. For us, AI is a tool to facilitate the distribution of that expertise through our software."

Choosing Claude in Amazon Bedrock for enterprise AI

After extensive evaluation against automated and human expert benchmarks, Thomson Reuters selected Claude. Their choice to deploy Claude in Amazon Bedrock emerged from three key factors:

To start, Anthropic's focus on safety aligned with their values. Hron said, "What drew me to Anthropic early on was their stance on safety and ethics—that really aligned with our core ideologies."

In addition, Claude consistently met their rigorous standards. Hron explained, "The risk of providing wrong advice is substantial, so our quality thresholds are extraordinarily high. The partnership with Anthropic has been exceptional—their guidance and support have helped our engineering teams maximize the models."

Finally, deploying Claude in Amazon Bedrock provided significant enterprise advantages. Amazon Bedrock enables Thomson Reuters to rapidly test and deploy new Claude models while maintaining strict security standards. Hron noted, "The continuity of services for our engineering teams is helpful—they can leverage data easily and use existing AWS playbooks. From a security and governance standpoint, it allows us to be more transparent with customers about how we're controlling AI."

The integration with Amazon Bedrock also streamlined development. Hron shares, "We're a very close partner of AWS as well, so leveraging that partnership has been a helpful synergy for us." Their engineering teams can now test new models and features quickly, with Bedrock providing the robust security infrastructure needed for sensitive professional data. "Amazon Bedrock lets us test new models the day they're released. It's essential to our development process."

Amazon Bedrock's enterprise-grade infrastructure enabled Thomson Reuters to build a consistent technology stack, supporting rapid AI innovation while maintaining the strict governance their professional customers require.

How Claude transforms professional analysis

After selecting Claude in Amazon Bedrock, Thomson Reuters developed a comprehensive AI architecture to serve their diverse professional users. They strategically deployed different Claude models across their product suite, using Claude 3 Haiku for rapid processing and Claude 3.5 Sonnet for more complex analysis. "We've been able to leverage a number of Claude's features, such as prompt caching, for features we've been deploying," explained Hron.

Making expert knowledge more accessible

By integrating Claude in Amazon Bedrock, Thomson Reuters helps professionals deliver higher quality work more efficiently. Hron explained, "There's tremendous value in giving professionals multiple sides and perspectives of complex problems. We're not just providing faster information access—we're delivering a more complete and comprehensive view of all sides of an issue."

For tax professionals, this means understanding multiple perspectives on complex issues. For lawyers, it means having deeper insights for contract negotiations and legal strategy. This comprehensive analysis helps professionals make better decisions for their clients."

The impact of these AI solutions is already evident across Thomson Reuters' customer base. Greg Siskind, Founder of Siskind Susser PC, describes CoCounsel as "Outstanding... It's like having an associate lawyer ready to take on an endless number of delegated tasks and deliver it all in minutes."

For many firms, the efficiency gains are transformative. "From a time-saving perspective, I can easily see it cutting the time in half, maybe even more," notes Pete Mayolo, Owner and President of Mayolo and Associates. Colin Calvert, Partner at Fisher Phillips, adds that "CoCounsel will become a foundational tool for our firm. Its efficiency is staggering and frees up more of my time to focus on higher-level, more strategic work."

Advancing the future of professional services

Thomson Reuters continues expanding their use of Claude, exploring agent frameworks for complex tax workflows and computer vision capabilities to help their editorial teams curate content more efficiently. The recent acquisition of Materia AI will help drive these innovations by bringing agentic AI to CoCounsel for the Tax, Audit, and Accounting customers.

"We've been vocal about our AI investment as a strategic part of our products going forward," said Hron. "Our editorial workforce spends significant time building and curating content—we see tremendous potential to accelerate these processes with Anthropic’s computer vision and tool use capabilities."

Thomson Reuters aims to fundamentally transform how legal and tax professionals work by combining Claude's capabilities with their deep domain expertise. Their vision focuses on automating routine tasks while enhancing professionals' ability to deliver strategic insights. Through their ongoing partnership with Anthropic and AWS, they continue pushing the boundaries of what's possible in professional services.

Next

Video caption
Next

Prev
Next