Q&A | Claude Cowork

Thomson Reuters CTO on piloting Cowork with Claude Enterprise

Case Study: Thomson Reuters
Case Study: Thomson Reuters

Thomson Reuters uses Claude in Amazon Bedrock as part of its strategy to power its legal AI platform, CoCounsel.

Read more
Cowork
Cowork

Give Claude access to your local files and let it complete tasks autonomously. Agentic capabilities for non-technical knowledge work.

Read more

Thomson Reuters builds the software and research tools that legal, tax, accounting, and compliance professionals rely on. The company’s AI-powered platform, CoCounsel, recently crossed one million users, making it one of the most widely adopted AI tools in professional services.

Internally, Thomson Reuters has added Claude Enterprise as a core AI capability for its teams. More recently, the company began piloting Cowork to explore how agentic AI can support everyday enterprise workflows across documents, spreadsheets, and internal processes.

Joel Hron, CTO of Thomson Reuters, sat down with Anthropic to discuss how the company is approaching Claude Enterprise, what they are learning from piloting Cowork, and how large enterprises can roll out these systems responsibly. The following conversation has been edited for length and clarity.

Anthropic: How did Thomson Reuters first start using Cowork? Was it adopted top-down or did individuals start experimenting on their own?

Joel Hron: We’ve been strong believers in Claude Enterprise. It gives us the security posture, administrative controls, and reliability you need in a global enterprise environment.

When Cowork became available in early access, we saw it as a natural extension of that investment. Rather than pushing it enterprise-wide immediately, we piloted it with a small group of employees who were already sophisticated Claude users. That gave us a controlled way to evaluate how agentic workflows perform against real enterprise tasks.

From the start, we connected it to real systems like Microsoft 365 so teams could work against live documents and spreadsheets, not sandbox examples. For us, the question was not whether it was interesting. It was whether it delivered value under real conditions.

Anthropic: You’ve said that a portion of your Claude usage comes from non-developers. Is Cowork influencing that?

Joel Hron: Claude Enterprise already enabled strong adoption beyond engineering. We have seen product, operations, and business teams using it heavily.

What Cowork adds is structured workflow capability. Non-developers can now move further into automation and light prototyping using the documents and data they already work with every day.

For example, a product manager can describe a workflow, attach relevant files, and generate a first-draft structure or analysis that the broader team can review. That shortens the distance between idea and execution.

We are still in pilot mode, but the early signals are strong.

Anthropic: Walk us through a specific Cowork workflow that’s become part of a team’s regular routine at Thomson Reuters. What do they give Claude as input, what comes out, and how much of the output is usable versus needing rework?

Joel Hron: A good example is product analytics around NPS data.

The inputs are straightforward: an Excel file with survey scores and written feedback, along with a clear prompt such as, “Compare performance across quarters, identify major themes in the comments, highlight what is changing, and draft a summary for a leadership readout.”

Cowork can analyze the structured data and synthesize qualitative feedback into themes tied to what the numbers show. The output is a structured analysis and draft narrative that can be shaped into a memo or presentation.

It is not publish-without-review. Teams validate the numbers and refine the narrative. But instead of spending hours manually stitching together spreadsheets and comments, they begin with a reviewable draft and focus their time on judgment and interpretation.

That shift is important. The human role does not disappear. It moves up the stack.

Anthropic: Are there tasks that teams at Thomson Reuters have stopped doing manually since adopting Cowork?

Joel Hron: We think about this less as a replacement and more as a shift in where humans spend judgment. Cowork helps teams do work at a scale that was hard to justify before. For example, teams producing survey-based insights can now tailor analyses and client-ready materials to different audiences far more efficiently.

That used to be manual, which limited how many tailored outputs you could produce. Now, Cowork can help parallelize the effort. The human role becomes validation, refinement, and decision-making. Not repetitive rework. We’re starting to experience these shifts in our engineering processes with Claude Code—and Cowork has the potential to drive a similar change in various other aspects of our business.

Anthropic: Thomson Reuters has a deep focus on trust, IP protection, and accuracy. How does Cowork fit within those requirements? Are there specific guardrails you’ve put in place?

Joel Hron: Trust is foundational for us. That is true in our customer-facing products, and it is true internally.

Claude Enterprise gave us confidence in areas like data isolation, security controls, and administrative oversight. With Cowork, we approached it the same way we approach any significant capability: structured evaluation, limited rollout, and clear governance expectations.

We reinforce least-privilege access through approved connectors, strong data handling standards, and human validation for consequential outputs. We also maintain an active partnership with Anthropic, providing enterprise feedback and collaborating on readiness for environments like ours.

Governance is not an afterthought. It is part of adoption.

Anthropic: What’s surprised you most about how people at Thomson Reuters have used Cowork?

Joel Hron: One surprise has been how strong Cowork is with everyday enterprise files, especially spreadsheets and presentations. What we have seen is that Cowork’s ability to analyze, transform, and generate outputs in those formats is extremely impressive, even early on.

We have had people who were skeptical at first. Then a couple hours later they come back and say, “I’m converted.” In an enterprise environment, that kind of credibility is earned through real workflows, not demos.

Anthropic: Where do you see the most untapped potential for Cowork at Thomson Reuters?

Joel Hron: The biggest untapped potential is moving from person-by-person learning to reusable internal capabilities. So far, we have let individuals and teams build skills organically, prove value, and share within their groups. The next step is to systematize it: shared plugins, standard workflows for common tasks, and a way to distribute “how we work” patterns across the enterprise.

In engineering, we have norms like code review and shared practices. We think the same idea applies here. Teams develop strong patterns for using Cowork, and we create lightweight mechanisms, so the best approaches spread quickly and safely.

Anthropic: What advice would you give to another large enterprise thinking about rolling out Cowork?

Joel Hron: A few lessons stand out.

First, start with a focused group of capable early adopters. Let them pressure-test real workflows.

Second, pick meaningful use cases. Trust builds when the system proves itself on consequential tasks.

Third, treat governance as an enabler. Clear guardrails, approved connectors, and explicit expectations around human validation allow you to move faster, not slower.

And finally, measure value beyond time savings. Some of the most important gains come from enabling higher-quality work and new workflows that were previously impractical.

“Cowork helps teams do work at a scale that was hard to justify before. The human role becomes validation, refinement, and decision-making. Not repetitive rework.”
Joel Hron, CTO Thomson Reuters