Tidio empowers e-commerce businesses to resolve up to 90% of customer inquiries automatically using their Claude-powered Lyro AI agent.
With Claude, Tidio:
- Achieved 71% automation of Tidio’s own customer support across live chat and email channels
- Grew Lyro adoption by 700% in just one year
- Resolved over 2 million customer conversations through AI automation
- Offers a risk-free guarantee: below 50% automation rate, customers pay nothing
How Tidio tackled repetitive customer support questions
Tidio, founded in 2015, started as a live chat solution but evolved into a comprehensive customer service platform focused on e-commerce. As they scaled, they observed support teams spent enormous time answering the same questions.
“Live chat is used when customers feel the issue is easy—like login problems, system bugs, or discount code failures,” explained Marcin Gwizdała, CTO at Tidio. These inquiries required quick responses and consumed valuable agent time.
They faced different challenges for email support. Gwizdała noted, “In e-commerce, customers mostly ask about issues requiring action. ‘I want to return, what should I do?’” These interactions demanded deeper understanding and often needed to trigger specific business processes.
Why Tidio selected Claude to power their AI agent
When evaluating AI models, Tidio found Claude stood apart for several critical reasons:
“ChatGPT wasn’t a good solution for us. We needed something more sophisticated and developer-friendly that we could integrate into our system. Then we found Claude and fell in love,” said Tytus Gołas, CEO of Tidio. “We loved the quality, design, and attention to building a solution for SaaS creators.”
When selecting an AI partner, Tidio’s main concerns were safety and reliability. “Claude consistently follows instructions and adheres to prompts better than alternatives we tested,” explained Gwizdała. “Its built-in safety guardrails make it extremely difficult to jailbreak, and with our additional security layers, we’re confident our Lyro agent won’t generate harmful or inappropriate responses to customers.”
Claude’s capabilities have helped Tidio stand out significantly in Poland, their local market. “We did extensive testing of all solutions and really care about quality for our end users. We know they won’t be happy if our chatbot hallucinates or promises impossible outcomes,” added Gwizdała.
How Claude powers comprehensive customer service automation
In mid-2023, Tidio became the second company worldwide to release a Claude-powered conversational AI product. Their Lyro agent handles customer interactions across multiple channels:
For live chat, Lyro delivers responses within 5-20 seconds while accurately addressing common questions—critical for e-commerce engagement.
Claude’s reasoning capabilities tackle complex issues requiring specific actions for email support. “Function calling in Claude models helped understand constraints and make plans,” said Gwizdała.
Tidio has developed a system of agents—different Claude instances working together behind the scenes. “One agent rates the conversation, another summarizes it, creating a network of specialized AI processes,” explained Gwizdała.
Tidio engineered a clever solution to address API capacity challenges. “We implemented a dynamic routing system that automatically selects between native Anthropic API and Google Cloud’s Vertex AI based on performance metrics from the past 30 minutes, ensuring optimal response times.”
Transforming support operations and boosting revenue
Implementing Claude-powered automation has transformed both Tidio’s operations and their customers’ businesses.
Tidio’s support team achieved a 71% automation rate across all channels. “We didn’t reduce our workforce. Our support agents now have more ambitious tasks than answering for the 341st time why someone cannot log in,” noted Gwizdała.
Despite being built primarily for commerce businesses, Claude’s flexibility allowed Tidio to achieve remarkable results on email—a channel with more complex challenges than live chat. “Emails contain multi-paragraph explanations and require more nuanced understanding. The problems are more complicated and convoluted.”
Tidio’s Product Recommendation Engine uses Claude to analyze vague requests, search thousands of products, and make personalized recommendations that match subtle requirements for customers. One customer, Belasante, generated over $60,000 in additional revenue using this capability.
“People visit a website selling thousands of RC toys and ask ‘I’m looking for something for my eight-year-old niece.’ With just these details, Claude can understand the request, search products, verify age-appropriateness, and recommend matches in six to nine seconds,” Gwizdała shared.
Building the future of customer service with Claude
Tidio aims for 80% automation rates and to expand into a comprehensive multi-channel help desk solution. “The revolution happened. Now comes evolution,” said Gwizdała. “We expect Claude models to improve, enabling more complex tasks.”
The company is developing self-learning loops where Claude analyzes past interactions, extracts valuable knowledge, and feeds it back into their knowledge base. “If a question and answer look repeatable, we extract it as knowledge and put it into the agent to create a continuously improving system,” explained Gwizdała.
Beyond automation, Tidio sees AI as a tool for deeper customer understanding. “We can help our customers understand their customers better, ensuring end users are happy with the services they choose.” As an early Claude adopter, Tidio remains committed to innovation in customer experience while maintaining their focus on quality, safety, and exceptional service.
