Case study | Claude Platform

Tines transforms workflow automation with Claude in Amazon Bedrock

Industry:
Software
Company size:
Medium
Product:
Claude Platform
Partner:
AWS
Location:
Europe

10-100x improvement

in complex data transformations

100x faster

time-to-value with agents

Tines is a workflow orchestration and automation platform for security and IT teams to build, run, and monitor their most important workflows. They use Claude in Amazon Bedrock to help make complex automation accessible to non-technical users while maintaining enterprise-grade flexibility and security.

With Claude as a foundational part of its platform, Tines delivers:

  • 10–100x usability improvement in complex data transformations
  • 100x faster time-to-value — converting 120-step workflows to single-step agents
  • Dramatically reduced workflow building time through AI-powered automation

Breaking through the automation accessibility barrier

Security and IT teams face an impossible trade-off with traditional automation tools: powerful platforms requiring engineering expertise, or simple tools that can’t handle complex, multi-step security operations. Tines eliminates this trade-off by combining no- and low-code simplicity with enterprise-grade power, security, and flexibility.

“Previously, security analysts needed to consult or collaborate with a security engineer to solve a complex data transformation,” said Stephen O’Brien, who leads the Product team at Tines. “Our mission is to power the world’s most important workflows, which means helping teams across the full lifecycle—allowing them to build and iterate workflows, operationally run them in the background, and monitor them over time to ensure things are healthy.”

Choosing Claude for security-first AI capabilities

Tines needed an AI solution that would make workflows more accessible without compromising the security and reliability their enterprise customers required. Claude delivered both superior performance and enterprise-grade security features.

“We love the Claude family of models—they’ve consistently topped the leaderboards, with particularly impressive capabilities in code authoring and tool use,” said O’Brien. The deciding factor was Claude’s availability in Amazon Bedrock, which addressed Tines’ strict security requirements. “We run on Amazon Web Services (AWS), where Claude is conveniently offered. This enables us to build on AI models without networking over the public Internet, or introducing additional subprocessors of our users’ data.”

The integration validated their choice. “Amazon Bedrock made integration straightforward from a technical, security, and infrastructure perspective,” O’Brien noted. “We love that it didn’t expand our risk envelope.”

Three ways Claude powers intelligent workflow automation at Tines

Tines integrated Claude across their platform to transform how teams create and manage workflows:

  • Automatic Transform Mode: Haiku powers complex data transformations without code, allowing users to compose sophisticated data manipulations through natural language. This eliminates the dependency on engineering resources for complex data manipulation.
  • Workbench: Sonnet drives their universal AI copilot, offering all the connectivity and workflow power of Tines in a secure chat environment. This provides teams with a conversational interface to access Tines’ full automation capabilities.
  • Agents: Sonnet enables fully or partially agentic workflows with reasoning and tool use, launched as their latest tier 1 product in late June 2025. These agents can handle the workflow logic dynamically during execution, reducing complex multi-step processes to single operations.

Transforming productivity and workflow creation

Claude’s integration extends beyond automation metrics, empowering Tines to transform how customers approach workflow creation and management. The impact is evident in data transformations, where Claude has helped create what O’Brien calls “a profound usability gain of our product, around 10–100x improvement.” Security analysts now complete instantly what previously required security engineers.

The Agents feature represents an even more dramatic efficiency gain. “Our Agents feature can reduce the time spent building workflows because the AI can do the plumbing on the fly when running,” O’Brien explained. “In one case study, a 120-step workflow was converted to a single-step agent, with comparable results. This corresponds to a 100x time-to-value improvement.”

These improvements benefit Tines and transform how their customers operate. Teams that once needed specialized technical knowledge can now build sophisticated workflows independently, while complex multi-step processes become single-agent operations that adapt dynamically to changing conditions.

Building the future of AI-powered automation

Tines envisions their automation platform as the backbone of enterprise AI operations. “We see Tines as being a core solution that enables businesses to harness the full power of AI,” O’Brien said. “Our goal, quite simply, is to maximize enterprise AI adoption and drive unparalleled return on customers’ investments in AI.”

Beyond platform expansion, Tines is exploring ways to embed their capabilities directly into AI tools teams already use. “Right now, one trend is MCP, and we’re looking at how we might offer the connectivity power of Tines in more remote places, like Claude Code or third-party AI chat tools that teams have adopted,” O’Brien explained. This approach would help bring Tines’ workflow automation to wherever teams are having AI conversations, making powerful automation as accessible as a chat interface. Their collaboration with Anthropic enables this ambitious vision.

“Our work with Anthropic is essential in this regard and we can’t wait to see where it goes next.”

Enterprise

Security, compliance and admin controls for your whole team.

US$20 + tax

Per seat / month, billed annually.
Usage is billed as you go at API rates, based on what your team uses. Annual commitment required. Minimum 20 seats.

Need help with your rollout? Contact sales

Usage limits (opens in new tab) apply. Prices shown don’t include applicable tax. Price and plans are subject to change at Anthropic's discretion.