Case study | Claude Platform

tl;dv boosts revenue 500% from AI-powered meeting intelligence with Claude

Industry:
Software
Company size:
Small
Product:
Claude Platform
Location:
Europe

300% growth

in new customer sign-ups

500% increase

in revenue

tl;dv, a platform specializing in meeting intelligence, revolutionized its offering by integrating Claude. This partnership transformed tl;dv from a meeting recap tool into a sophisticated AI-powered analytics engine.

With Claude, tl;dv saw:

  • 300% growth in new customer sign-ups
  • 500% increase in revenue
  • 20-30% decrease in monthly customer churn
  • 50% faster summary generation

The Challenge: Modernize technology and business operations for a digital world

In the wake of the 2020 remote work boom, tl;dv emerged as a solution to the growing need for efficient virtual meeting management. Initially offering automated recording, transcription, and summarization of video meetings, tl;dv soon realized the potential for AI to revolutionize their platform. However, they faced challenges in delivering fast, accurate, and actionable insights to their users.

Enter Claude: Advanced AI to improve the user experience

That’s when tl;dv turned to Claude to power their next generation of meeting intelligence.

ā€œAt first, our platform helped make meetings more efficient by automating follow-up resources. When we incorporated Claude into our platform, we were able to synthesize insights across multiple meetings, delivering actionable recommendations and driving tangible business outcomes for our customers,ā€ said Raphael Allstadt, Co-founder and CEO. ā€œWith Claude, our platform evolved from a meeting recap tool to a powerful intelligence engine.ā€

Immediate impact: 50% increase in speed and reliability

The impact of Claude on tl;dv’s product was immediate and profound. Users experienced a 50% increase in summary generation speed, allowing them to access key meeting insights faster than ever before. This rapid ā€œtime to aha momentā€ significantly boosted customer satisfaction.

Anthropic is the undisputed winner for us because Claude allows us to serve our users without any interruptions or delays. We see consistently fast response times, high uptime, and excellent documentation and SDKs.

— Yalin Gunayer, AI Engineer at tl;dv.

Providing customers with advanced analysis and actionable insights

But speed was just the beginning. Claude’s advanced analysis capabilities enabled tl;dv to offer deeper, more actionable insights from meeting data. Instead of simple summaries, customers now received customized reports identifying trends across weeks worth of meetings at once and providing concrete recommendations. This depth of analysis transformed tl;dv from a basic transcription service into an indispensable business intelligence tool.

tl;dv AI report

New Claude-powered features

Perhaps the most exciting development was tl;dv’s ability to create innovative features powered by Claude. Their automated sales playbook monitoring system, a first of its kind, analyzes sales calls against defined or custom methodologies like MEDDIC. Sales managers can now track team performance across up to 30 meetings at once, identify areas for improvement, and provide data-driven coaching, all through an intuitive dashboard.

ā€œSales teams have shown significant interest in this application of AI for a critical sales workflow, as it allows them to scale coaching in ways that would have taken hours of manual effort before,ā€ said Allstadt.

tl;dv AI coaching hub

A better user experience with AI

The improved quality and consistency of Claude’s output also allowed tl;dv to integrate AI-generated insights into more sophisticated user interfaces, including graphs and dashboards.

ā€œReliability and consistency really matter for the Product Team. Embedding AI into more sophisticated User Interfaces requires the AI to deliver consistent, well-formatted results. Anthropic is the only AI that satisfies our requirements,ā€ said Aranzazu del Castillo Figueruelo, Designer and Researcher at tl;dv.

ROI and business impact

The business impact of these improvements was substantial. These figures reflect the enhanced value users were deriving from the platform:

  • 300% growth in sign-ups
  • 500% increase in revenue
  • 20-30% decrease in monthly customer churn

Looking to the future: Using Claude to revolutionize knowledge transfer

Looking ahead, tl;dv is excited about leveraging Claude’s expanding capabilities, particularly longer context windows for more comprehensive multi-meeting analysis, going from 30 to hundreds of meetings analyzed at once. Allstadt envisions a future where AI revolutionizes how organizations onboard and transfer knowledge.

Imagine joining a new company: With a few summaries, you’re up to speed on everything you need to know. Or you take over a customer account and instantly understand the full context as if you’ve been serving them for years. That’s the future we’re building with Anthropic.

— Raphael Allstadt, Co-founder and CEO

By integrating Claude, tl;dv has not only enhanced its core product but has also positioned itself at the forefront of AI-driven meeting intelligence. As virtual meetings continue to be a crucial part of business operations, tl;dv’s Claude-powered platform stands ready to turn countless hours of conversation into actionable, business-driving insights.