Case study | Claude Platform

Tome uncovers strategic insights for sales teams with Claude

Industry:
Software
Company size:
Small
Product:
Claude Platform
Location:
North America

Hours saved

researching accounts daily

Improved conversion

rates for emails and calls

Tome uses Claude for their AI sales assistant to quickly synthesize vast amounts of information and uncover key strategic insights about target accounts. With Claude, Tome enables sales reps to:

  • Save hours researching accounts
  • Improve email and call conversion rates
  • Generate more qualified pipeline

Evolving from presentations to sales enablement

Tome started as a presentation software company, offering an alternative to PowerPoint and Google Slides. As generative AI emerged, Tome incorporated AI features like automatically generating slideshows, driving strong user growth.

Tome realized that while sales and marketing teams heavily used presentations, they spent even more time researching information for those decks than building them. “As we dug deeper into their needs, we realized they spend more time researching what to include in the presentation rather than making the presentation itself,” explained Ves Stoyanov, Head of AI at Tome.

Synthesizing data to uncover strategic insights

Tome pulls data from a company’s sales and marketing stack alongside external sources like financial filings, websites, and news. Claude analyzes this information to generate:

  • A concise summary of the target account
  • Identification of the account’s key strategic initiatives
  • Recommendations for positioning the product based on those initiatives.
  • Suggestions of key decision makers to contact

“We need to understand the owners’ strategic priorities and initiatives, how our product relates to them, and the usual approaches to potential clients,” said Ves. “But you can imagine that this is a process that takes in the order of a few hours if you have to do it manually, in the depth that you would go for your important clients.”

Tome product screenshot

Claude outperforms in accuracy, context, and coherence

When evaluating AI models for their sales use case, Tome found that Claude delivered better results than other alternatives they explored.

When we compared Claude to other models for generating sales strategies, Claude consistently delivered better results. It was better at citing specific information from the source documents instead of making things up. Claude could also handle a larger volume of input data through its longer context window. Most importantly, the quality of the sales strategies Claude generated was higher— they were more coherent and actionable. So for helping reps strategize how to approach target accounts, Claude was the winner.

— Ves Stoyanov, Head of AI

Driving sales productivity and relevance

By automating the research process, Tome enables sales reps to engage accounts faster. “Time savings is huge,” noted Sarin Devraj, Tome executive. Tome expects to improve key sales metrics like emails sent, calls made, and conversion rates.

More importantly, Claude’s insights allow reps to reach out with messaging relevant to the account’s most pressing priorities. Sarin explained, “At the end of the day, what signals whether a company needs your product is their overall strategic initiatives happening at that business.”

Looking forward

Tome sees an opportunity to close the loop between research, strategy, and execution. The company envisions starting with deep research capabilities powered by Claude, and expanding to help sales teams through the entire journey—from identifying opportunities to creating compelling presentations and understanding prospect engagement. “We strongly believe that AI isn’t a moment, it’s the future,” said Ves.

Tome is pioneering a new approach that delivers real value to sales teams by focusing on extracting and synthesizing insights rather than just generating content. They’re moving beyond simple intent signals like job changes or website visits to uncover true strategic alignment between companies and products. With their sales domain expertise, technical excellence, and Claude’s advanced capabilities, Tome is poised to transform modern sales teams—making them more strategic, efficient, and ultimately more successful in delivering value to their customers.