Case Study

Deepening risk expertise through AI

Results

  • Nearly 25K: Employees with Claude assistants
  • 50%: Reduction in time to merge code

Background

Over the past decade, Travelers has developed the competitive advantage of an innovation skill set. Now, it is bringing all that hard-won know-how to deploy AI broadly and strategically across its business. “From the very beginning, we wanted to partner with leading AI organizations,” said Lefebvre. In January 2026, Travelers empowered nearly 10,000 engineers, data scientists, analysts and product owners with Claude assistants. That access has since expanded to nearly 25,000 employees with meaningful impact.

Impact

Among other things, Travelers is integrating AI throughout the software development lifecycle—spanning discovery, design, build, test and deployment. Claude supports faster prototyping and smarter analysis across the enterprise. Claude Code advances modern engineering practices, including code generation and analysis, documentation, and testing. Travelers teams are writing more code, committing code more frequently, and merging code into Travelers’ environment faster.

“Our partnership with Anthropic is important to how we execute on AI at scale. We pair their leading assistants and models with Travelers’ proprietary data and expertise to help drive our agenda across the enterprise.”
Matt GormanChief AI Officer, Travelers