Case Study

A conversation with Jaclyn Rice Nelson and Pooja Brown about scaling Tribe AI on Claude

Industry:
Software
Company size:
Startup
Location:
North America

Under 5 days

for a new engineer to ship a first code change, down from months

About 1 month

to a production agent in a customer’s environment, down from six

Tribe AI builds AI products and agents for some of the world’s largest companies in regulated industries like financial services, healthcare, legal and insurance. This year, Tribe expects to grow its enterprise business sixfold and its team fivefold, with Claude helping the company scale while preserving the speed of a much smaller team. New engineers who once took three to four months to onboard now ship code within five days. Customers get a production agent running in about a month instead of six. Everything Tribe proves on itself first, then brings to customers, combining those proven patterns with deep AI expertise.

We spoke with co-founder and CEO Jaclyn Rice Nelson and CTO Pooja Brown about being both an Anthropic partner and a Claude customer, managing risk for regulated customers, and what enterprise leaders can take from Tribe’s experience.

What does Tribe do?

Jaclyn Rice Nelson: We build AI products for the largest companies in the world. When I started Tribe, it was because I saw that AI would be the future of every business. I also saw how hard it could be to adopt these technologies, because they were so new and so dynamic. So I set out to build Tribe to fill the gap between the AI technology coming out of companies like Anthropic and enterprises’ ability to not just use it, but actually get value out of it. The question I ask any of our customers is this: if you were to rebuild your company today with all of the capabilities of AI, would you operate the way you operate today? The answer is always no. Customers want us to deliver value with Claude, but they also want to know how to do this themselves.

Pooja Brown: We’re not here to sell AI. We’re here to sell outcomes. How can I do things faster? How can I do things better? How can I differentiate myself with my customer? How can I reduce cost? A lot of companies take little pieces and automate them with Claude. What we want to do is change your entire development lifecycle, from the minute you finish a meeting to shipping the outcome of that meeting to production. Gone are the debates of monolith versus microservices. Those have become Claude’s problem. What’s left is human judgment, human experience, and understanding the real problem you’re trying to solve.

Tribe is both an Anthropic partner and a Claude customer. What does that mean in practice?

Jaclyn Rice Nelson: We’ve been using Claude since the beginning. Anthropic was one of our early customers. Tribe has gone from working for Anthropic, to working with Anthropic, to working with Anthropic’s customers.

Working together on customer engagements feels so natural because we have that shared DNA: the focus on speed and outcomes, underpinned by a belief in what the technology can do. We try to operate a bit ahead of the market. That helps us find the gaps when we implement in large enterprises. Then it’s on Tribe to build solutions that fill those gaps.

How fast is Tribe growing, and what slowed you down?

Pooja Brown: As we scaled, the challenge became getting the right context to the right person without relying on more meetings, handoffs, or what happened to be in someone’s head. The engineers we hire are extremely skilled, but the time it took to get them productive would be months. We would measure time of joining to time to first PR, and you’d look at three to four months. Think of how many meetings, how many conversations, how much tapping on somebody’s shoulder you’d have to do just to figure out whether the change you’re about to make is going to produce the value you need. Now they are shipping in days, because frontier models like Claude have given us the tools and access to give engineers the right context they need to be productive in their jobs.

We built a shared knowledge system, which is essentially a Git-based brain. As you make decisions as an engineer, we record them. If you join the project, you can just plug yourself into my brain. So now you plug engineers into a team, into an account. Day three, they know exactly what they need to be doing. In less than five days, they’re producing code changes. Every time we walk into a new account, we’re not starting from zero. We’re already starting from 60 because we bring the patterns, tooling and lessons from everything we’ve already built.

How did Claude change the way Tribe worked with a Fortune 100 Retailer?

Jaclyn Rice Nelson: A global consumer brand came to Anthropic with a high priority, customer-facing flagship use case backed by senior leadership. We met with the Anthropic sales team, and walked into a two-day on-site, using the first day to go deep into requirements. Overnight, we used Claude to build a fully functioning prototype that was exactly what the customer had imagined in their own words, but had never seen brought to life. It was no longer theoretical. Within two months of that first conversation, we kicked off the project.

How did Tribe use AI to capture one of America’s largest private companies’ way of thinking?

Jaclyn Rice Nelson: In many enterprises, the knowledge, the judgment, is actually not documented. So it’s not a problem of, “Hey Claude, go connect to my Google Drive.” It’s, “Hey Claude, we need to capture what’s in people’s heads.”

One of the largest privately held companies in America has a deeply codified set of operating principles that govern how they make decisions. They have a full team of coaches who push employees to think bigger and take calculated swings. We codified that judgment, which used to be coached individually, in a public Socratic coaching app. It was a way of democratizing access to this way of thinking. Now we’re using Claude to bring that judgment into where work gets done every day, for every employee.

How has Claude changed the way you lead?

Jaclyn Rice Nelson: CEOs can create a lot of chaos for their teams. I’m constantly tempted to send Slack messages asking for things. So we built a go-to-market analyst with Claude. I now just talk to my little agent. I can run into my next investor meeting with all the data at my fingertips. It’s about preserving team focus.

Watch the full video interview with Tribe AI’s Jaclyn Rice Nelson and Pooja Brown to hear how they’re scaling with Claude, in their own words.

“Now we’re using Claude to bring that judgment into where work gets done every day, for every employee.”
Jaclyn Rice NelsonCo-founder and CEO, Tribe AI