Case study | Claude Enterprise

TRY accelerates creative excellence with Claude

Industry:
Professional services
Company size:
Small
Product:
Claude Enterprise
Location:
Europe

30% time savings

reduction in routine tasks

40% faster proposals

improving competitiveness

Norway’s largest communications group, TRY, uses Claude Enterprise to transform routine tasks into strategic opportunities, enabling their 400+ creative professionals to focus on delivering breakthrough work for clients.

With Claude, TRY achieved:

  • 30% reduction in time spent on routine tasks, freeing teams for higher-value work for customers
  • 40% faster proposal development, improving competitiveness
  • Over 50 use cases implemented across creative, strategy, and technical teams
  • Seamless creation of internal AI agents across the organization

As Norway’s leading advertising and marketing group, TRY faced the challenge of delivering higher quality work more efficiently. Their diverse portfolio—including TRY Reklame, TRY Råd, TRY Opt, TRY Dig, TRY Design, TRY Studio and more—serves clients who increasingly demand faster turnaround and more comprehensive deliverables.

Time-intensive processes in proposal writing, research, and routine tasks were consuming their creative talent’s time. TRY’s entrepreneurial culture meant they needed a solution that would enhance rather than constrain their creative autonomy.

“We were already experimenting with AI tools across the organization, but recognized the need for a more structured, enterprise-wide approach,” said Kaare Øystein Trædal, CCO at TRY.

Selecting Claude for superior creative output and enterprise reliability

TRY evaluated several AI solutions but selected Claude Enterprise based on several critical factors. Claude’s output quality and reliability stood out—the responses were more nuanced, creative, and trustworthy for client-facing work compared to other models they tested.

Enterprise-grade security was also essential for handling confidential client information, while Claude’s adaptability across diverse use cases meant it could serve multiple departments with different creative and strategic needs.

What distinguished Claude from competitors was Anthropic’s collaborative approach to implementation and ongoing support—offering strategic partnership potential that aligned with TRY’s entrepreneurial culture and focus on quality over quantity.

How Claude transforms creative workflows

TRY has strategically integrated Claude across nearly every aspect of their operations, with applications spanning:

  • Creative strategy and development: Strategic AI sparring partner for client strategy development, creative brief enhancement, concept testing and refinement, market and competitive analysis
  • Project management and client service: Meeting summaries and action item tracking, extracting key insights from complex client documents, translating technical information into clear client communications, automating routine client communications
  • Proposal development and new business: Proposal writing assistance, RFP response optimization, competitive differentiation strategy, budget justification and presentation
  • Content development: Content strategy development, multi-channel content adaptation, media analysis and trend identification, tone of voice generation and consistency
  • Digital and technical applications: Code debugging and optimization, technical documentation creation, UX writing and digital content, data analysis and visualization narratives
  • Knowledge management: Creation of internal knowledge libraries, training material development, process documentation and improvement, research synthesis and sharing

Empowering creativity while delivering business results

Claude’s implementation has significantly benefited TRY’s operations. Teams now spend 30% less time on routine tasks, allowing them to focus on higher-value creative and strategic work. Streamlined research processes that previously took days now complete in hours, and first-draft quality has improved, requiring fewer revisions.

From a business development perspective, TRY creates more competitive proposals with deeper insights and clearer articulation of value. Their increased capacity to respond to RFPs and new business opportunities has enhanced their positioning as a forward-thinking agency partner. The reduced administrative burden on creative and strategic staff has created new opportunities for professional development in AI-augmented workflows, leading to greater job satisfaction through focus on more meaningful work.

For TRY’s clients, this transformation means quicker insights, greater depth and breadth of strategic and creative options, and faster response times to requests and market changes. The impact extends beyond efficiency—Claude enables TRY to maintain their creative excellence while scaling operations to meet growing demand.

Building the future of AI-enhanced creativity

TRY sees Claude as a strategic asset in their growth and development. The success of their implementation has led to widespread adoption across teams, with employees creating numerous specialized AI agents for different creative, strategic, and operational functions. “So many agents have been created across the company that we need to group them or implement a naming convention so people can orient themselves towards the right ones,” said Kaare Øystein Trædal, CCO at TRY.

Looking ahead, TRY envisions deeper integration of Claude with other tools and platforms, development of custom AI agents for specialized workflows, and exploration of multimodal applications involving text, image, and potentially audio. They’re creating new AI-powered service offerings for clients and developing educational resources to help clients navigate AI implementation themselves.

The organization continues expanding AI literacy programs across all teams, developing specialized AI expertise in creative, strategic, and technical areas, and refining AI workflows to improve efficiency and quality. TRY’s implementation shows that with the right approach, AI can enhance human creativity rather than replace it—a principle that drives their vision for the future of the creative industry.