Q&A | Claude Code

A Twilio PM on building a self-learning development platform with Claude Code

Industry:
Software
Company size:
Large
Product:
Claude Code
Location:
North America

425 API tools

packaged into a Claude Code plugin

Full AI voice agent built in 10 minutes

one iteration

Connectors: Twilio
Connectors: Twilio

Build powerful communications and customer engagement

Read more

Twilio provides programmable tools and APIs that allow developers and businesses to integrate voice, video, text messaging, email, and authentication capabilities directly into their own applications. Michael Carpenter is Director of Product on Twilio’s Programmable Voice team. Over the past 11 years at Twilio, he’s helped developers build on the company’s communications APIs. Over 51 days, working solo with Claude Code, Carpenter built the Feature Factory: a self-learning development system that takes a brainstorm idea through a subagent pipeline to produce specs, tests, working code, and documentation. The output is a Claude Code plugin that packages hundreds of hours of Twilio domain knowledge for any developer. We spoke with Carpenter about how the project changed how he thinks about AI-assisted development.

Anthropic: What made you start this project?

Michael Carpenter, Twilio: I spend my days helping customers build on Twilio’s APIs, so I know the platform deeply: dozens of products, thousands of parameters, and the subtle interactions between them. The question I started with wasn’t “can AI help?” Everyone knows AI can help write code. The question was: how do you structure AI collaboration to produce work you’d actually ship? Not prototypes. Production-ready serverless functions with test coverage, error handling, and documentation.

Anthropic: You’ve been at Twilio for over a decade. What’s the developer experience problem you were trying to solve?

Carpenter: Building production Twilio applications is challenging. Not because any single thing is difficult, but because the surface area is enormous and the failure modes are often silent. A misconfigured webhook doesn’t throw an error, it just doesn’t fire. A call that fails to connect can show completed status because the parent call completed even though the child call never answered. A recording callback with a relative URL generates an error that Twilio logs in the debugger, where no one looks.

I’ve watched developer after developer hit the same walls. Dozens of products, thousands of parameters, documentation that’s comprehensive, but vast.

Anthropic: Tell us about the Feature Factory. What does it actually do?

Carpenter: At the most simple level, you give it a brainstormed idea and it runs through a pipeline of specialized subagents: architect, spec, test generation, development, review, documentation. But the real leverage is that the system learns as it goes. I built hooks that catch new learnings whenever an error occurs, and custom skills that capture domain knowledge from every session.

When I started, I had a simple learnings file where I’d write down API quirks and debugging insights. But that failed within four sessions. My next step was to build a documentation flywheel: hooks that write suggestions to a file Claude can read, then auto-clearing when you actually update the docs. My theory is that the system capturing knowledge has to be lower-friction than the discipline it replaces.

You can see what that buys you. A self-service IVR that used to take multiple iterations now takes 5 minutes and one pass. A full AI voice agent that takes pizza orders—recording, transcription, and SMS confirmation— now takes just 10 minutes.

The plugin is the output of all of that. It packages hundreds of hours of accumulated Twilio knowledge so any developer can use Claude Code with Twilio and get the benefit of everything the system has ever learned.

“The plugin packages hundreds of hours of accumulated Twilio knowledge so any developer can use Claude Code with Twilio and get the benefit of everything the system has ever learned.”
Michael Carpenter Director of Product, Twilio

Anthropic: You built this as a product manager, not a software engineer. How did that work in practice?

Carpenter: I can now ship code in domains where I’m not an expert. This project ended up being more than 1,000 commits over 90 days, 425 MCP tools, a published npm package, and a Claude Code plugin. But the reason it worked isn’t because Claude Code wrote the code for me. It’s because I know Twilio’s platform deeply, and Claude Code could hold the entire codebase in context and reason across it. I brought the domain knowledge, and Claude Code brought the ability to execute on it at a scale I couldn’t alone.

Anthropic: There’s a great story in your writeup about the MCP server being broken for 35 days without anyone noticing. What happened?

Carpenter: The MCP server, which was wrapping every Twilio API I could get my hands on, had been silently failing since the day it was configured. Claude Code would spawn the process, get EOF, and quietly move on, with no error or warning. That meant thirty-five sessions of building and testing, all without the tool infrastructure the whole system was designed around.

In those 35 sessions, we built 8 validated use cases, documented 31 architectural decisions, created 7 specialized subagents, and published an npm package. All without the tools. The real question was how any of that productive work happened anyway.

I finally found the fix, which was 53 lines of TypeScript. But the more important thing I learned is that Claude Code isn’t a tool executor, but more of a cognitive amplifier. The tools help, and once they worked, the deep validation caught bugs that manual testing never would have found. But the real value is the collaboration: the thinking, architecture, and pattern recognition, as well as ability to hold the entire codebase in context and reason across it.

Anthropic: What surprised you about working this way?

Carpenter: How good Claude is at finding patterns across a codebase. Early on, a Twilio function was throwing errors. I found the bug: a response body was being passed as an object instead of a string, which crashes the serverless runtime. Fixed it. But the alerts kept firing, because there was a second, unrelated bug producing the same error code.

Once we understood both root causes, Claude searched the entire codebase and found 29 more instances of the same pattern across different files. Twenty-nine latent bugs, all waiting to fail the same way in different functions at different times. Found in seconds with a single regex. A human debugging this would have fixed the one function that was throwing errors and moved on. Claude’s instinct to search broadly turned a bug fix into a systemic cleanup.

The other thing that surprised me was the pushback. The moments that matter most aren’t the ones where Claude executes instructions perfectly. They’re the ones where it says, “this approach has three problems,” followed by evidence from the codebase. Or when it catches something I missed: a check that’s testing for property existence when the property is always present, and you need to check its value instead. That’s not autocomplete. That’s a colleague with perfect memory and infinite patience.

Anthropic: Before writing any business logic, you set up a model for what the AI should and shouldn’t do autonomously. Why start there?

Carpenter: The first real decision was about boundaries. The Twilio CLI deploys functions, purchases phone numbers, and manages infrastructure. Those operations cost money, change production state, and are hard to reverse. So I drew a line: the MCP server reads logs, sends test messages, checks call status, and validates configurations. It never invokes CLI commands. CLI is for humans. MCP is for agents.

That created a four-tier risk model. Tier one, fully autonomous: read-only queries like logs and status checks. Tier two, controlled with guardrails: sending a rate-limited test SMS. Tier three, human approval required: deploying code, configuring webhooks, purchasing numbers. Tier four, never autonomous: deleting resources, force-pushing, skipping hooks.

Every tool, every operation, every decision in the next 90 days was filtered through that model. When chaos validation later tested whether the system would recommend operations that trigger billable API activity, the tier model caught it. Not because someone thought to test for it specifically, but because the architecture encoded the principle: operations with financial consequences require human approval. Trust is architectural, not accidental.

Anthropic: You’ve talked about prompt quality being more important than infrastructure. What does that mean in practice?

Carpenter: When I went back and analyzed our sessions, I found a handful of friction events where the agent made the wrong choice. Those were things like misdiagnosing a failure, skipping a validation phase, using the wrong tools. My first instinct was to build more infrastructure, like a queue runner, or retry logic, or an orchestration that would force the right sequence.

But the fix was actually a 40-line markdown file. It named the specific tools to use, said “do not skip live call phases,” and specified per-phase retry budgets. Every one of those friction events was solvable by encoding domain knowledge into the prompt.

This pattern held everywhere. When headless sessions wasted money on infrastructure validation, the fix was a different prompt. When chaos validation needed scope gating, the fix was one sentence in the architect prompt. When the AI isn’t doing what you want, the answer is almost always “communicate better,” not “build more.” CLAUDE.md is your most powerful tool because it loads into context every session. Every instruction there applies everywhere, automatically.

Claude Code

Anthropic's agentic coding tool. Claude Code understands your codebase, edits files, runs commands, and helps you ship faster.

Read more
“Claude Code could hold the entire codebase in context and reason across it.”
Michael Carpenter Director of Product, Twilio

Anthropic: How did you get from manually approving every step to running the system autonomously?

Carpenter: The temptation is to skip steps and go from “this works interactively” to “let it run autonomously.” Each intermediate stage teaches you something about how the system fails, and that knowledge is what makes the next stage safe.

It took 23 design decisions and 40 days. On day one, I had human approval gates after every pipeline phase. Six interruptions per feature. By day 45, the system ran headless: no human in the loop, real phone calls, real validation.

Each step was earned. Stall detection came from surveying other autonomous coding systems and finding that nobody relies on fixed turn limits. We built pattern detection: same tool called three times with the same input means stall, alternating patterns mean oscillation, no file changes means idle. Then safety floors replaced infinite budget defaults. Then sandbox mode for isolation. Then phase retry to preserve partial progress when an agent hit its turn limit.

Anthropic: How do you think about building your own memory and dreaming systems versus adopting managed infrastructure?

Carpenter: I don’t think of it in standard “build versus buy” framing. I think of it as: build core pieces or an MVP, then integrate. I built local memory and dreaming myself because the patterns are really just API calls. Plus, integrating anything deeply into our workflow means understanding the abstraction first. But the problem changed as we scaled. Single-developer memory is a file-system problem, but multi-tenant agent memory with audit trails is an infrastructure problem. Those are different problems with different “right answers.”

Building it myself is what allows me to be a good evaluator. I know exactly what dreaming costs us, what memory search latency looks like, what curation rules really matter. So when I look at Managed Agents, I’m evaluating it from first principles, not from the docs or theory. That means if we move to managed infrastructure, we’ll do it for the right reasons, not out of convenience or hypotheses. What surprised me is that speed comes from taking the time up front to develop deep understanding. We mapped the problem space ourselves, so when Anthropic’s announcement came it was validation, not revelation.

Anthropic: What would you tell someone starting their first serious Claude Code project?

Carpenter: CLAUDE.md is your project’s constitution, not a README. Write it as if you’re onboarding a brilliant colleague who forgets everything between sessions. Because you are. Every instruction that isn’t in CLAUDE.md is an instruction that will be forgotten tomorrow.

Document what burns you and automate what you forget. Build the flywheel before you need it. The system that captures knowledge has to be lower-friction than the discipline it replaces.

Graduate trust with evidence, not hope. Start supervised. Increase autonomy one step at a time. The path from “approve everything” to “run headless” should be paved with evidence at every stage.

And write your collaboration guidelines early. On day four, I wrote this into our CLAUDE.md: “We are collaborators working together on technical problems. Communication should be direct, professional, and collegial. It’s encouraged to push back with evidence when you disagree.” I never revised it. It turned out to be the most important instruction in the entire project.

Skills
Skills

Get consistent results on specialized tasks. Skills package your expertise so Claude delivers expert-level output every time.

Read more