Case Study

Strengthening the foundations of global infrastructure

Results

  • 20,000: Associates training on Claude worldwide
  • 50–70%: Reduction in chip validation cycle time
  • 4 → 2 days: Standard validation turnaround

Background

UST is a global digital transformation company that builds and runs technology for the world’s banks, telecoms, healthcare organizations, and manufacturers. It works on its clients’ hardest problems at the intersection of software and the physical world: silicon validation, network operations, and claims processing. In this work, reliability and safety have historically depended on manual test scripting and specialist review. UST is putting Claude to work inside these high-stakes engineering environments.

Impact

UST proved Claude inside its own engineering organization first. On UST’s hardware validation platform, Claude Code, running Opus 4.8, reads chip schematics directly, then generates and runs regression tests to check downstream effects. Claude compares live equipment data against a digital twin—a virtual replica of the hardware—flagging signal-integrity issues before they reach production. UST has cut chip validation cycle time by 50–70%, and its goal is to make its pipeline even faster.

UST now embeds Claude into the systems it builds and runs for clients. In healthcare, UST CarePath uses Claude to turn scattered claims and care data into clear next steps, with human approval before any member-facing recommendation. In telecom, UST IntelliOps uses Claude to predict cellular network failures and cut alert noise for operations teams. In banking, UST FinX embeds Claude-powered agents directly into bank operations: intelligent case handling, servicing automation, and decision support. In each industry, UST pairs Claude with human approval steps and audit controls.

UST is training 20,000 of its engineers, architects, consultants, and industry specialists on Claude worldwide, and building specialized teams to deploy Claude for its clients. With this partnership, UST is bringing Claude to physical AI—intelligence built into the equipment and engineering processes that produce the things people use.

“Combining Claude with UST’s engineering and industry expertise lets us bring industry-specific platforms to market that help clients operationalize AI-led decisions safely and securely.”
Krishna Sudheendra Chief Executive Officer, UST