Case study | Claude Platform

Vambe powers conversational commerce across Latin America with Claude

Industry:
Software
Company size:
Small
Product:
Claude Platform
Location:
Latin America

95%+ multi-agent reliability

Up from 30% with previous models—enabling agents to handle multi-step workflows that drive 40-60% higher conversion rates for customers

1,500+ businesses

Across Latin America using Vambe’s Claude-powered platform to automate sales conversations on WhatsApp and Instagram

Introducing Claude Opus 4.6
Introducing Claude Opus 4.6

We’re upgrading our smartest model. The new Claude Opus 4.6 improves on its predecessor’s coding skills. It plans more carefully, sustains agentic tasks for longer, and features a 1M token context window.

Claude Code

Anthropic's agentic coding tool. Claude Code understands your codebase, edits files, runs commands, and helps you ship faster.

Read more (opens in new tab)

Vambe is a Chilean startup building conversational AI that helps mid-sized businesses across Latin America. The platform turns customer interactions into revenue by automating sales conversations, qualifying leads, and completing transactions directly within WhatsApp and Instagram.

With Claude, Vambe achieved:

  • 95%+ multi-agent reliability, up from 30%, enabling multi-agent workflows
  • 40-60% higher conversion rates compared to customers’ previous sales processes, including both manual workflows and prior AI models
  • 60% reduction in healthcare clinic no-shows
  • Customer onboarding time reduced from 7 days to 3 days
  • Engineering debugging time dropped from 40% to 10%, freeing 120 hours per month

The challenge

Mid-sized businesses across Latin America face a common challenge: top-tier enterprise automation tools are too expensive and complex, while basic software cannot keep pace with growth. Sales teams spend entire days answering repetitive questions—“What are your hours?” “Do you have this in stock?” “How much does it cost?”—instead of closing deals.

Vambe set out to solve this with a platform that qualifies leads, schedules appointments, and completes transactions directly within messaging apps, connecting to existing CRMs, booking tools, and payment processors.

Before integrating Claude, Vambe faced three technical barriers. Previous AI models would lose context mid-conversation, repeat information, or struggle with regional language variations—a significant problem when a customer in Mexico City uses different expressions than one in Buenos Aires, and the model needs to understand both fluently. Lead qualification required nuanced judgment that other models couldn’t deliver: distinguishing a customer ready to buy from one just browsing, then responding appropriately. And as Vambe’s platform evolved beyond chat to executing real business actions—updating CRMs, processing payments, scheduling appointments—they needed a model that could reliably follow complex instructions without errors.

Why Vambe selected Claude

Vambe’s team tested multiple AI models during development. Claude consistently outperformed on the capabilities that mattered most for commercial automation: checking inventory databases, calculating pricing, booking appointments, updating CRMs, and processing payments.

“The main difference was function calling reliability,” says Diego Chahuán, Co-founder of Vambe. “Vambe’s platform needs to execute real business actions. When an AI model misunderstands a function call or executes it incorrectly, it doesn’t just break the conversation—it costs the customer money or damages their reputation. Claude got this right far more consistently than other models.”

Claude also handled the nuances of Latin American Spanish effectively. The language varies significantly between Mexico, Colombia, Argentina, and Chile—different slang, different ways of asking the same question. Claude maintained conversation quality across regions without requiring separate models or extensive fine-tuning.

“Context retention made a practical difference,” Chahuán says. “Claude could pick up a conversation from three days ago and remember what was discussed, what prices were quoted, what objections came up. This meant fewer lost deals.”

Vambe automates sales conversations with Claude

Vambe had built their entire product vision around function calling—AI agents that could actually execute actions, not just respond to messages. But existing models simply weren’t accurate enough. The team was experiencing error rates that meant customers couldn’t trust the AI to handle real transactions without supervision.

“When Sonnet 3.5 launched and we saw it was significantly better at coding—where function calling is a critical skill—we were thrilled. From the very first moment we tried it, it felt like discovering fire,” says Chahuán. Developers are now using Claude Opus 4.5 and Claude Code.

Function calls that had previously failed or required multiple attempts suddenly worked reliably. The team could chain multiple API calls together, handle edge cases they had written off as impossible, and trust the AI to process payments or book appointments without human verification at every step.

Implementation moved quickly. Vambe had Claude running in production within two weeks. From decision to full deployment: three weeks.

Claude now powers Vambe’s conversational AI platform across multiple industries. In the automotive sector, dealerships use Claude-powered agents to qualify leads and guide customers through vehicle selection, financing options, and test-drive scheduling—all within WhatsApp. In healthcare, clinics use Claude to manage appointment scheduling, reminders, and patient follow-ups, with some clinics reducing no-shows by up to 60%. In e-commerce and retail, Claude supports personalized product recommendations and real-time order assistance. In education, institutions rely on Claude-integrated agents to guide prospective students through program discovery, enrollment, and financial aid queries.

Aki KB, a Chilean storage rental company, saw response times drop from two to three hours to seconds. “One of our biggest fears was losing our personal touch—we’ve always been known for that,” the Aki KB team explained. “That’s why it was so important to find the right mix between technology and human service, and Vambe delivers that perfectly.”

One pattern stands out: businesses name their AI assistants—Francisca, María, Pedro—and most customers don’t realize they’re speaking with AI. Some even show up at physical offices asking to speak with them.

The outcome

The most significant improvement with Claude was reliable AI-to-AI handoffs. Previously, handoffs between agents failed 30% of the time. With Claude, reliability improved to over 95%, and the average number of agents per platform increased from 1.0 to 2.3.

This drove measurable business impact across Vambe’s customer base: 40-60% higher conversion rates compared to previous sales approaches, 60% fewer no-shows in healthcare settings, and the ability to handle two to three times more customer volume with the same team size.

For Vambe’s engineering team, debugging time dropped from 40% of their workload to 10%, freeing 120 hours per month for feature development. Customer onboarding went from seven days to three days.

“Claude turned our multi-agent architecture from a technical limitation into our main competitive advantage,” says Chahuán.

Vambe’s immediate focus is Brazil, Latin America’s largest market. Beyond geographic expansion, the company is exploring predictive customer insights, voice interactions for phone-based sales, and agentic workflows that coordinate both customer-facing and internal operations.

“We don’t see Anthropic as just a model provider,” Chahuán says. “We’re making advanced AI accessible to businesses that have historically been left behind by technology. Latin America represents 650 million people and millions of businesses that have been underserved by enterprise software. With Anthropic, we’re building that future now.”

‍

“Claude could pick up a conversation from three days ago and remember what was discussed, what prices were quoted, what objections came up. This meant fewer lost deals.”
Diego Chahuán Co-founder, Vambe