Case study | Claude Platform

Vanta streamlines compliance remediation with Claude

Industry:
Cybersecurity
Company size:
Small
Product:
Claude Platform
Location:
Asia Pacific

Weeks to days

accelerated implementation timeframe

113% increase

in developer AI tool adoption in 2 months

Vanta, a leading trust management platform, uses Claude to automate compliance remediation instructions, helping customers quickly fix security issues with precise, code-based solutions that previously required manual research and implementation.

With Claude, Vanta:

  • Accelerated implementation timeframe from weeks to just a few days
  • Expanded internal developer adoption of AI tools by 113% in just 2 months
  • Gained competitive advantage with remediation instructions that customers describe as “the bees knees”

Making compliance intuitive and actionable

Vanta’s trust management platform helps over 10,000 customers automate compliance frameworks like SOC 2 and ISO by running tests that verify security controls. However, when these tests fail, customers can struggle to understand how to fix the underlying issues, compromising their security posture while they figure out solutions.

“Customers had failing tests and didn’t know how to fix them, compromising their security and compliance postures,” said Iccha Sethi, VP of Engineering at Vanta.

Vanta decided to go beyond detecting compliance issues to provide customers with clear, actionable remediation steps for immediate implementation. The sheer complexity of compliance frameworks—with thousands of controls across multiple cloud providers— made the manual creation of remediation instructions impractical for the Vanta team to maintain at scale.

To solve this challenge, Vanta created an AI-powered remediation system that automatically generates custom fix instructions when compliance tests fail. This system leverages Claude to analyze the compliance issue, determine the customer’s cloud environment, and produce tailored step-by-step instructions or code snippets that customers can immediately implement—providing quick, actionable solutions to compliance failures.

Selecting Claude for superior code generation and easy implementation

Vanta employs an “eval driven framework” to select AI models, running extensive tests with golden datasets to find the best solution for specific customer problems. When evaluating models for their remediation instructions feature, Claude stood out.

“We ran eval tests and comparisons of Claude versus other models, and it outperformed them by approximately 15% for the test remediation use case focused on generating Terraform outputs,” said Sethi. This advantage in code generation made Claude the clear choice for Vanta’s compliance remediation needs.

Another critical factor was implementation speed. Sethi noted, “Switching to Claude was easy. It took us less than a week to complete the process—from evaluation and testing to implementation—and the transition was seamless.”

Beyond core remediation, Vanta also saw dramatic improvements in developer productivity using Claude 3.7 Sonnet and Cursor. “Our team had previously tried alternatives and remained skeptical of code generation tools,” explained Sethi. “The high-quality code produced by Claude 3.7 Sonnet has built genuine trust among our engineers in AI coding tools, showing these solutions are truly effective.”

Transforming compliance remediation with AI-generated solutions

With Claude, Vanta developed a remediation system that automatically generates tailored fixes when compliance tests fail. The system determines the customer’s cloud provider and generates precise solution templates or AWS CLI instructions they can use to fix violations.

“An engineer had a breakthrough insight: we already track which cloud provider each customer uses,” said Sethi. “We realized we could leverage this knowledge to automatically generate tailored solution templates or specific AWS CLI commands that customers could immediately apply to resolve their compliance violations.”

“Vanta is continually improving to ensure our software and company practices are secure and compliant, making the auditing process very easy. I love how it provides steps for remediation of non-compliance. I check in on Vanta several times a day to keep up to date. We’re REALLY loving Vanta AI, and are excited to see what’s added to that next.”

– Vanta Healthcare customer

Winning customers and building market leadership

Claude-powered remediation instructions have become a competitive differentiator for Vanta. One customer reported, “Vanta’s remediation instructions are significantly more intuitive, so it’s a no-brainer to choose them as the market leader,” while another stated, “We selected Vanta over competitors because their generated remediation instructions are a huge timesaver and an invaluable tool for our team.”

The feature has transformed how Vanta’s customers approach compliance, changing it from a burdensome requirement to a streamlined, automated process. By reducing the time between identifying a security and compliance issue and implementing a fix, Vanta helps customers maintain stronger security postures while spending less time on manual research and trial-and-error remediation.

This innovation has furthered Vanta’s position as the market leader, with over 10,000 customers relying on their platform for trust management. The success with Claude has also driven internal AI tools adoption, with their team Slack channel for AI experimentation growing rapidly from 30 to 130+.

Building towards a proactive compliance future

Looking ahead, Vanta is pioneering the next evolution of compliance with Claude through the Model Context Protocol (MCP). After successfully deploying an internal prototype that instantly answers questions about failing controls and remediation steps, they’re developing a public MCP server to extend these capabilities.

“We’re exploring how to expand our MCP server integration to consumer-facing APIs and existing developer tools,” said Sethi. “We envision workflows where agentic coding tools could automatically fetch remediation instructions or highlight compliance issues needing attention.”

This vision transforms compliance from a retroactive burden into a seamless part of development. Sethi said, “We’re just scratching the surface of what generative AI can do in compliance and security. This represents a shift-left approach, where compliance merges with security to become real-time and proactive.”

Vanta isn’t just automating compliance by making security information accessible through AI. They’re reimagining it as powerful guardrails that empower organizations to move faster while staying secure. With Claude, they’re creating a new approach to trust management that removes the traditional friction of compliance.