Case study | Claude Platform

Vapi turns natural language into production voice agents with Claude

Industry:
Software
Company size:
Startup
Product:
Claude PlatformClaude Agent SDKClaude Code
Partner:
AWS
Location:
North America

~3x higher deep activation rate

for users who build voice agents through Vapi’s Claude-powered AI agent

3x recovery rate after a failed first call

for users guided by Vapi’s AI-powered setup agent

Vapi is an enterprise platform for building, deploying, and managing voice agents. The platform is API-native and deeply configurable, from audio ingestion and endpointing to tool-call structure and fallback logic.

With Claude, Vapi:

  • Shipped Composer, Vapi’s intelligent assistant that helps build and configure voice AI agents through natural conversation, from prototype to general availability in 2.5 months with a team of five engineers
  • Made users nearly 3x more likely to reach 100 call minutes, Vapi’s milestone for sustained platform usage, when they build voice agents through Vapi’s Claude-powered AI agent
  • Tripled recovery rate for users who engage Claude-powered guidance after a failed first call
  • Doubled initial activation, defined as 10 call minutes, for users onboarded through natural language
  • Enabled natural-language debugging of live agents, compressing hours of engineering time into minutes

The challenge

Strong signups, soft activation

Vapi gives teams a platform to build AI-powered voice agents that handle real customer calls without a human on the line. The platform exposes more than a dozen configuration points because the use cases demand it: a healthcare company with strict data residency requirements handling 250,000 monthly patient calls and a labor marketplace screening 50,000 applicants a month have almost nothing in common architecturally, but both run on Vapi. That depth of configurability was also a double-edged sword. Technical users could reach a prototype in a day or two. Everyone else hit a wall.

“If you were technical enough to read our API reference and wire up a call, you could reach a prototype in a day or two,” said Jordan Dearsley, CEO and Co-founder. “If you were not, you were either in a support channel, a sales conversation, or you logged out.”

New customer activation depended on documentation, example code, and Vapi’s field engineering team. That was expensive in both directions: lost self-serve revenue from users who never activated, and engineering time spent on basic setup instead of strategic customer work. The goal was concrete: get a non-technical user from signup to a working voice agent in under 30 minutes through natural language alone.

Building agents with the Claude Agent SDK

The Claude Agent SDK is a collection of tools that helps developers build powerful agents on top of Claude Code.

Read more

The solution

Selecting Claude for function-calling reliability

To close that gap, Vapi built Composer, a Claude-powered AI agent that lets anyone create voice agents through natural language conversation. The team ran production experiments across Claude Opus, Sonnet, and Haiku, alongside models from other providers. They used feature flags to split live traffic between models and measured tool success rate, error classes, and user-level outcomes.

For Composer, the criteria that mattered most were function-calling reliability, output consistency under tool orchestration, and latency. Cost mattered once the first three were satisfied.

“Claude’s function-calling behavior under the kinds of agentic workloads Composer runs is meaningfully more reliable than alternatives we have tested,” Dearsley explained. “When Composer needs to invoke a tool to update an assistant’s prompt, add a new squad member, run a simulation, or pull a call log, Claude gets the schema right on the first try more consistently.”

The Claude Agent SDK was the second factor. Dearsley built the original Composer prototype on the SDK, which reduced the amount of agent-loop and context-management code the team had to write. “That let us move faster, and it let us reach a level of agentic reliability earlier than we would have otherwise,” he noted.

Composer turns natural language into working voice agents

Dearsley built the first working Composer prototype in a single evening. From that overnight build to general availability took 2.5 months with a team of five engineers, led by Dev Seth, Manager, Product Engineering. A user types what they want (“build me an outbound agent that qualifies real estate leads, transfers hot ones to my sales team, and logs the call in HubSpot”) and Composer takes over. Claude has access to a tool suite that mirrors the full Vapi API, selects and invokes the right tools, and streams results back with an approve/deny flow on any action that mutates state. The loop is multi-turn and persistent across sessions.

Scaling that to production meant solving a real architectural problem. “Our first version was a single giant system prompt with tools bolted on,” said Seth. “The system prompt was consuming more than 50 percent of our context window before a single user message came in.” The fix was a modular architecture with a runtime router, shared chat kernel, and pluggable UI shell. The result: adding Composer to a new product surface dropped from around 700 lines of frontend code to around 30. Claude provides the intelligence layer; the team built everything else, from the architecture to the observability to the fallback logic between the direct Anthropic API and Amazon Bedrock.

Composer now runs on more than 10 skills and a catalog of 100+ tools that reaches beyond agent setup. In a chat thread, Composer searches the web to fill in missing prompt details, provisions a new phone number, runs a simulation against a proposed change, analyzes a transcript, or computes fleet-wide metrics like p95 latency. Claude reaches the catalog through tool search rather than loading every definition upfront. Only the tools relevant to the current turn flow into context.

“The accuracy gap between Claude and the other models we tested widens with chain length and tool specialization,” Seth said. “Composer often picks the right tool, chains a dozen of them in the right order, and tunes an assistant’s settings across many interdependent configs. Claude gets the full chain right far more often.”

Beyond Composer, customers building voice agents on Vapi can also select Claude Sonnet or Opus, via the direct Anthropic API or Amazon Bedrock, to power the intelligence layer of their agent. Claude is among the most heavily used models across Vapi’s enterprise customer base.

Introducing Agent Skills

Claude can now use Skills—folders with instructions, scripts, and resources—to become a specialist at specific tasks when you need it.

Read more
“The accuracy gap between Claude and the other models we tested widens with chain length and tool specialization.”
Dev Seth Manager, Product Engineering, Vapi

The outcome

3x more likely to reach deep activation

Composer users are 2x more likely to reach 10 call minutes and nearly 3x more likely to reach 100 call minutes, compared to users who don’t engage Composer. The recovery metric is especially telling: users who engage Composer after a failed first call are 3x more likely to reach deep activation rather than churning.

Vapi’s solutions engineers now stand up customer-specific demo agents in real time during prospect calls. Composer can also read call transcripts, diagnose why a call went sideways, and suggest or apply a fix directly, compressing what used to be hours of debugging into minutes.

One moment captures the shift well: a customer flagged a configuration option that was exposed in Vapi’s API but didn’t yet have a UI surface. A team member asked Composer to make the change, and it worked, updating the configuration through the underlying API without anyone waiting for a UI to ship.

“We knew that if we could compress the time from ‘I signed up’ to ‘I have a working voice agent,’ we would materially change the trajectory of the business,” Dearsley said.

“Claude’s function-calling behavior under the kinds of agentic workloads Composer runs is meaningfully more reliable than alternatives we have tested.”
Jordan Dearsley CEO and Co-founder, Vapi