Case study | Claude Platform

Vega's cyber defense platform returns 67% of analysts' time with Claude

Try Claude
Contact sales
Industry:
Cybersecurity
Company size:
Startup
Product:
Claude Agent SDK
Partner:
AWS
Location:
North America
Completes investigations up to 44 times faster with 82% lower costs
than legacy SIEMs
Cut triage from 25 minutes to less than 3 minutes
at a Fortune 500 company

Vega is an agentic cyber defense platform for enterprises, including Fortune 200 companies, global banks, and leading healthcare providers. The Vega platform runs an agentic cyber defense loop of detection, triage, investigation, and optimization directly on security data where it lives, without ingestion or centralization, with Claude as a reasoning engine behind it.

With Claude, Vega:

  • Completes investigations up to 44 times faster with 82% lower costs than legacy SIEMs 
  • Cuts triage from 25 minutes to <3 minutes for a Fortune 500 company
  • Reclaims roughly 67% of cyber defense engineering team’s time 

The challenge

Claude on Amazon Bedrock

Build innovative AI applications with safer systems from Anthropic, supported by secure infrastructure from AWS.

Claude on Amazon Bedrock
Next

Build innovative AI applications with safer systems from Anthropic, supported by secure infrastructure from AWS.

Next
Claude on Amazon Bedrock

Build innovative AI applications with safer systems from Anthropic, supported by secure infrastructure from AWS.

Security teams could defend and reason across only what they could afford to ingest

Most large enterprises have security data spread across dozens of tools and cloud environments. In theory they could ingest everything into a security information and event management (SIEM) platform, but this is often too complex and cost-prohibitive at enterprise scale. Security teams typically ingest only the fraction they can afford, and everything outside it becomes a blind spot. That can make it difficult to run queries, detection, or investigation at scale.

AI made the tradeoff sharper. "AI agents are only as effective as the data they can access, and most security architectures are either too fragmented or too slow to support agentic cyber defense at scale," explained Eli Rozen, Co-founder and CTO. A security operations center (SOC) that only sees a sampled slice of the environment inherits every blind spot the sampling created. For one top-four global bank, visibility into Amazon VPC Flow Logs, AWS CloudTrail, and Microsoft 365 telemetry sat out of reach, as ingesting it into a legacy SIEM would have cost an additional $6 million.

The solution

Choosing the right Claude model

Learn when to use Haiku, Sonnet, or Opus to get better results and stay inside your rate limit. A practical guide to picking the right Claude model.

Choosing the right Claude model
Next

Learn when to use Haiku, Sonnet, or Opus to get better results and stay inside your rate limit. A practical guide to picking the right Claude model.

Next
Choosing the right Claude model

Learn when to use Haiku, Sonnet, or Opus to get better results and stay inside your rate limit. A practical guide to picking the right Claude model.

One model family, the right depth at every layer

Vega set out to build agentic cyber defense: agents that detect cyberattacks, then triage, investigate and optimize themselves against the whole environment. The team chose Claude to power those agents in production. “As an AI-native company, we built Vega to work with best-in-class frontier models like Claude from day one, establishing that level of reasoning as the baseline for our platform,” Rozen said. 

Reasoning a security team will act on has to clear a high bar, and Vega set a baseline of accuracy using the most capable Claude model, then worked backward to optimize for cost and efficiency without losing quality.

The deciding factor is the range. "Claude gives us the ability to work within a single model family and apply the right level of intelligence exactly where it’s needed across Haiku, Sonnet, and Opus," Rozen explained.

Vega matches each layer of the pipeline to the Claude model tier that fits it: the deepest reasoning goes to confirmed alerts, where the stakes are highest, while high-volume work like log analysis and summarization runs on lighter, faster tiers. "Customers feel this as speed and precision at scale; our own team feels it as being able to keep unit economics reasonable, while ensuring cyber defense engineers have frontier-level answers where it counts," Rozen noted.

Building on Agent Skills

Within the platform, Vega built on Anthropic’s Agent Skills format to introduce detection skills, an open standard that allows cyber defense engineers to codify their expertise as an agentic loop: how to triage, investigate, and optimize a detection, written when it is authored and applied to every alert. Vega released the standard at detectionskills.io, enabling security teams across platforms to encode and share their judgment with the community. 

When a detection fires, the loop runs on that judgment. Triage skills decide whether the alert escalates to an incident, with the reasoning attached. Investigation skills analyze the incident before a human looks: forming a hypothesis, gathering evidence, and drafting an explainable conclusion with recommended next actions. Optimization skills write approved verdicts back into the detection, so it fires sharper next time. Engineers sign off on every change, so the judgment stays theirs while the repetitive work finishes before they arrive. 

Running it in production: Amazon Bedrock, EU residency, and resilience

Inference reaches customers through Amazon Bedrock, with zero data retention, no training on customer data, VPC endpoints keeping traffic off the public internet, and pass-through pricing; the direct Claude API runs alongside it for internal tooling and Claude Code. As usage has scaled, Amazon Bedrock's cross-region inference has absorbed load spikes without Vega having to build that capacity itself.

As a global company, Vega needs to serve organizations with compliance, privacy, and data sovereignty requirements in every region. When a customer needed EU data residency for GDPR, Vega stood up a dedicated control plane in Frankfurt, running Amazon Bedrock's EU-hosted Claude models, in under three weeks. 

"As an AI-native company, we built Vega to work with best-in-class frontier models like Claude from day one, establishing that level of reasoning as the baseline for our platform."
Eli Rozen,
Co-founder & CTO, Vega

Next

Next

The outcome

Two-thirds of analyst time back

Across production deployments, customers reclaim roughly 67% of analyst time, complete investigations up to 44 times faster, and pay up to 82% less for data than legacy SIEM ingestion. One Fortune 500 insurer cut mean time to triage from 25 minutes to under 3, and the top-four global bank gained the $6 million worth of telemetry it previously couldn't afford. Underneath those numbers sits the full picture: The Vega platform completes a scan across more than 1 billion CloudTrail logs spanning 17 AWS regions in 41 seconds, against a 30-minute manual baseline, ensuring frontier AI can reason across the entire environment, rather than a sample of it.

"Scaling frontier reasoning to every detection is the ultimate win for our customers,” Rozen explained. "With adversaries using AI to bypass static rules in legacy SIEMs, we’re bringing the judgement of your best cyber defense engineers to every alert, in real time.” At a leading cybersecurity company, Vega uncovered a live malware infection that signature-based tools had missed entirely. An investment banking firm ran a proof of value and decided to replace its legacy SIEM with Vega's platform. A Fortune 500 technology manufacturer brought Vega in to monitor a large-scale Claude Code deployment for AI agent-specific risks such as prompt-based privilege escalation and unauthorized MCP installations.

Next, Vega is shipping agentic search, which lets AI agents execute complete multi-step threat hunts across an organization's entire security environment. “Choose the right model for each task instead of defaulting to the largest model,” Rozen advised. “Rigorously measure quality in production, and build durable platform capabilities that outlast any single foundation model."

"Claude gives us the ability to work within a single model family and apply the right level of intelligence exactly where it’s needed."
Eli Rozen,
Co-founder & CTO, Vega