Q&A | Claude

How Vercel built an ecosystem on the open skills standard

Industry:
Software
Company size:
Large
Location:
North America

~100 skills

power Vercel’s internal data science agent

Some of skills.sh’s most popular skills

are written by non-developers

How to create Skills

Follow our step-by-step guide to write custom skills that extend Claude's capabilities with real examples and practical patterns.

Read more

Vercel is a platform developers use to build and deploy web applications and agents. Its Chief of Software, Andrew Qu, built skills.sh, a registry on top of Anthropic’s open Skills spec, where developers discover and install agent skills.

Andrew sat down with Anthropic to talk through how Vercel runs on skills internally, what surprised him about who’s building them, and where the ecosystem is heading.

Anthropic: Vercel was one of the first companies to build a skill for Claude’s directory. What made you want to move early, and what does the Deploy to Vercel skill actually do?

Andrew Qu, Vercel: Our Deploy to Vercel skill, which we shipped for Claude Code and Claude Desktop, is an easy way for people to go from clicking and prompting around to having a full production app deployed on Vercel. We’ve always wanted to shorten the time from idea to production. People are already doing most of their creative process in Claude, so it makes sense to meet them where they are and let them deploy directly from Claude to Vercel.

With any deployment provider before the skill, people went from idea to prototype/design very quickly, but then ended up spending a lot of time downloading a zip, signing up for a new account, and figuring out how to deploy.

With the skill, you can go from having your work in Claude to saying “I want this on the web” and instantly get back a shareable link. You can claim it into your own Vercel account later, or discover that Vercel is the hosting provider underneath and sign up to do more.

Do you remember the first skill you built, and what you started with?

Qu: One of our web engineers decided one night to write down everything he knows about performance and making things feel fast. By the end he had a whole “web bible,” and we were trying to figure out the right form factor to distribute it. Publishing it as docs on our blog felt too slow. An MCP server felt too heavy for what was basically documentation. Skills had come out only a couple of months earlier, so I helped rebundled the contents as a skill with nested directories. We announced it as a React best practices skill, and it was clear from the millions of impressions that the community was looking for skills to uplevel their agents. People wanted the best practices in a portable, quick format. I didn’t create skills inside Claude itself. Anthropic published Skills as a spec, and skills.sh is the part I built on top: a place to discover skills and pull a local copy into your own codebase.

Once you started building skills internally, what changed on your own team?

Qu: A lot of our focus on how to work faster, how to make agents perform better, and how to get people up to speed sooner started to center on skills. How do you do this migration? How do you debug this on-call issue? How do you match the design system? All of that became skills we built internally, checked into mini repos dedicated to internal agent skills. Anecdotally, it makes us move a lot faster.

A good example is a data science agent I maintain, named d0. I went through all the phases, sub agents, file systems, and the version we serve today runs on roughly 100 skills: aggregation, customer metrics, product metrics, time series data. Every scenario it handles is now encoded as a skill, because once we’ve done something accurately we can capture it and turn it into something the agent can recall later. Skills have changed how we work with agents at Vercel.

“Skills have changed how we work with agents at Vercel.”
Andrew Qu Chief of Software, Vercel

With around 100 skills behind one agent, how does it know which skill to use when?

Qu: That’s an ongoing thing we’re figuring out. We haven’t hit a ceiling where there are so many skills that the agent reaches for the wrong one. Being very descriptive with the title and the description matters a lot. We’ll literally name a skill something like “aggregating product metrics month over month.” So when someone in our Slack channel asks the data science agent for total user growth over the past month, that usually gets mapped to the right skill. We’ve found that Opus, specifically Opus 4.8, is very good at matching intent to skills. We honestly haven’t reached a point where skills collide and we have to remove one, though I’m sure we’ll get there eventually.

For a team that wants to start building this way, where should they begin?

Qu: Figure out something you do a lot. When you open up Claude Code and you’re about to implement a new feature or run some analysis, ask yourself whether you’ve done something similar before. In front-end design, say you’re building a new page that needs authentication behind it and a header from somewhere else. It’s like a loose template, because it’s been done in a few places and you have to string the pieces together. That can become a skill: what to lay out, what to reuse, what to reference, how data fetching works, all embedded as a skill for how your codebase works.

The lower-lift option is to go to something like skills.sh and find skills relevant to your stack. There are good skills out there for the libraries and technologies people use, including Anthropic’s official front-end design skill.

Some people describe skills as a kind of package manager for AI coding assistants. How do you see them fitting alongside things like MCP and memory?

Qu: I don’t think any of these are replacements for each other. For us, we ship a Vercel plugin for Claude Code that combines the Vercel MCP with skills for our libraries and platform, plus sub agents built in. They all ladder up into providing more context for coding agents so people can work faster with the tools they already know.

Skills are great right now. Honestly, we hope a lot of them eventually become obsolete. Today a React best practices skill talks about using useEffect correctly, or to refactor a component to prevent waterfalls so it’s quicker. In the future those won’t need to be in a skill at all, because they’ll be baked into the model’s preferences, and the skills we write will get more complex. The current ones are almost primitives that we’ll compose into fuller experiences. It’s like going from JavaScript and jQuery to React to Next.js: things get more advanced, and you stop having to worry about the layers underneath.

How would having skills as an open standard change how people build?

Qu: I like that it’s open, that anyone can contribute, and that the best ideas win. About a month after we launched skills.sh, someone at Cloudflare published a spec for URL-based discovery of skills, so you could find them at something like a /.well-known/skills path on a domain. I thought it was a great idea, and because I maintain a popular installer, npx skills, I was able to implement it right away. In parallel, I watched it move up the official spec progression. When things are open and people can submit ideas, rather than everything being closed to a single-threaded roadmap, you get new and more ergonomic ways of doing things. If that person hadn’t been able to share the idea and I hadn’t seen it, we’d never have had that pattern for web discovery of skills.

Improving frontend design through Skills

Build richer, more customized frontend interfaces with Claude. Learn how Skills unlock better typography, animations, and design quality.

Read more
“Skills have opened up the door for non-technical people with a background in a specific field to contribute to the AI ecosystem.”
Andrew Qu Chief of Software, Vercel

What’s surprised you most about what people are building with skills?

Qu: The most surprising thing, and I think it’s amazing, is that some of the most popular skills are actually written by non-developers. Skills have opened up the door for non-technical people with a background in a specific field to contribute to the AI ecosystem. Some of my favorite skills come from a marketer who had never written a line of code until he got his hands on Claude Code, and then wrote a skill covering everything he knows about marketing: SEO, audits, backlinks, when to look for what. He has a couple of skills in the top 100 on skills.sh, and he’s one of the few authors who isn’t a developer-tools or framework person. I’ve seen legal skills, marketing skills, sales skills. Anything that’s a process someone wants to embed into an agent, I’ve seen people make a skill for. Those are some of the best, most novel use cases, especially as coding agents get so good at coding that they need to get better at other things too.

As LLMs start authoring and improving skills themselves, does that change what a registry like skills.sh is for?

Qu: I don’t think so. It’s actually in line with how I designed skills.sh from day one. I always imagined skills as a kind of mutable knowledge. Every time you install a skill from skills.sh, you get a local copy, and I’ve watched people edit it to fit their codebase. Take Anthropic’s front-end design skill. People pull the original into their own repo and modify it for the libraries they use. The skill talks about composing CSS classes, but some people prefer Tailwind, so they remove that part and replace it with how they compose classes in Tailwind. It becomes a personalized skill built on the best practices from the original version. That’s how we designed skills.sh from the start: you download knowledge that’s good by default, and over time it evolves to fit your needs better than the defaults would.

Where do you see this heading? Are teams starting to build whole agents out of skills?

Qu: Internally, yes, though it still feels new. We’re releasing a framework for building agents, based on everything we’ve learned building agents at Vercel and shipping these experiences ourselves. It’s called eve, and one of the core pieces is skills. There are really four things that make up an agent: tools, the initial system instructions, skills, and channels, which are the interfaces for communicating with the agent. Skills are probably the biggest thing people customize. The system prompt will be dense, but the way people actually iterate, we think, is by adding and removing skills. A lot of what we’re doing is skill-based, building more markdown and resource-heavy agents. I don’t think it’s a big industry-wide thing yet, but I think it will be.