Case study | Claude Platform

Warp rebuilds the terminal for AI coding with Claude

Industry:
Software
Company size:
Startup
Product:
Claude Platform
Location:
North America

800K monthly developers

build software using Warp

10M Claude Code sessions

run inside Warp’s terminal to date, including 400K+ each week

Warp is building an agentic development environment: a workbench for running, managing, and scaling agents. Grounded in an open-source terminal with over 60k GitHub stars, developers using Warp run coding agents like Claude Code and Warp Agent locally or in the cloud. Users can start agents from any surface via CLI, API, or SDK, and manage all agents in a central control plane. Warp defaults to Claude models for advanced coding and provides a modern environment for running Claude Code locally.

With Claude, Warp:

  • Serves 800K monthly developers through its agentic terminal
  • Has logged 40M Warp Agent conversations, with 65% of tokens routed to Claude models
  • Processes 55 billion Claude tokens per day on its platform
  • 10M Claude Code sessions run to date in its terminal, including 400K+ each week
  • Can spawn Claude Code as a sub-agent for parallel work across a codebase
  • Defaults its “auto-genius” mode to Claude for coding tasks when users want top intelligence

The challenge

A 40-year-old developer tool meets agentic coding

When Warp launched in 2021, the terminal hadn’t seen meaningful investment in three or four decades. The team started by trying to improve the fundamental UI of the terminal, and added AI capability as language models became readily available: natural-language-to-shell-command translation, a chat assistant panel, then “agent mode,” one of the first command-line agents with direct terminal access for running commands and reading files.

As agentic coding accelerated, teams trying to deploy autonomous coding agents into production started finding new problems. The terminal was the natural home for local development work, but wasn’t built for it. And running agents in the cloud required stitching together a complex infrastructure: environments for agents to run, visibility into agent actions, tools to steer agents, and ways to continue work locally.

“Warp’s mission has always been to help developers use great tools to ship great software, and that mission hasn’t changed,” said Olivia Johnston, Senior Product Marketer at Warp. “What’s changed is what supporting developers actually looks like today.”

Claude Code

Anthropic's agentic coding tool. Claude Code understands your codebase, edits files, runs commands, and helps you ship faster.

Read more

The solution

A Claude-powered agent harness, then a cloud platform around it

In 2024, Warp began evolving its flagship product from a terminal to an agentic development environment, optimizing the Warp Agent for complex coding tasks, and adding support for multi-agent workflows and code editing directly into the terminal.

When Claude Sonnet 4 arrived, Warp’s team saw a step-change in coding capability. Up to that point, Warp’s terminal agent had been strong at what the team called “shallow but broad” tasks: translating natural language commands, navigating CLIs, and helping developers find the right syntax. But with Sonnet 4, the agent could take on full software development lifecycle work: writing code, running tests, reviewing diffs, debugging across a codebase.

“There was an immediate, noticeable difference in what the agent was capable of, even as we were internally dogfooding,’” said Zach Bai, an Head of Product Engineering at Warp. “With Sonnet 4, the thing we built began working in a way it never had before.”

For coding tasks, Warp’s “auto” mode defaults to Claude. Most users who don’t manually configure a model end up on Claude Opus, Sonnet, or Haiku, depending on the complexity of their task. “Most of our users believe Claude models are at the frontier of coding intelligence and are the right fit for the development tasks at hand,” said Suraj Gupta, the engineer leading Agent Quality at Warp.

Warp’s recently launched cloud agent orchestration platform, Oz, lets users start cloud runs of popular coding agents—including the Warp Agent and Claude Code—directly from the terminal. Runs can also be triggered through first-party integrations with Slack, Linear, and GitHub, or programmatically via API or SDK. Teammates can jump into an active session to see what an agent is doing and steer it, with the right permissions. Customers can self-host the platform, run it on Warp’s infrastructure, or mix both.

Warp allows users to choose their preferred models and coding agents for tasks. Customers can use the Oz platform to start and steer Claude Code agents or Warp Agents in the cloud, can use the Warp code review feature to send comments directly to Claude Code in the terminal, and can select the model that best meets their needs.

“We want to provide the best place to build with agents, and for a lot of our customers that means giving them the flexibility to choose their favorite coding agent,” Johnston said. “They’ve invested in tooling and want help building automations, but they want to keep using what they already have.”

Choosing the right Claude model
Choosing the right Claude model

Learn when to use Haiku, Sonnet, or Opus to get better results and stay inside your rate limit. A practical guide to picking the right Claude model.

“With Sonnet 4, the thing we built began working in a way it never had before.”
Zach Bai Head of Product Engineering, Warp

The outcome

800K developers, a new audience for the terminal

Warp now serves 800K monthly developers. The terminal has run 10 million Claude Code sessions to date, with over 400,000 each week. Warp Agent has logged 40 million conversations total, with 65% of those tokens routed to Claude. Users at 56% of the Fortune 500 are now on Warp, including leading engineering teams like Ramp, Peloton, and Docker.

Warp is also picking up an audience no one expected. “People who didn’t know what a terminal was two years ago are now seeking Warp out and downloading it,” Bai said. Marketers and analysts use the terminal as a way into internal CLIs and data tools they otherwise couldn’t reach, with an agent handling the parts they don’t know. Johnston, a marketer herself, uses Warp’s agent with Claude to query internal data directly, getting answers in minutes that previously meant filing a request and waiting on the data team’s queue. “It can create dashboards and charts for me, then push them up onto our dashboard system so I can share them with everyone else,” she said.

Warp’s next focus is expanding on its support for teams using multiple agent harnesses with cross-agent memory. The team plans to add a persistent memory layer to the cloud platform so agents don’t start every task from scratch. “We want it to be multi-harness,” Gupta said. “Whether you’re using Claude Code, our own harness, or another agent platform, your memories carry forward.”

“Whether you’re using Claude Code, our own harness, or another agent platform, your memories carry forward.”
Suraj Gupta Engineering Lead for Agent Quality, Warp