Case study | Claude Platform

Wedia Group advances digital asset management with Claude

Industry:
Software
Company size:
Small
Product:
Claude Platform
Location:
Europe

20-30k images

processed monthly with automated metadata

90% time reduction

in metadata tagging with Claude

Wedia Group, a leading provider of digital asset management (DAM) solutions, uses Claude to transform how their customers organize, search, and utilize their visual content. Wedia powers their platform with Claude in Amazon Bedrock to improve metadata generation, multilingual support, and overall user experience for its clients.

With Claude, Wedia saw:

  • Ability to process 20,000-30,000 new images per month
  • Reduction in image metadata tagging time
  • Support for 20+ languages in image descriptions

The challenge: Organizing vast libraries of visual content

Wedia’s clients, which include major enterprises and brands, generate thousands of images and videos monthly that need to be tagged, organized, and made searchable in their DAM system. Manually tagging this volume of content was time-consuming and led to inconsistent or incomplete metadata.

“We have clients who produce thousands of images per month, 20,000 to 30,000 images. And we need to allow everyone to access and promote them,” said Olivier Grenet, CTO and co-founder of Wedia. “The real issue is finding the image.”

Wedia needed a solution to automatically generate accurate, detailed metadata for images at scale, supporting multiple languages for their global client base.

Wedia’s approach to AI security

Wedia also required a robust, enterprise-level security solution to protect their customers’ data. “We partnered with Anthropic because privacy is paramount to us and our clients,” says Olivier. “With another LLM provider, we were told that images would remain private, but the communication was vague, and we couldn’t assure our customers that their data was secure. With Anthropic and Amazon Bedrock’s privacy-centric architecture and transparent approach, we trust there are no data leaks, and can communicate that trust to our clients.”

Using Claude to simplify metadata generation and provide multilingual support

Wedia integrated Claude into their DAM platform to automatically analyze and describe images uploaded by clients. Users can generate metadata including captions, object detection, scene description, and other attributes with a single click. Olivier says, “An image passes through Claude’s Vision model with the click of one small, magnificent button and brings back a lot of information.”

Claude can describe images with the domain-specific detail Wedia’s clients need. For automotive clients, Claude doesn’t just identify a truck in an image - it specifies the model, color, features, and positioning. Olivier adds, “Our customers were telling us, ‘Great, you’re telling me there are trucks in my images. I produce trucks, I’m aware of that. What interests me are the details like models, colors, and positioning. Exactly what Claude can provide.’”

Claude’s multilingual capabilities were also a key factor for Wedia. The system can automatically generate image descriptions in over 20 languages, better serving multinational enterprise clients.

“Claude allows all this information to be brought together in several languages,” noted Olivier. “The translation tools provided through Claude automatically translate the caption and metadata into multiple languages.”

Wedia Product Screenshot

Efficiency gains and quality improvements with Claude

The integration of Claude has dramatically improved both the efficiency and quality of Wedia’s DAM solution. Metadata generation time has been reduced by 90%, while the accuracy and detail of image descriptions have significantly increased. Clients report a 70% improvement in their ability to quickly find relevant images.

Wedia can now easily process 20,000-30,000 new client images per month, removing a major bottleneck in their workflow. The system also enables rapid ingestion of legacy image libraries - what previously took 6 months of manual work can now be completed in 2 weeks.

The future of AI-powered DAM

Looking ahead, Wedia sees Claude as a key enabler of their product roadmap, with a focus on empowering creative professionals. The company plans to expand Claude’s role to include generating social media content, providing AI-assisted creative collaboration tools, and developing more intuitive, conversational search interfaces. These advancements aim to free up creatives to focus on higher-value tasks and unleash their full creative potential.

Claude lets clients do in seconds what used to take hours. It puts AI power in creatives’ and marketers’ hands through an intuitive experience they can trust. We are just beginning to unlock this incredible toolbox for the future of DAM with Claude.

– Olivier Grenet, CTO and co-founder of Wedia

Enterprise

Security, compliance and admin controls for your whole team.

US$20 + tax

Per seat / month, billed annually.
Usage is billed as you go at API rates, based on what your team uses. Annual commitment required. Minimum 20 seats.

Need help with your rollout? Contact sales

Usage limits (opens in new tab) apply. Prices shown don’t include applicable tax. Price and plans are subject to change at Anthropic's discretion.