Case study | Claude Platform

Windsurf enables collaborative software development agents with Claude

Industry:
Software
Company size:
Small
Product:
Claude Platform
Location:
North America

100M tokens

processed per minute

Nearly half

of code written by AI in companies

Windsurf, a leading AI coding platform, uses Claude to power their revolutionary AI-native IDE (Integrated Development Environment) and Cascade, an intelligent AI coding assistant that helps developers write better code faster.

With Claude, Windsurf:

  • Reached hundreds of thousands of users within their first few weeks of launch
  • Achieved high user retention with daily active users
  • Processes over 100M tokens per minute
  • Powers reasoning and planning capabilities in their Cascade agent
  • Helped companies use AI to write nearly half of their code

Making development more powerful and accessible

Windsurf—with 800,000+ active users and 1,000+ enterprise customers—aims to transform traditional development tools. Their product combines a modern IDE with Cascade, an AI agent that serves as an intelligent coding partner.

“The goal was to determine the frontier—what was possible,” said Anshul Ramachandran of Windsurf. “How can we let every developer dream bigger? How can developers go bigger, better, faster than they could before?”

Choosing Claude for powerful reasoning capabilities

Windsurf’s background in ML infrastructure and years of enterprise experience uniquely positioned them to evaluate and implement AI models effectively. Through extensive work with large enterprises, they developed sophisticated systems for parsing and understanding complex codebases. These capabilities complement Claude’s strengths and enhance its effectiveness.

“Understanding the codebase and improving that technology over time led to a 38% improvement in how often developers accept our AI suggestions,” said Jeff Wang of Windsurf. The impact is significant: “In companies that install Windsurf, nearly half of all new committed code is written by our AI.”

Windsurf chose Claude specifically for its ability to understand and reason about long sequences of development activity. Claude’s extensive context window allows Cascade to maintain awareness of everything that’s happened in a development session, using this history to make better decisions about what to do next.

“Claude powers some of the reasoning and planning parts of Cascade,” said Ramachandran. “When a developer is working, Claude looks at everything that’s happened in their session and figures out the best next steps, maintaining that full context throughout the conversation.”

How Windsurf uses Claude to transform development

Windsurf transforms the AI coding experience by solving two fundamental challenges: speed and codebase understanding. While many AI assistants force developers to wait for responses, Windsurf’s infrastructure expertise enables instant interactions. “Most AI systems make you wait around for results,” said Ramachandran. “We made ours fast enough to feel like a real-time collaboration with the developer.”

This speed combines with Windsurf’s deep expertise in parsing enterprise-scale codebases, refined through years of working with large companies. Unlike typical AI assistants that struggle with complex applications, Cascade can effectively understand and work with production code. “Success with AI in production environments starts with understanding complex codebases,” said Ramachandran. “Without that foundation, even the best AI models will fall short.”

Driving explosive growth and user engagement

Integrating Claude has driven remarkable early adoption of Windsurf. Within just two days of launch, Windsurf reached 10,000 users, with numbers climbing into the hundreds of thousands by the end of week two. Most importantly, users aren’t just trying the platform once—they’re staying and using it extensively.

“At first, we were afraid people would try this out as a novelty or demo, but after looking at the data, we are seeing very high retention numbers and users keep returning daily.”

The platform has value for experienced developers working on production codebases and coding newcomers. Some users are even dropping their existing IDEs to switch to Windsurf full-time, a transition the company hadn’t expected. “We hoped to get there someday, but perhaps not on day two,” said Ramachandran.

Equally validating is how their non-technical users have embraced the platform. “I had our recruiters who’ve never programmed try it. They started building games right away. It just worked,” said Wang. “It gets all the right libraries, creates the files and folders, even writes the documentation. Anybody can be a developer with this.”

Building the future of software development

Windsurf envisions a future where AI amplifies rather than replaces developers, enabling them to tackle bigger challenges and create more value. While the role of developers may evolve to work closely with AI, Windsurf believes this will expand rather than contract software development.

“Software development isn’t about replacing people—it’s about creating value. When you give organizations the ability to build more, they’ll take full advantage of it,” said Ramachandran. “AI won’t reduce the number of developers. It will create more, working in partnership with AI to build bigger things faster.”

Since launch, Windsurf has continued to enhance their platform and Cascade with more of Claude’s capabilities, such as taking image inputs and leveraging Claude’s multimodal features. Their vision goes beyond just improving coding efficiency—it’s about democratizing software development and unleashing human creativity. By putting powerful AI tools in the hands of developers worldwide, Windsurf is helping build a future where anyone can turn their ideas into reality through code.

Enterprise

Security, compliance and admin controls for your whole team.

US$20 + tax

Per seat / month, billed annually.
Usage is charged at API rates, based on what your team uses. Annual commitment required. Minimum 20 seats.

Need help with your rollout? Contact sales

Usage limits (opens in new tab) apply. Prices shown don’t include applicable tax. Price and plans are subject to change at Anthropic's discretion.