Case study | Claude Code

Wiz migrates a 50,000-line codebase with Claude Code, achieving 2x performance gains

Industry:
Software
Company size:
Large
Product:
Claude Code
Partner:
AWS
Location:
EMEA

50,000 lines of Python to Go in ~20 hours

A migration estimated at 2–3 months of specialized engineering effort

1.5x increase in merged PRs

among top 100 contributors, with 90%+ of engineers using Claude Code daily

Claude Code

Anthropic's agentic coding tool. Claude Code understands your codebase, edits files, runs commands, and helps you ship faster.

Read more

Wiz is a cloud security platform with over 2,000 employees that helps security teams gain visibility into their cloud environments, manage security posture, and take remediation steps across the full development lifecycle. Wiz’s Data Security Posture Management (DSPM) team is responsible for scanning customer files across every environment and reading their contents to identify security issues like exposed credentials or sensitive data.

With Claude, Wiz achieved:

  • ~1 day of active development to migrate a 50,000-line Python library to Go — a project estimated at 2-3 human months manually
  • 2x+ faster PDF processing in production, with the new Go library fully replacing the sandboxed Python solution
  • Full codebase ownership, enabling bug fixes and customizations impossible in the original open-source library (including Hebrew language support)
  • A 20,000-line C++ library migrated to Go in 2 days, with Claude Code generating Go assembly code as part of the process
  • 20-30x estimated output multiplication as the team integrates Claude Code across engineering workflows

The challenge: Parsing PDF files at scale

Wiz’s entire codebase is written in Go, a programming language known for its memory safety and security properties. But for one critical task—parsing PDF files—no adequate Go library existed. The PDF specification is decades old, with hundreds of different implementations across applications and devices, making comprehensive parsing extremely complex. As Liron Levin, a software engineer on the DSPM team, explained: “If you go to Reddit or any other blog, you will see tons of questions like ‘how do I solve this in Go?’ and they will tell you, you can’t.”

The only reliable solution was pypdf, a Python library with over 20 years of development and more than 50,000 lines of code. But running Python inside a Go environment meant wrapping it in a resource-intensive sandbox—essentially a mini virtual machine—that hurt performance and couldn’t run everywhere. Some environments used the sandboxed Python approach; others relied on incomplete Go packages. The result was inconsistency: different tools producing different results for the same file.

“We had a large discrepancy,” Levin said. “It made the code more complicated, and I never felt safe just running it. I wanted to fix this for two years, but the manual effort to port 50,000 lines of a 20-year-old Python library to Go would have taken two to three months of a highly specialized engineer’s time. No product manager would ever prioritize that.” The project stayed on the backlog.

The solution: From experiment to production in 20 hours

The team’s initial use of Claude Code was simple: understand unfamiliar code faster. But within a short time, the use case expanded. They use it to review code, plan architecture, and get up to speed on codebases they’ve never touched.

When Levin evaluated tools for the migration project specifically, Claude Code’s contextual understanding was the differentiator. “Its problem-solving abilities are on another level compared to other tools,” he said.

Levin tried the migration on a Saturday. Within one hour of prompting, the basic functionality was working against hundreds of test PDFs. After roughly ten hours of iterative development, the new Go library handled all 500 of his pathological test cases. “I was amazed,” Levin said. “It reminds me of the best developer in the world.”

Claude Code migrated the 50,000-line Python library into an 18,413-line Go codebase in roughly 20 hours—10 hours of active development and 10 hours of testing. Liran Benodis, the DSPM team lead, put it simply: “This project would never have happened without Claude Code. The amount of effort and time that we would have needed to invest—we just wouldn’t do it.”

But migrating the code was only part of the challenge. When Levin deployed the new library to production with a feature flag, 99% of results matched the original—but the remaining 1% required debugging against real customer data. Since this sensitive data had to remain on-premises, Levin developed what his team calls ‘polymorphic zero-knowledge debugging.’ He would ask Claude Code to generate a diagnostic tool that extracts only structural, non-sensitive information about a problematic file, run that tool in a secure sandbox environment, and feed the redacted output back to Claude.

Through five to ten iterations per file, Claude could identify and fix bugs without ever seeing customer data. The team resolved 20 to 30 distinct issues this way.

The results: Impact across the engineering organization

The new library was deployed to production within days and now processes PDFs at least 2x faster than the original Python implementation, while eliminating the resource-intensive sandboxing that had constrained the team. The partnership with Anthropic runs across several layers — the team uses Claude Code for engineering work, and Wiz’s broader AI platform (including its ASKI agentic platform and Mikaii assistant) is built on Claude models via Amazon Bedrock.

The migration gave the team full ownership of their PDF parsing for the first time. They consolidated fragmented implementations into a single codebase that runs consistently across all environments—CLI tools, cloud buckets, and virtual machines. For customers, this means consistent, faster scanning results regardless of where their files live, which is core to the DSPM promise. Issues that were previously unfixable in the open-source library, like inadequate Hebrew language support, could now be patched directly.

Levin then completed a second migration: converting fastText, a 20,000-line C++ data classification library, to Go in just two days—including Claude Code writing Go assembly code. The resulting 5,434 lines of verified Go code passed 100% of model validation tests. Across Wiz more broadly, the top 100 contributors have seen a 1.5x increase in merged PRs since adopting AI coding tools, with more than 90% of engineers now using Claude Code as part of their daily workflow.

“It enables us to do stuff that we wouldn’t even consider,” said Benodis. “Nowadays, when we’re planning our workload, we just multiply it. We can do 20 to 30 times the things we did before.”

Wiz’s engineers now consult Claude Code before reaching out to colleagues, use it to plan and execute new features, and review code with it as a standard part of their workflow. Some developers have moved away from traditional IDEs entirely, working primarily through Claude Code. The team has also built custom MCP connectors for their monitoring systems, enabling Claude Code to help detect and debug issues in production and test environments.

Benodis sees the current mission as embedding Claude Code into every part of the development process. The team is also building an agent powered by Claude that monitors code in production, detects bugs and anomalies, and surfaces issues before they escalate. Individual developers now run multiple Claude Code instances simultaneously, each working on separate features in parallel. “It can’t get any better than this,” said Levin. “It makes things that were impossible, possible.”

‍

Claude Code on the web

Delegate coding tasks directly from your browser. Kick off multiple sessions in parallel across repositories, with real-time progress tracking.

Read more
“This project would never have happened without Claude Code. The amount of effort and time that we would have needed to invest—we just wouldn’t do it.”
Liran BenodisTeam Lead, Data Security Posture Management, Wiz