Case study | Claude Platform

Wondr Health scales trusted health coaching with Claude

Try Claude
Contact sales
Industry:
Software
Company size:
Startup
Partner:
AWS
Blank Metal
Location:
North America
700+ questions tested by Wondr's team
before any real participant met their AI coach
Onboarding time reduced
From 30 to 60 minutes into a 10-minute guided conversation

Wondr Health is a digital health company whose behavior-based weight management program is offered to employees as part of their employer-sponsored benefits plan. The program combines a structured curriculum, human coaches, and accountability tools to make lasting change possible for participants. To bring that experience to more people, Wondr partnered with AI-native engineering firm Blank Metal across a three-sprint engagement to build Wonda, an AI-powered coaching layer that extends Wondr's human coaches rather than replacing them. The coach is powered by Claude through Amazon Bedrock. Its first phase, now built, tested, and heading into a beta rollout, reshapes the onboarding experience, one of the most critical moments in the program.  

With Claude, Wondr Health built:

  • An AI coaching layer that reduces onboarding time from 30 to 60 minutes into a 10-minute guided conversation, without shortening the relationship it leads into
  • A testing console that let clinical and coaching teams put 700+ questions through Wonda across six user personas, without engineering support
  • A parallel safety subagent that monitors every conversation turn and escalates to human coaches through Zendesk
  • Onboarding conversations grounded in Wondr's actual curriculum through a retrieval augmented generation (RAG) pipeline
  • A coach that keeps improving through automated evaluators, scored human evaluation rounds, and full conversation tracing

The challenge

Advancing Claude in healthcare and the life sciences

Transform healthcare from insight to action

Read more
Advancing Claude in healthcare and the life sciences
Next

Transform healthcare from insight to action

Next
Advancing Claude in healthcare and the life sciences

Transform healthcare from insight to action

Earning trust in a 10-minute window

Weight loss journeys are complex and different for every participant, and Wondr's results rest on the coaching relationships that guide them. The company wanted to scale its programs to serve more people while making those relationships stronger, and the place to start was the beginning. Participants arrive at program launch with questions about what they signed up for and how the program will help them, and the trust-building that historically took a human coach 30 to 60 minutes now happens in a 10-minute digital window. Getting that window right matters for everyone: participants who don't find their footing early can drop off before the program has a chance to work, a loss for their health, for the employer paying for the benefit, and for Wondr's retention. 

Coaches were stretched thin fielding high-volume, repetitive questions while needing to analyze data across systems to understand a single participant's situation. And Wondr's existing Zendesk bot had surfaced something unexpected: participants were asking questions anonymously that they wouldn't ask a human, which highlighted a great opportunity.

To build the answer, Wondr Health brought in Blank Metal, an AI-native engineering firm that helps enterprises take AI from pilot to production and runs its own operations on Claude before deploying anything for a client. "Wondr is a great service built on strong coaching relationships,”  said Elli Rader, the firm's Chief Revenue Officer. “They wanted to test how AI could help them scale their programs to serve more people without compromising the coaching quality that makes them who they are.”

The solution

Claude for Healthcare

Claude helps healthcare organizations move faster without sacrificing accuracy, safety, or compliance. Less administrative work, more time with the people you serve.

Read more
Claude for Healthcare
Next

Claude helps healthcare organizations move faster without sacrificing accuracy, safety, or compliance. Less administrative work, more time with the people you serve.

Next
Claude for Healthcare

Claude helps healthcare organizations move faster without sacrificing accuracy, safety, or compliance. Less administrative work, more time with the people you serve.

A model to trust with sensitive conversations

Blank Metal came in planning to build on Claude. Wondr needed "an AI coach that could stay clinically accurate and know when to hand off to a human," said Blank Metal’s Healthcare practice lead, Jason Dehler. "That's not a task you can afford to get wrong."

Wondr’s team selected Claude for its empathy. “We came in with a plan to use Claude from the start,” the team said. “For a healthcare use case, we needed a model that could handle sensitive, emotionally loaded conversations with accuracy, empathy, and no hallucinations."

The infrastructure choice followed the team's guiding principle of using proven, dependable tools chosen for production reliability, not novelty. Running Claude on Amazon Bedrock fit exactly that. "In healthcare, you're not running experiments on users," Dehler said. "You need a model you can trust to stay in bounds, respond with clinical accuracy, and escalate appropriately if something goes wrong."

The plan also called for a parallel safety agent monitoring every conversation turn, and that design depends on the primary model staying on-task and the safety model having clear signal. Claude's instruction-following provided both. The coaching voice mattered just as much: Wonda needed to be warm, clinically grounded, and specific to Wondr's coaching voice, especially for someone asking sensitive questions about their weight.

Production architecture with safety at the center

Wonda was designed to extend Wondr's human coaching into the first 10-minute interaction with the program, at scale. First, Wonda collects a participant's "My Why," guides goal setting, answers questions grounded in the curriculum, and starts building the kind of trust that then leads them to the human coach. "It’s not a generic chatbot, but a purpose-built coaching presence," the Blank Metal team says.

The architecture was designed for production from day one, not as a prototype. The team established Wonda's behavior on synthetic data outside Wondr's systems, keeping real participant health information out of the build while surfacing the modernization work Wondr's environment would need for production. Claude sits at the center of an agentic architecture handling participant conversations: personalized onboarding, goal setting, and answers grounded in Wondr's curriculum through a RAG pipeline. 

Claude Opus 4.5 powers the coaching agent's reasoning, Claude Sonnet detects escalation scenarios in the safety subagent, and Claude Haiku runs the automated evaluations as an LLM judge, all through Amazon Bedrock. At every conversation turn, the safety subagent checks the input and conversation history for clinical risk, off-topic behavior, and escalation triggers. When it fires, it automatically creates a Zendesk ticket with the risk level and a full conversation summary, gated for human coach follow-up based on severity.

An API gateway screens every request, handling authentication, rate limiting, and participant data filtering before anything reaches the model. LangGraph handles orchestration and LangSmith captures full conversation tracing, so every interaction is logged and inspectable. Custom automated evaluators run verbosity checks and content accuracy scoring. And a Next.js testing console on Vercel gave Wondr's clinical and coaching teams direct access to test Wonda's responses across six user personas, each built with realistic simulated metadata, without needing engineering support.

Wondr accelerated the build by showing up prepared. The company came in with user personas, program content, escalation guidelines, and a personality document, which compressed weeks of discovery into days.

That preparation carried into evaluation. The hardest problem in the engagement was trust, on two fronts at once: end users would have to trust Wonda in sensitive conversations, and Wondr's clinical team had to trust Wonda enough to put it in front of them. The persona and safety design addressed the first; the evaluation earned the second. Internal Wondr employees adopted personas and put 700+ questions through the system, covering onboarding workflows, human escalations, and specific questions about Wondr content, alongside automated evaluators and two rounds of scored human evaluation. The testing console is what earned the clinical team's trust: "Getting them into the tool early, as a partner in evaluation, not a gate at the end, was what built that confidence," the team said.

"You need a model you can trust to stay in bounds, respond with clinical accuracy, and escalate appropriately if something goes wrong."
Jason Dehler,
Healthcare practice lead, Blank Metal

Next

Next

The outcome

Measured quality and trust earned on both fronts

Wonda delivers onboarding in a 10-minute conversation, compressing what historically took a coach 30 to 60 minutes, now allowing participants to get to human coaching more efficiently. Between the two human evaluation rounds, Wonda's scored response quality kept improving, with strong reception on tone, empathy, and personalization from the coaching and clinical teams, the two groups who needed to trust Wonda most.

The deeper result echoes what the Zendesk data first revealed: evaluators told Wonda things they wouldn't tell a human coach. An AI coach that earns enough trust to surface those questions, and answers them accurately and safely, points to support participants weren't getting before, and to a new input into Wondr's care model.

The design also keeps coaches at the center: every repetitive onboarding question Wonda takes on is meant to free a coach for the conversations that require a human. The coaches' expertise, empathy, and clinical judgment remain the core of the program. "The hybrid model was the design principle from day one: AI handles scale, humans handle depth," the team said. 

Phase 1 was scoped to prove the experience works before putting it in front of real participants. Phase 2 does exactly that: a beta rollout measuring retention and activation. The published research behind Wonda's design suggests what's possible: in comparable programs, AI onboarding has shown 13.6 percentage points higher completion than traditional onboarding, and roughly 2x retention with empathetic persona design.  Those are the outcomes Wonda is being built toward.