Case study | Claude Code

Wordsmith uses Claude to transform legal operations from 4-day bottlenecks to 4-minute workflows

Industry:
Legal
Company size:
Small
Product:
Claude Code
Location:
Europe

4 minutes instead of 4 days

Complex 400-page contract reviews with 300-point compliance checks completed in minutes rather than days

20-30% faster feature development

Engineering velocity improvement using Claude Code across the development team

Wordsmith builds AI-powered legal technology specifically for in-house legal teams, helping them service their organizations more effectively through contract review, agreement drafting, and seamless system integration. Founded by CEO Ross McNairn, a former lawyer turned CTO, the company serves thousands of legal teams from Fortune 500 companies to leading technology firms.

Wordsmith chose Claude after comprehensive evaluation across 40 different use case categories. The platform scored approximately 30% better than alternatives in their legal evaluation suite—a massive change when they typically saw single-digit improvements. Beyond technical performance, Claude’s trustworthy brand proved critical for risk-conscious legal departments, making it “a much easier sell” according to McNairn.

With Claude, Wordsmith:

  • Transforms days into minutes: Processes 400-page contract bundles with 300-point compliance checks in 4-5 minutes
  • Produces professional legal documents: Creates properly structured agreements that understand the blueprint of good legal writing
  • Maintains jurisdiction compliance: Ensures data remains ephemeral and jurisdiction-locked for EU and US requirements
  • Accelerates development: Powers engineering workflows with 20-30% velocity improvements through Claude Code
  • Enables instant legal guidance: Provides immediate, accurate responses when legal teams aren’t available

The impossible balancing act

In-house legal teams faced a fundamental problem: business teams needed instant legal guidance, contract reviews, and document drafting, but legal departments remained understaffed and overwhelmed. A single contract review bundle could contain 400 pages across multiple agreements, taking paralegals three to four days to analyze against compliance playbooks. Meanwhile, business decisions waited.

The technical challenge proved equally daunting. Legal documents require precise formatting, specific language, and contextual understanding that general AI models couldn’t deliver. “Not all AI is created equally when you’re a lawyer and you care about the output,” explained Ross McNairn, CEO of Wordsmith. Existing solutions produced “homogenized” documents that looked AI-generated rather than professionally crafted.

Data privacy concerns, especially in the European Union, created additional barriers. Legal teams needed absolute clarity on data handling, jurisdiction controls, and the ability to provide detailed security documentation to their own clients. Without these guarantees, adoption remained impossible regardless of technical capabilities.

Wordsmith implemented Claude as the core of their drafting engine after their model-agnostic evaluation framework “lit up green” across the board. The integration with AWS Bedrock provided the infrastructure control they needed—ephemeral data handling, jurisdiction locking, and scalability across regions.

The implementation transformed Wordsmith’s most complex workflows. The platform now processes email bundles with hundreds of pages of contracting data, deconstructing agreements, analyzing them against 300-point playbooks, scraping linked documents, and producing fully marked-up Word documents with high-90% accuracy. “This does what would have taken 3 or 4 days from a paralegal,” McNairn explained.

“If it’s spitting out a really average homogenized NDA, it’s not that helpful,” said McNairn. “But if you’re getting something that structurally understands the blueprint of what a good legal document looks like, that brings you into a whole different league of usefulness.”

The engineering team also adopted Claude Code extensively, dropping many licenses in favor of Claude’s development environment. This shift delivered 20-30% improvement in developer velocity, accelerating feature development across the platform.

Beyond the technology, Claude’s positioning mattered for Wordsmith’s clients. “Claude’s got great positioning in terms of this ICP and how trusted it is by lawyers because of how seriously they take the ethical components,” McNairn noted. The lack of controversy and strong ethical stance made Claude easier to sell to risk-averse legal departments.

The outcome

Today, Wordsmith powers thousands of legal teams with Claude at its core, fundamentally changing how in-house counsel operates. The drafting capability, previously “fairly useless,” became the platform’s most-used feature after implementing Claude. Usage frequency per user doubled within months of the upgrade.

The transformation extends beyond efficiency metrics. Legal teams no longer function as bottlenecks but as accelerators. Product teams get instant legal guidance. Sales teams receive contract reviews in minutes. Engineering teams access compliance checks without waiting. The entire organization moves faster.

“We think that in-house legal is effectively going to become the tendrils that spread through the entire company and accelerate every single team,” predicted McNairn. “Imagine if you had a lawyer on demand, instantly available whenever you needed them, that was personalized perfectly and controlled for your company. The role of legal could be 100x more impactful than they currently are.”

The platform now serves organizations ranging from major UK PLCs to NASDAQ-listed companies, passing stringent security reviews including Anthropic’s own legal team evaluation. The combination of technical capability and enterprise-grade security enables legal teams to deploy AI assistance across their entire workflow while maintaining compliance standards.

Looking ahead, Wordsmith plans to use Claude for precision across large bodies of data, using robust context windows without degradation for complex legal analysis.

“We’d love to provide them the rails to deploy that over the next couple of years,” said McNairn about empowering legal teams. “To do that in a way that doesn’t slow people down and actually accelerates them would make them far more effective.”

‍

“Not all AI is created equally when you’re a lawyer and you care about the output.”
Ross McNairn CEO of Wordsmith