Case Study

World Wide Technology brings enterprise infrastructure customers faster quotes and sharper insight with Claude

Industry:
Software
Company size:
Large
Product:
Claude Code
Location:
North America

~9,000 employees a month

using Claude, WWT’s most-used AI tool

75% faster

to prepare a routine quote for review

World Wide Technology (WWT) is a privately held global technology solutions provider with more than 35 years of experience, delivering AI and data, cloud, cybersecurity, networking, data center and automation solutions to enterprises, public sector organizations and service providers. Much of the infrastructure it builds for Fortune 100 companies, hyperscalers and major telecom carriers is configured in WWT’s integration centers before it ships, but every project starts earlier, with a deal WWT must win. Claude now helps WWT’s teams prepare the quotes and research behind those deals, and WWT runs as its own customer zero for Claude, proving each use on its own business before bringing that experience to the organizations it serves.

That work came to Claude from the bottom up. WWT gave its employees Claude, encouraged them to experiment, and watched them start solving problems that had never made anyone’s priority list. Employees have since found hundreds of uses for Claude, from preparing quotes to researching customers.

With Claude, World Wide Technology:

  • Grew from a couple hundred Claude users in its first month to about 9,000 a month, more than any other AI tool at WWT
  • Prepares routine quotes for review in about 5 minutes instead of 20 to 30, across 300 to 400 quotes a month in an early pilot
  • Gives sales engineers the research for customer conversations through market scan, a tool that failed twice under traditional delivery before business teams prototyped it with Claude
  • Moves ideas from prototype to production faster than before, backed by engineers who moved to agentic coding with Claude

The challenge

Every infrastructure deal is designed for one customer

WWT’s business runs on large-scale buildouts of technology infrastructure, as Chad Bockert, SVP of WWT’s AI Transformation Office, describes it, and demand for that work has climbed as enterprises take on AI and data center projects around the world. Each of those projects arrives with a design unique to the customer behind it, so the work of winning a deal starts over every time.

Quoting is where that custom work weighs the most. Sales operations owns WWT’s quoting process, and Greg Schloemann, VP in the AI Transformation Office, described selling hardware and software solutions to the largest accounts as “very complex and very customized when you’re dealing with Fortune 100 customers.” Even a routine quote took a sales operations advisor 20 to 30 minutes to assemble from supplier platforms and WWT’s own systems, and every manual step was another chance for an error to reach the customer.

The people closest to that work, sellers and sales operations, usually knew which tools would make it easier. Building those tools fell to IT, though, and IT’s list was already long. Since 2023, WWT’s CEO has asked every executive to own a plan for growing AI in their part of the business, with about 50 leaders reviewing progress every Monday morning, so requests for new tools kept arriving faster than IT could build them.

Some ideas never made it into the queue, and some that did still fell short. Market scan, a research tool WWT’s sales engineers wanted for preparing customer conversations, is the clearest example. “We tried and failed twice to build that application,” said Marc DeSantis, Senior Director responsible for WWT’s AI Center of Excellence. As long as business teams had to wait for IT to build their tools, the work behind each deal would stay as manual as it had always been.

The solution

Claude for engineers first, then everyone else

WWT’s engineers were the first to adopt Claude. When WWT began using Claude in February 2026, Claude Opus 4.5 had already changed what the company’s engineers expected from AI-assisted development, and WWT built an AI-native engineering summit around it. “All the things that we’ve been talking about for the last two years are actually real now,” DeSantis explained. “We can actually start to use agent coding, and not just line-by-line autocomplete.”

WWT’s case for Claude came down to two things. The first was the kind of work Claude could take on. The coding tools WWT’s engineers had tried before were falling short, DeSantis said, while Claude could work as an agent, carrying a coding task through many steps instead of suggesting code one line at a time, and that difference quickly made it one of the engineers’ preferred tools. The second was that the same capability could reach everyone else at WWT. Claude Code gave engineers an agent for building software, and Claude gave sellers, sales operations, and every other team an agent for their own work, so the company could put one set of tools in front of engineers and business teams alike and govern access to company data in one place.

With engineering on board, WWT took Claude to the rest of the company in April, when a workforce AI summit gave every employee Claude Cowork, Claude Code, and Claude’s premium models. Access to Claude was only half of the rollout, because a tool that can’t reach company data can’t do much of the company’s work. WWT brings structured data in through endpoints and unstructured data through a dedicated platform, and both feed MCP servers that sit behind gateways controlling who can see what. Employees also got an environment where they can publish and host the applications they build, which meant a business team with an idea no longer had to wait in IT’s queue to see it working.

From idea to prototype to production

What followed was a new way for business teams and IT to work together. Business teams now prototype the tools they need in Claude, and IT takes the ones that prove themselves and hardens them into enterprise applications. Letting the people who own a process build it first, Schloemann said, shows IT how the work really runs, and the question then becomes how to harden that prototype into something every employee can use.

Quoting shows the efficiency this path produces. Sales operations built Claude automations that work across supplier platforms and WWT’s own systems, starting with routine quotes, and in a pilot on a few programs they now prepare 300 to 400 quotes a month. A quote that once took an advisor 20 to 30 minutes to assemble is ready for that advisor’s review in about 5, and built-in validation confirms that the bill of materials, the list of hardware and software in the configuration, matches what the customer asked for and carries the correct pricing from WWT’s vendors. “Claude is starting to change how our Sales Ops team spends its time,” Schloemann said. “With our initial launch, we’re automating routine quotes, which frees our advisors to focus on the complex, high-value work that needs a human touch, and to spend more time supporting our sellers and customers.”

Market scan shows the growth side. On its third attempt the tool finally came together, because this time business teams shaped it with Claude the way they needed it to look. Market scan now handles the research behind each customer engagement, which gives WWT’s sales engineers more of their time for the conversation itself.

A new pre-sales application followed the same route. Business users built most of it with Claude, and WWT is now taking it through security review so it can reach sellers across the company. Bockert sees it as a growth story more than an efficiency one, because it gives sellers a different way to show up with their customers, and because it is exactly the kind of project that “would have never made a priority list.”

Engineering is what lets all of this scale. The same engineers who moved to agentic coding with Claude in February are the ones who harden business prototypes for company-wide use, so a tool that starts with one team can reach everyone who needs it. For Schloemann, that has been the biggest win, getting from idea to prototype to production much faster than WWT otherwise would.

“I don’t think we fully anticipated the adoption that we would see across the workforce with Claude,”
Chad Bockert SVP, AI Transformation Office, World Wide Technology

The outcome

Sellers who arrive at customer meetings better prepared

For WWT’s customers, the change shows up in the deal itself. Routine quotes come back faster and with less room for human error, and the advisors who used to assemble them now spend more of their time on complex configurations and on the sellers and customers who depend on them. Sales engineers arrive at meetings already briefed by market scan, and as the pre-sales application reaches more of the company, more sellers will have a new way to engage the customers they serve.

Claude usage grew from a couple hundred people in the first month to about 9,000 a month, more than any other AI tool at WWT, and those employees have built more than 200 custom skills. “I don’t think we fully anticipated the adoption that we would see across the workforce with Claude, especially around Cowork,” Bockert said. The shift shows up across the company as well. In WWT’s most recent Great Place to Work survey, the share of employees using AI rose from 57% in 2025 to 80% in 2026, above the industry benchmark of 70%, and more employees said they are excited about AI, trust that it is used fairly, and find that AI tools help them.

With hundreds of uses now running, WWT’s next step is to focus on the ones that deliver the most value to WWT and its customers. “This has been a year-long hackathon, for lack of a better term,” DeSantis said. “Now we’re trying to figure out what levers we pull, what constraints we put in place, and what kind of governance we add to really focus on the efforts that are providing the most value to the organization.”

“Claude is starting to change how our Sales Ops team spends its time. With our initial launch, we’re automating routine quotes, which frees our advisors to focus on the complex, high-value work that needs a human touch.”
Greg Schloemann VP, AI Transformation Office, World Wide Technology