Case study | Claude Platform

WRTN pioneers AI entertainment and storytelling across Asia with Claude

Industry:
Entertainment
Company size:
Small
Product:
Claude Platform
Location:
Asia Pacific

4.5 million

monthly active users

Closing the gap

with larger competitors in Asian market

WRTN, a leading consumer AI aggregator in South Korea and Japan, uses Claude to power natural, engaging character interactions and creative storytelling for millions of users across Asia.

With Claude, WRTN:

  • Serves 4.5 million monthly active users
  • Provides AI interactions in traditional Korean across entertainment, companionship, and productivity use cases
  • Is rapidly closing the gap with larger competitors in the Asian market

Meeting the need for accessible AI

South Korea's AI landscape reveals a significant divide in user adoption. On one end, there are hyper-advanced users who spend hundreds of dollars weekly on AI interactions, chatting with AI characters for hours using open-source clients and their own API keys. On the other end—particularly among those over 40—many are unfamiliar with AI technology. As Djay Lee, CPO and co-founder at WRTN, explains, "There's a big gap between early adopters who are really into this technology and the masses who don't know how to use it properly. We focus on bridging that gap." By making sophisticated AI technology accessible to everyday users, WRTN is closing this divide between power users and the mainstream population, potentially reaching millions in the densely populated, tech-savvy market who haven't yet embraced AI.

Building an AI platform for Asia

WRTN operates as a consumer AI aggregator, making advanced AI technology accessible to users in South Korea and Japan. Their approach follows a proven pattern in Asian markets, where local tech startups have successfully competed with global players by aggregating services and creating deeply loyal customer bases in densely populated areas. "In the last couple of decades in Korea, Japan, and the broader Asian market, we've seen local tech startups outcompete big techs by aggregating and localizing services and creating high loyalty customers in a dense population," explained Lee.

WRTN's platform aggregates AI services across three key domains: companionship, entertainment, and productivity. This approach allows them to cater to a wide range of user needs, from personal AI assistants to creative writing tools and productivity enhancers. By focusing on these core areas, WRTN is positioned to capitalize on the growing demand for AI-powered solutions in daily life and work contexts across Asian markets.

Transforming digital entertainment and connection

In Korea's fast-paced, urban environment, where maintaining traditional social connections is challenging, AI fills a crucial role. "If you're living in the city, you want to have meaningful connections with your friends, families, and loved ones. But often, you can't be and you're very lonely," explained Lee. WRTN's platform addresses this need through interactive storytelling and AI companionship.

The platform has revolutionized how users engage with creative content. Instead of passive consumption of web novels or comics, users now actively participate in dynamic stories. "Before this product, I spent 20 to 50 bucks a month for web novels and webtoons. Now I just use the character chat because it writes endless stories just for you," said Lee.

How Claude powers creative engagement

Through Claude, WRTN enhances its platform with AI capabilities. In entertainment, Claude powers hundreds of thousands of interactive story characters, creating experiences that transcend traditional storytelling. "It's not just about adventure gaming and role play," said Lee. "A big part of it is consuming a story. You don't know exactly where Claude's taking you, but sometimes you end up in a really entertaining and cool plot and world."

For companionship, WRTN leverages Claude's conversational abilities to develop AI companions that engage in meaningful dialogue while maintaining appropriate boundaries. Unlike character interactions with specific storytelling roles, these companion experiences aim to create "a new form of socialization between a human and an AI," explained Lee. The company carefully tests different models to ensure these interactions feel natural, meaningful, and safe.

For productivity, Claude helps users enhance their written communication with more natural, polished language. "We use Claude for rewriting," said Lee, noting that Claude’s ability to understand and maintain context makes it effective.

Why WRTN chose Claude

WRTN selected Claude for its superior ability to engage naturally with users, particularly in Korean. "Claude has a more natural Korean tone and emulates human language better, understands intent, and knows how to speak sentimentally," said Lee. They also chose Claude for its ability to strictly follow prompts compared to other models, making it ideal for character-based interactions.

These capabilities mark the beginning of WRTN's vision of a fundamental transformation in human-AI interaction. As the technology evolves and becomes more accessible, WRTN is positioning itself at the forefront of this cultural shift in Korea and beyond.

Looking ahead to an AI-augmented future

WRTN envisions a future where AI unlocks new realms of human creativity and connection, especially in tech-forward markets like South Korea. "AI enables deeply personal experiences at scale," said Lee, emphasizing AI's potential to enhance human interactions. Although urban life can challenge traditional connections, WRTN views AI as a tool to boost creativity, expression, and relationships. Expanding across Asia, WRTN plans to use Claude's capabilities to realize these possibilities, creating new channels for imagination and connection. Their vision celebrates AI's potential to amplify what makes us human—our creativity, our need for connection, and our drive to explore new frontiers of experience.