Case study | Claude

How YMCA South Australia is building an AI-powered nonprofit with Claude

Industry:
Beneficial Deployments
Company size:
Large
Product:
Claude for Nonprofits
Location:
Asia Pacific

10–15 hours saved per week for key users

Time redirected from production work to strategy and community impact

< 30 minutes to produce operational reports

that previously took a full day, with cross-site benchmarking, trend analysis, and recommended actions

YMCA South Australia is a nonprofit social enterprise delivering recreation, aquatics, gymnastics, children’s services, and allied health programs across more than 65 locations in South Australia. With around 1,250 staff and over $50 million in annual revenue predominantly through government contracts, the organization operates with a small corporate services team relative to the network it supports.

With Claude, YMCA South Australia achieved:

  • Less than 30 minutes to produce operational reports that previously took a full day, with cross-site benchmarking, trend analysis, and recommended actions
  • 10–15 hours saved per week for key users across analysis, document production, and communications
  • Branded template production cut from 2–3 hours to 20 minutes
  • 20–30% time savings on tender content creation, with measurable improvements in submission quality
  • 20+ custom skills built to encode organizational knowledge, brand standards, and operational procedures

The challenge

A small corporate team for a large network

YMCA South Australia’s corporate services team handles marketing, technology, finance, risk, and people and culture for its entire 65-site network. “Every dollar we earn goes back into the communities we serve, so the tools we adopt need to create real operational value,” said Devan Seamans, Head of Marketing and Technology at YMCA South Australia.

The challenge was one of scale. The network spans 16 recreation contracts (aquatic centers, fitness facilities, gymnastics centers), around 50 after-school care and early learning sites, as well as specialist programs, from metro Adelaide to regional centers like Port Lincoln and Whyalla. Each generates its own membership, attendance, financial, and program data. Comparing and analyzing performance across sites was challenging with multiple databases and thousands of records, and the manual effort meant it wasn’t happening as often or as deeply as the organization needed. A high volume of communications, operational documentation, tender submissions, and stakeholder reports also needed to be produced with limited capacity to do so.

“We needed a way to multiply output,” Seamans said. “Our goal was to reduce time on repeatable, structured work so the team could focus on strategy and relationships.”

Nonprofits
Nonprofits

Turn limited resources into lasting impact. Generate grant proposals, track program outcomes, and free your team to focus on serving your community.

Read more

The solution

Why YMCA South Australia selected Claude

Adoption started organically: one team member began using Claude personally, the value became clear quickly, and the use cases expanded.

As the organization evaluated how to scale AI use responsibly, values alignment mattered. YMCA South Australia handles sensitive data across children’s services, health programs, and employment records. Not all that data touches AI tools, but the organisation needed confidence that its AI platform had the governance framework to match its own obligations. “We work with children, health data, and government contracts. We needed an AI partner that takes that seriously, not just in their marketing but in how they build the product,” explained Seamans. “Anthropic’s approach to safety and the enterprise controls they’ve invested in gave us confidence to build on the platform.”

Moving to Claude for Nonprofits represented a commitment to consolidating on one tool across the organization, reducing overhead for security, compliance, and billing while creating a cohort of users learning together. Implementation was deliberately phased: personal adoption to prove value, then organizational rollout with SSO enforcement and domain capture, followed by ongoing infrastructure work including custom skills, MCP integrations, and an AI Acceptable Use Policy. “The technical implementation was straightforward,” noted Regan Marshall, IT Manager at YMCA South Australia. “The bigger investment has been in change management. AI requires a fundamentally different way of thinking about how to approach work, and that shift takes time.”

10–15 hours

saved per week, with time redirected to strategy and community impact

“Hours saved doesn’t really capture it. I’m delivering projects now that I’ve always wanted to do but never had the capacity for.”
Devan SeamansHead of Marketing and Technology, YMCA South Australia

The outcome

Building organizational intelligence with custom skills

Operational reports that once consumed a full day to compile can now be produced in less than 30 minutes, freeing site managers to spend that time on programs and community relationships. Tender submissions, the proposals YMCA South Australia writes to win and retain government contracts, now reflect a depth of research, financial modeling, and stakeholder alignment that would be difficult to achieve manually in available timeframes. And work that once required contracted developers, including HTML/CSS development, email template coding, and integration troubleshooting, is now handled internally.

“The biggest shift has been the ability to interpret and synthesize large, complex datasets and contexts, faster and more thoroughly than our team could do manually,” Seamans added.

“Hours saved doesn’t really capture it,” said Seamans. “I’m delivering projects now that I’ve always wanted to do but never had the capacity for. A project that would have taken a week is now feasible in a day, and often at a higher quality because Claude holds the organisational context I’ve built up over months. The more I use Claude, the more I learn how to integrate it into my day. That compounds.”

When a new fitness studio launched at one of the recreation centres, Claude produced email sequences, social media content, a marketing plan with competitor analysis, and website copy within days. Work that would normally take the marketing team weeks was delivered at a quality that needed minimal revision, freeing the team to focus on the launch itself rather than content production.

Another use case has been institutional knowledge capture. YMCA South Australia built more than 20 custom skills that encode organizational knowledge, brand standards, and operational procedures. That knowledge is now documented, consistent, and accessible rather than reliant on individual staff members. When someone goes on leave or moves roles, the skills provide continuity.

A related emerging use case is structured site autonomy. Custom skills allow center managers to independently flesh out new program concepts: reviewing financials, checking organizational alignment, and developing rough ideas into well-structured proposals without corporate services involvement at the ideation stage.

“Children’s Services have a handful of risk assessments per site that all need to meet specific criteria from legislation but also have details tailored to the physical location,” explained Marshall. “With a bit of context and a few examples, we have a skill that can read the draft risk assessment, compare it to the legislation, and determine if the controls are specific enough to that site. Instead of providing a risk assessment as a result, it provides coaching questions that address the gaps. The director of the site still needs to do all the work; they have just been provided direction.”

For Marshall, that distinction mattered. Claude wasn’t producing the risk assessment; it was reviewing one and coaching the site director on what to fix. “The reframing of the task from writing a risk assessment with AI to writing feedback on a risk assessment was a significant moment for me,” Marshall said. “It shifted my perspective on making AI work more human-focused rather than result-focused.”

Looking ahead

Claude is now formally embedded in YMCA South Australia’s FY27–30 organizational strategy, which includes a more integrated data foundation. Near-term priorities include broader adoption through phased change management, expanding custom skills for structured site autonomy, and packaging AI tools so any staff member can access them.

“Claude is already proving what’s possible with individual data exports,” said Seamans. “The future for us is about Claude becoming embedded infrastructure: a core part of how we operate, report, and serve our communities.”

“We work with children, health data, and government contracts. We needed an AI partner that takes that seriously, not just in their marketing but in how they build the product.”
Devan SeamansHead of Marketing and Technology, YMCA South Australia