Case study | Claude Platform

Yoodli turns high-stakes sales conversations into repeatable practice with Claude

Industry:
Software
Company size:
Startup
Product:
Claude Platform
Location:
North America

23% more deals closed

by sales reps who practice three or more scenarios per week on Yoodli

1,600+ manager hours recovered per quarter

at Snowflake after replacing manual roleplay sessions with Yoodli’s AI-driven practice

Yoodli is a secure, experiential learning platform that uses AI sales roleplays to help enterprise teams practice high-stakes conversations before they happen. Sales reps rehearse discovery calls, customer success teams prepare for escalations, and leaders practice difficult feedback conversations, all against AI personas that listen, push back, and stay in character. Organizations including Snowflake and Google Cloud use Yoodli to train thousands of employees at a time.

With Claude, Yoodli achieved:

  • 23% more deals closed by reps who practice three or more roleplay scenarios per week
  • 1,600+ manager hours recovered per quarter at Snowflake, their customer, who previously spent manager time running manual roleplay sessions
  • 15,000+ partner reps certified at Google Cloud, scaling a program that would have been extremely difficult with traditional coaching
  • 40% faster ramp time for new sales hires across customer organizations

The challenge

Reps learn on live calls instead of in practice

Before AI-powered practice simulations, enterprise training teams relied on classroom sessions, recorded examples, and occasional manager-led practice. A sales rep might rehearse a scenario once or twice during onboarding, but structured practice was hard to sustain at scale. Running roleplays required significant manager time, and feedback quality varied depending on who was coaching. Teams that invested in call analytics could review what happened after a conversation, but had no scalable way to let reps practice and get feedback before high-stakes calls.

“Too often, reps learned how to handle critical conversations through real experience on live customer calls rather than structured, repeatable practice.” said Derek Sessions, CTO at Yoodli. The cost wasn’t just inconsistency. Enablement leaders had little visibility into who had actually practiced, how well they performed, or whether new messaging was being adopted across teams.

The bar for any AI-powered alternative was high. “These tools often get one real chance to make a first impression with a team,” Sessions added. “If the experience feels artificial or unhelpful, users quickly lose trust and are unlikely to come back.”

Choosing the right Claude model
Choosing the right Claude model

Learn when to use Haiku, Sonnet, or Opus to get better results and stay inside your rate limit. A practical guide to picking the right Claude model.

The solution

How conversational quality determined model selection

For a product built around real-time conversation, latency matters. But Sessions and his team found that conversational intelligence mattered even more. If an AI persona drifts out of character, gives unrealistic objections, or responds with generic answers, experienced professionals stop taking the exercise seriously.

“Claude felt the most human and realistic out of the box compared to other models we tested,” Sessions noted. Cost wasn’t the deciding factor; it was conversational quality. “Our go-to-market team spent a lot of time testing the roleplays with us, and it became obvious quickly which models produced the most realistic conversations.” The gap was visible beyond the engineering team. Sales leaders reviewing roleplay transcripts and participating in sessions themselves could tell which model produced the most believable interactions. In several cases, customers chose Yoodli specifically because of the roleplay quality.

Balancing intelligence and speed for real-time practice

Yoodli uses a combination of Claude models, each matched to the demands of a specific task. Haiku 4.5 handles the real-time conversation, where speed is critical for maintaining natural back-and-forth. Sonnet and Opus handle feedback, analysis, and scoring, where deeper reasoning produces better results.

When a rep starts a session, the system loads the scenario, persona, and evaluation framework defined by the organization. The AI persona might be a skeptical buyer, a frustrated customer, or a direct report in a difficult performance conversation. During the roleplay, the system converts speech to text, generates the persona’s next response in real time, and tracks signals like pacing, filler words, and conversational structure.

On top of Claude’s conversational foundation, Yoodli’s engineering team built persona design, evaluation rubrics, conversation memory, and integrations with customer-specific sales methodologies like Sandler and MEDDIC (structured frameworks that define how reps qualify and advance deals). “Claude provides the core conversational intelligence, and our engineering work shapes it into a structured, realistic practice experience,” Sessions explained.

The hardest technical challenge was the tradeoff between intelligence and latency. Earlier small models didn’t meet the bar for realistic conversation, so the team chose Sonnet for its stronger conversational intelligence and engineered around the latency tradeoff, optimizing time-to-first-token and building fallback strategies to keep voice conversations feeling natural. Haiku 4.5 resolved the tradeoff. “We’re finally able to achieve the right balance of strong conversational intelligence and low latency for real-time practice,” Sessions said.

Introducing Claude Sonnet 4.6
Introducing Claude Sonnet 4.6

Hybrid reasoning model with superior intelligence for agents, featuring a 1M context window

The outcome

Scalable practice that changes performance

The combination of realistic AI conversations and consistent, structured feedback has produced measurable results across Yoodli’s customer base. At Snowflake, the platform recovered more than 1,600 manager hours per quarter that had been spent running repetitive practice sessions, while achieving 94% participation across more than 3,000 sales reps. Google Cloud used Yoodli to certify over 15,000 partner reps globally, scaling a program that would have been extremely difficult with traditional coaching alone. Across customer organizations, reps who practice three or more scenarios per week close 23% more deals, and new sales hires ramp 40% faster.

The shift to Haiku 4.5 didn’t change the quality of conversations, because Sonnet had already set that bar. What it changed was the feel of the interaction. Faster responses keep learners in the flow of the conversation rather than waiting on the system, which makes practice sessions feel more like real calls.

Beyond enterprise sales, the platform has also found traction with individuals practicing everyday communication. “We’ve had users recovering from strokes, users with workplace anxiety, and users who struggle with stammers all reach out to share how Yoodli has helped them achieve their goals,” Sessions said. “For these users, the fact that it’s a private, safe space with endless practice has been key.” In healthcare and education settings, professionals also use roleplays to prepare for emotionally complex conversations where clarity and empathy are critical.

Looking ahead

Yoodli’s roadmap focuses on richer simulations, deeper personalization, and new ways for AI to guide learners through complex scenarios in real time. One emerging opportunity: using Yoodli to help people learn how to use AI itself. Sessions sees AI-powered practice as a natural fit for building those skills hands-on.

“The conversational quality is excellent, especially for realistic roleplay scenarios,” Sessions said. “We’re continuing to push the boundaries of what real-time AI learning experiences can look like.”

“Claude felt the most human and realistic out of the box compared to other models we tested.”
Derek Sessions CTO, Yoodli