Case study | Claude Platform

Zapia powers local commerce for millions across Latin America with Claude and Google Cloud

Industry:
Ecommerce
Company size:
Small
Product:
Claude Platform
Partner:
Google
Location:
South America

2.5 million users

in first year across Latin America

90%+ positive

user feedback and satisfaction

Zapia helps Latin American consumers discover products, make purchases, and get support through popular messaging apps like WhatsApp. With Claude on Google Cloud, Zapia is transforming commerce for millions across the region. Google Cloud is a fully-managed, unified AI development platform for building and using generative AI.

By using Claude on Google Cloud, Zapia:

  • Grew by 2.5 million users in their first year
  • Generated over 90% positive user feedback
  • Handles hundreds of thousands of messages per hour

Bringing AI-powered commerce to Latin America’s messaging culture

In Latin America, messaging apps are central to daily life and commerce. Over 70% of consumer transactions involve WhatsApp, with buyers messaging sellers directly to ask questions and negotiate purchases. While convenient, this creates inefficiencies as businesses struggle to keep up with high message volumes.

BrainLogic, a startup building cutting-edge GenAI-first products for Latin Americans, launched Zapia to streamline these message-based commerce interactions. Zapia is an AI assistant that engages in natural, localized conversations with Latin American consumers to help them discover products, get recommendations, make purchases, and receive support through familiar messaging interfaces tailored to their specific country and region.

Choosing Claude on Google Cloud

Claude’s robust multilingual support and advanced reasoning capabilities combined with Google Cloud’s scalability, flexibility, and reliability, made it the ideal solution for BrainLogic’s AI-driven platform.

Localization was a crucial requirement for Zapia’s success. While other large language models could engage in general conversations, they lacked Claude’s nuanced understanding of Latin American cultures, dialects, and commerce norms. “Claude understands the particularities of each region and speaks differently to a user in Uruguay versus Colombia,” said Nicolás Loeff, CTO of BrainLogic.

The implementation process was smooth and efficient. “Integrating Claude into our platform was quick, required minimal prompt engineering and had high-quality outputs,” noted Juan Olloniego, Head of Engineering at BrainLogic. “It took us a couple of days plus testing. So it worked out of the box.”

Google Cloud was also key to Zapia’s rapid growth, providing a scalable, reliable infrastructure. Loeff said, “We built functionality on top of Google Cloud services specific to our use cases. It was super simple to start.” The team used services like Cloud Run, Cloud Firestore, and Google Cloud to quickly develop and scale their AI-powered platform to its 2.5 million — and growing — users.

Google Cloud helped BrainLogic deploy and manage Claude models easily. Olloniego noted, “Having Claude on Google Cloud makes it faster to call other APIs and services.” The integrated observability and monitoring tools helped the lean engineering team maintain high performance as usage scaled rapidly.

How Zapia uses Claude to power their AI assistant

Zapia uses Claude for various capabilities:

  • Product discovery and recommendations: Users can ask Zapia natural language questions about products they’re interested in. Claude analyzes the query, accesses product databases, and provides personalized recommendations.
  • Purchase assistance: Zapia can guide users through the purchase process, answering questions and facilitating transactions directly in messaging apps.
  • Customer support: Claude enables Zapia to handle various customer service inquiries, only escalating to human agents when necessary.
  • Local business search: Users can ask Zapia to find nearby businesses or services. Claude uses BrainLogic’s database of millions of Latin American business WhatsApp numbers to connect users directly.

Zapia can also help with many other localized tasks like schoolwork using regional curricula, and providing entertainment recommendations and news summaries.

Driving rapid growth and user satisfaction

Zapia has achieved significant growth and user engagement using Claude on Google Cloud. Zapia demonstrates its impact on Latin American commerce and communication with 2.5 million users in its first year and handling hundreds of thousands of messages per hour.

The AI-powered experience has resonated with Latin American users who prefer chat-based interactions for business and personal matters, resulting in over 90% positive user feedback. “Users like the quick responses from Zapia,” said Nicolás Loeff, CTO of BrainLogic. “In general, sentiment has been very positive.”

Cost-effective performance with Claude Haiku

Zapia uses Claude Haiku, the smallest and fastest model in the Claude family, to handle most of its traffic, providing quick responses while controlling costs. “The smaller models like Haiku handle almost 99% of the traffic,” Loeff explained. “We spend a lot of energy trying to handle as much traffic as possible in each layer to control costs.”

The team was impressed by Haiku’s performance. Olloniego noted, “The reasoning is high quality for Haiku. We didn’t expect smaller models to perform so close to the larger ones.”

Empowering Latin American commerce with AI

BrainLogic sees Zapia as the start of AI’s impact on commerce in Latin America. They aim to make Zapia a vital commerce companion for millions in the region by using Claude’s evolving capabilities on Google Cloud. Loeff explains, “AI will help people in remote regions without access to most services but with a cell phone connection. They can talk to a personal AI assistant about their problems and get responses in their own dialect and cultural context.”

Looking ahead, Zapia is poised to play a crucial role in Latin America’s technological advancement. Loeff concludes, “It will empower local artisans in remote villages and ambitious digital entrepreneurs alike. AI has the potential to democratize high-quality services across Latin America, regardless of location or economic status. It’s a tool that helps everyone.”