Case study | Claude Enterprise
Zapier builds an AI-first remote culture with Claude Enterprise
Zapier, the leading AI orchestration platform, uses Claude to drive company-wide AI adoption and boost productivity across its remote-first team.
Key results:
- 89% AI adoption across all employees—highest in the company’s history
- 800+ AI agents deployed internally, exceeding their employee count
- 10x year-over-year growth in Anthropic app usage
Building the robot for distributed teams
For over a decade, Zapier has empowered non-technical users to create automation workflows for repetitive tasks. This foundation of democratizing technology positioned them to embrace generative AI both internally and for their customers.
“Zapier, at its core, is about enabling non-technical people to build things they didn’t think possible,” said Reid Robinson, Lead Product Manager of AI at Zapier. “We’ve always had that mentality of helping people become builders, and see opportunities to build robots for themselves, their company, and their customers.”
Zapier needed AI tools that could match their distributed work style, while maintaining their high standards for automation and efficiency as a fully remote company operating across global time zones with 8,000 app integrations to manage.
Selecting Claude for strategic intelligence
Zapier’s path to Claude began with grassroots adoption. Before any company-wide rollout, dozens of employees, particularly on the Marketing team, were already using Claude for personal productivity. “Many teams were very vocal about wanting access,” Robinson said. “They were very happy to finally get access to Claude.”
Claude’s artifacts, features, and sophisticated reasoning capabilities set it apart. Robinson explained, “Artifacts were one of the first things I’d seen that could bring ideas to life so quickly and simply.” Equally important was Claude’s integration with Model Context Protocol (MCP), invaluable for Zapier’s complex technical environment. “Claude’s ability to work with MCP servers is incredibly powerful,” Robinson said, noting how it enables seamless connections across their internal tools and data sources. For example, Zapier team members have been enjoying using the Zapier MCP in Claude to search Slack by keyword.
How Claude transforms daily operations
Claude powers productivity across Zapier’s distributed teams through several key applications:
- Content creation and marketing: The product marketing team leverages Claude extensively for customer-facing content, from blog posts to social media and keynote presentations. They’ve built automated workflows where Claude drafts content, saves it to Google Docs, and notifies team members in Slack for review.
- Engineering and development: Engineering teams rapidly adopted Claude Code for everything from code generation to automated merge requests. Their CTO built a system where adding an emoji to a Slack thread triggers Claude to analyze the context, generate code, and create a merge request for team review—all within minutes.
- Strategic planning and research: Robinson uses Claude with Zapier’s MCP integration for strategic intelligence gathering. In preparing for industry events, he asks Claude to research attendees using Zapier’s CRM and web search capabilities, which provide instant context about customers and prospects he wouldn’t know otherwise.
- Customer research and design: Zapier Design teams use Claude artifacts to rapidly prototype during customer interviews, showing design concepts in real-time that would normally take weeks to develop. This enables immediate feedback and iteration during conversations with potential users.
The impact of AI-first culture
Zapier’s commitment to AI adoption has transformed their distributed teams’ operations. In March 2023, the company implemented a “Code Red” strategy, pausing normal business operations for a company-wide AI hackathon that generated 150 ideas and 60+ submissions from their 360-person team.
This cultural shift enabled teams to move faster and work more strategically. Instead of scheduling follow-ups for next week, teams now suggest meeting later the same day. As CEO Wade Foster puts it, “Those little gains compound. They build speed, energy, and trust.”
The transformation extends beyond individual productivity to organizational capabilities. Robinson describes their approach as asking “What would you do if you could run Claude in your sleep?” This mindset has led to sophisticated agent-based workflows where Claude operates autonomously across multiple systems, handling everything from content generation to customer research.
For Zapier’s customers, this philosophy has translated into increasingly valuable tools: the Anthropic integration on Zapier now processes 10 times more tasks than last year, as users build workflows that leverage Claude’s capabilities for their own businesses.
Building the future of work
Looking ahead, Robinson sees AI as a powerful tool for anyone wanting to start a business. He says, “AI makes it much easier to turn ideas into reality.” He’s excited about how AI can help people without technical backgrounds build their own companies and create new things. Where technical skills were once a barrier, AI is opening doors for a new wave of entrepreneurs.
Zapier continues to push the boundaries of what’s possible with their MCP platform strategy. They are creating internal servers that help Claude navigate their codebase and building team-specific tools for areas like developer experience and design. They’re also exploring how Claude can power more sophisticated customer-facing agents through their platform. With Claude as their strategic partner, Zapier is making this vision a reality for their distributed team and millions of customers worldwide.
