Q&A | Claude Cowork

How Zapier’s marketing and engineering teams use Claude Cowork to delegate real work

Industry:
Software
Company size:
Large
Location:
North America

~15 minutes

from homepage concept from new positioning to shareable draft in.

15 SQL queries

synthesizing live data from 6 engineering systems in one Cowork session.

Cowork
Cowork

Give Claude access to your local files and let it complete tasks autonomously. Agentic capabilities for non-technical knowledge work.

Read more

Zapier connects nearly 8,000 apps for more than 3.4 million businesses, and internally, AI adoption runs deep: 97% of employees use AI in their daily work, with thousands of AI agents deployed across the company. Zapier was also one of Anthropic’s earliest MCP partners.

When Claude Cowork launched, three teams picked it up quickly and pushed it in very different directions. We spoke with Head of Product Marketing Joe Stych, AI Automation Engineer Larisa Cavallaro, and Senior Manager of Influencer Marketing Matt Brown about what those workflows actually look like. The following conversation has been edited for length and clarity.

How has Cowork changed the type of work you take on, as well as how you approach it?

Joe Stych, Head of Product Marketing: I can query our product database, write messaging docs, and build landing pages in the same session. That used to mean coordinating across three different teams. I delegate first-draft homepage concepting so I can share multiple positioning directions with leadership in minutes instead of days. That used to need design handoffs before anyone could even evaluate the direction.

Matt Brown, Senior Manager of Influencer Marketing: I delegate inbox triage: classification, drafts, archiving. I’ve extended that to multi-step stuff like validating YouTube descriptions and submitting creator forms. But the real shift is bigger than that. My advice to anyone starting out: stop using it for tasks you can already do in five minutes. Start bringing it the messy, technical problems you’ve been putting off because they felt like they needed an engineer.

Larisa Cavallaro, AI Automation Engineer: People treat Claude like a chatbot when it’s closer to a capable teammate. The ceiling on what one person can ship has moved dramatically.

Larisa, you pointed Cowork at Zapier’s own operations. Walk us through what happened.

Cavallaro: I connected Cowork to our tech stack: the employee org database, Slack channels, team documentation, and Jira. Then I asked it to identify operational bottlenecks across engineering.

Claude ran 15 SQL queries synthesizing live data from six engineering systems: GitLab, Jira, Productboard, OpsLevel, Jellyfish, and incident tracking, all centralized in a Databricks warehouse that now connects 11 source systems across Zapier’s entire org. It produced an interactive dashboard with a quantified breakdown of inefficiencies: team-by-team efficiency analyses, cross-functional friction points, and hidden productivity drains we hadn’t surfaced on our own.

What made it especially powerful was the underlying data was rich enough to support increasingly granular follow-ups. In most AI chat tools, you’d query Slack, then query Databricks, then manually stitch the results together. Cowork can do all of that in a single pass. That’s a fundamentally different kind of capability.

Matt, you built a full influencer marketing dashboard with Cowork. How does the pipeline actually work?

Brown: I used Cowork to build a live influencer marketing dashboard on GitHub Pages that visualizes our reach, views, clicks, and conversions against quarterly goals.

The data architecture centers on a Zapier Table where every influencer investment is a row. Each row gets progressively enriched by multiple automated sources: a web scraper pulls current view counts, the Bitly API captures click-through data, and our Databricks warehouse supplies downstream conversion and product-upgrade metrics. A Zap transforms that table into a JSON feed consumed by the dashboard’s front end.

Claude handled the end-to-end development: chart design, JavaScript and HTML code generation, layout decisions, and debugging. We worked inside a tight Cowork loop where I’d review outputs, request changes, and confirm each iteration before deployment. The result is a daily-updated, real-time visualization mapped against quarterly targets.

What started as a reporting gap is now the system guiding our investment decisions across the entire influencer program. This moves the team from retrospective reporting to forward-looking guidance, informing which channels to double down on, which content performs best, and where to reallocate budget.

Joe, your workflow is less about building something from scratch and more about making a process repeatable. Walk us through how homepage concepting works in Cowork.

Stych: I connected Cowork to our homepage, a custom skill I built with our PMM guidelines, and our internal tools through Zapier MCP, so it could pull from Slack threads, Glean searches, whatever context it needed.

The workflow starts by giving Cowork two key inputs: the existing homepage as the baseline, and project-specific product marketing guidance that covers voice, positioning intent, and operating context. Those are loaded through custom skills: reusable instructions that encode how our team writes and thinks about positioning.

From there, Claude navigates to the live page in Chrome, identifies core page modules, and generates a revised homepage aligned to the new positioning. Instead of requiring a manual rewrite plus a handoff across tools, it produces an HTML mockup directly.

I can keep doing other things while it runs. In this case, the result was a shareable draft in about 15 minutes that I shared with our CMO and CEO for iteration, with enough fidelity to evaluate copy direction and page structure before deeper production work.

The skills layer is what makes this repeatable. Rather than re-prompting from scratch each time, the PMM context travels with the tool. The biggest mistake people make is treating Cowork as a conversation that ends. At the end of every working session, I ask: what should we remember from this? Claude captures it so everything compounds. Each session makes the next one smarter.

“The barrier between ‘having an idea’ and ‘shipping something’ has collapsed. I genuinely cannot remember doing my job without it.”
Larisa CavallaroAI Automation Engineer, Zapier

How do you think about trusting Cowork’s output? Is there a review loop, and has it changed over time?

Cavallaro: Trust is task-dependent. People relax the loop for familiar work but keep review for novel or high-stakes stuff. The second mistake people make, after underestimating scope, is being vague about the output. When you tell it exactly what you need to do with the result, not just what to produce, it will return something far more useful than you expected.

Stych: For homepage concepting, I’m looking at the output and giving directional edits, then letting Cowork regenerate. It’s lightweight but deliberate. What’s hard now is judgment: knowing when a line sounds wrong, catching a bad metric before it ships, noticing when messaging drifts from what the product actually does.

Zapier’s whole business is building integrations. How are you thinking about the Cowork plugin and skills architecture?

Stych: We’re prioritizing interoperability. We use several AI platforms internally, so we’ve organized around Skills and MCP Tools as the core units. We store Skills in local files instead of on Cowork specifically, which allows for easy retrieval, modification, and headless use across the organization and across platforms. We also use Zapier MCP servers, which are client-agnostic and define custom tools we use often.

Examples of the skills we’re building include a PMM homepage concepting skill covering voice, positioning, and page structure, daily Slack summary workflows, and Jira triage skills. We primarily use the Zapier MCP server. Zapier can connect to services like Slack, Glean, Drive, and Jira, among the thousands of other tools integrated into Zapier, so the Zapier MCP gives us one tool that lets us pass through to other services.

From our perspective, the architecture is maturing from “connect one app” to “install a workflow,” bundling config, skills, and actions. That aligns well with how we think about integrations.

Does Cowork change what it means to be good at your job?

Brown: The marketers who win will be the ones who know what to point the tools at, not the ones waiting for an engineer to build it for them.

Stych: Being good at the job looks different now. It’s less about doing the reps and more about knowing which reps to do.

Cavallaro: The most obvious shift is speed and scale. But the deeper change is access. I can now interact with layered data in ways I couldn’t before, build clear visual reports in minutes instead of waiting on someone else, and actually make the case for something with evidence.

Beyond analysis, it’s opened doors I didn’t expect. I’ve learned how to work with new file types, push code to GitLab, host projects on Vercel, and understand security standards at a level I didn’t have after four years working in security.

The barrier between “having an idea” and “shipping something” has collapsed. The skill that matters now isn’t knowing how to do every step. It’s knowing clearly what you’re trying to accomplish and being able to direct toward that outcome. Execution is still real work, but the ceiling on what one person can ship has moved dramatically. I genuinely cannot remember doing my job without it.

Claude Enterprise, now available self-serve
Claude Enterprise, now available self-serve

Any organization can now purchase Claude Enterprise directly—no sales conversation required. Set up SSO, invite team members, and start working in minutes.

Read more
“The biggest mistake people make is treating Cowork as a conversation that ends. Claude captures it so everything compounds. Each session makes the next one smarter.”
Joe StychHead of Product Marketing, Zapier