Case Study

Zendesk built custom agents on Claude and reached 1 million agent executions in 7 weeks

Industry:
Software
Company size:
Large
Partner:
AWS
Location:
North America

1 million custom agent executions

in the first seven weeks of early access

Up to 80% reduction

in human handle times for customers running custom agents

Zendesk, which provides AI for customer and employee service, built a way for its customers to create their own AI agents for the parts of their service work that are specific to their business. The agents run on Claude, and they ran 1 million times in their first seven weeks of early access.

With Claude, Zendesk:

  • Built its custom agent builder with a five-person team, working with Claude Code and the Claude Agent SDK, going from proof of concept to early access in four months
  • Went from zero to 1 million custom agent executions within seven weeks of early access
  • Helped one customer that handles more than 14 million service requests a year automate duplicate merging at 99% accuracy in its pilot
  • Raised automated resolution by up to 10% while cutting human handle times by up to 80% for customers running custom agents
  • Runs Claude through Amazon Bedrock, inside the AWS environment and hosting regions it already operates

The challenge

The work that stayed manual

Zendesk already helps companies automate a large share of their customer requests with AI. The harder part is the work that happens between a customer’s first message and the final outcome, like exceptions to a return policy, complicated warranty claims, or detailed billing questions.

Smaller companies handled that work with people, one request at a time. Larger ones with AI teams built one-off automations, which took a lot of engineering time and only covered the easiest cases. “Every customer is so unique to what they do,” said Abhinay Kathuria, Director of AI/ML at Zendesk. “There’s a lot that happens behind-the-scenes, and a lot of this was being handled manually.”

The solution

Powering custom agents with Claude Sonnet

Kathuria’s team tested models from Anthropic and other providers on the testing system they use across Zendesk products. It scores each model on 15 metrics using agents like the ones customers actually write, and the team runs it again whenever a new model comes out. Because these agents act on real customer requests, getting the answer right matters a lot.

Zendesk chose Claude Sonnet 4.6. Sonnet did “exceedingly well” on pilot tasks like reading PDFs, and in Zendesk’s testing, it needed fewer steps to reach a decision. “A competitor model might come to the same conclusion, but it might take four or five planning turns to get there,” Kathuria said. “Sonnet could handle a lot of those in one shot.”

Kathuria now makes the same argument to Zendesk customers. “You can’t just look at token price in isolation,” he said. “You have to look at the cost per task.”

Where Claude runs came down to security and data locality. Zendesk already runs its infrastructure on Amazon Web Services (AWS), so it serves Claude through Amazon Bedrock. Zendesk keeps model processing in the AWS hosting regions it already uses, which helps it meet customers’ data-residency and governance requirements. Zendesk says this also means its customers don’t have to approve or manage an additional cloud subprocessor. “Our most important security benefit is that Claude runs through the AWS environment we already operate and govern,” Kathuria shares.

Agents written in English, connected to the tools teams already have

To set up a custom agent, a Zendesk customer writes instructions in plain English, then connects the agent to Zendesk actions and outside tools like Jira and Google Drive in a few clicks. It takes about 30 minutes to set up something that used to take months of engineering work.

Take incident triage. When a lot of similar tickets come in at once, the agent notices, files a Jira issue, posts in Slack to let engineers know, and tells the affected customers the problem is being worked on. Once the fix ships, it closes all the related tickets and adds a note explaining what went wrong.

Zendesk is also building a router to send each task to the right place. Simple requests, like working out what a customer is asking for, take one call to Sonnet. Harder ones go through a longer process where the agent plans its steps before acting. After each run, the agent reviews its own work and saves what it learned as a skill it can use next time.

Customers decide which actions each agent is allowed to take. Zendesk is also shipping ways to watch and test agents, including a log of every tool call, simulated conversations, and A/B testing. “Our customers are asking for exactly the same things we need internally,” Kathuria said. “A lot more agent observability, and how to test these agents in production.”

“Our most important security benefit is that Claude runs through the AWS environment we already operate and govern,”
Abhinay Kathuria Director of AI/ML, Zendesk

The outcome

1 million agent executions in seven weeks

In the first seven weeks of early access, custom agents ran 1 million times. General availability is planned for Zendesk’s AI Summit in November and several large customers are getting ready to move much more volume onto them. “We have four or five customers who are going to run 20 million tickets through these agents powered by Claude every year,” Kathuria said.

Across customers running custom agents, automated resolution has gone up by as much as 10%. Zendesk calls its long-term goal an Autonomous Service Workforce, where AI handles 80% or more of customer and employee requests and people handle the rest with help from AI. Next, it plans to offer more specialized agents built for specific industries and types of work.

“The era of generic, one-size-fits-all AI agents is over. The best agents are specialists: deeply grounded in the work, the industry, and the business they serve,” said Shashi Upadhyay, President of Product, Engineering and AI at Zendesk. “Our custom agents powered by Claude are taking on more complex work, earning trust, and driving more measurable impact for our customers.”

“Our custom agents powered by Claude are taking on more complex work, earning trust, and driving more measurable impact for our customers.”
Shashi Upadhyay President of Product, Engineering and AI, Zendesk