Case study | Claude Platform
Zoom AI Companion boosts user engagement and satisfaction with Claude
Zoom, the AI-first work platform, is bringing AI-driven collaboration and productivity to millions of users around the world, and uses Claude in addition to other third party models as part of their federated approach. With the addition of Claude to its federated approach, Zoom AI Companion, the company’s AI assistant, was able to achieve a 14% accuracy improvement in meeting summaries based on Zoom’s internal testing.
The Hybrid work dilemma
The surge in remote work brought a new set of challenges for businesses, particularly in managing time and productivity. A survey from Morning Consult, commissioned by Zoom, highlighted the extent of these issues:
- 82% of leaders and 72% of employees reported insufficient time between meetings or chats to complete tasks
- Over one-third of leaders (35%) spend three or more hours daily on in-person meetings or email
- Conversely, 84% of leaders whose teams use AI reported faster task completion and increased productivity
Zoom identified a critical need: streamlining workflows to allow users to focus on tasks requiring human creativity and strategic thinking. The company saw generative AI as a potential solution to this problem.
Transforming meetings into productivity powerhouses
“The quality of our AI features has improved dramatically thanks to our ability to quickly integrate with the new models from Claude. We’re seeing much higher user engagement and satisfaction, particularly with our automated meeting summaries and AI-assisted document creation,” said Will Siegelin, Product Manager at Zoom.
Zoom’s AI Companion, powered by Anthropic’s Claude and other third party models, directly addresses the time management and productivity challenges of hybrid work environments. By automating routine tasks and enhancing collaboration, AI Companion helps users “work happy” while boosting efficiency. Here’s how:
- Meeting Summaries: Claude helps generate high-quality, automated recaps, and next steps allowing participants to stay fully engaged during meetings without worrying about note-taking. This directly tackles the issue of time lost to meetings, as employees can now focus on strategic discussions rather than documentation.
- In-Meeting Questions: Users can easily catch up on missed parts of meetings by asking AI Companion questions like “What were the key points just discussed?” or “Was my name mentioned?” This feature helps combat the fatigue and distraction often associated with back-to-back meetings.
- Meeting next steps: Claude helps generate high-quality, automated recaps and next steps so that participants can stay fully engaged.
- Zoom Docs: Claude helps transform meeting content into actionable collaborative documents, wikis, and plans. This streamlines the often time-consuming process of post-meeting follow-ups and documentation, addressing the challenge of insufficient time between meetings to complete tasks.
- Meeting Prep: By analyzing previous communications, Claude helps craft agendas and pose questions for future meetings. This feature enhances meeting productivity, potentially reducing the overall time spent in meetings - a key concern highlighted in the Morning Consult survey.
The impact of these AI-driven features has been significant. “Partnering with Anthropic, along with other LLMs as part of our federated approach, has allowed us to keep rapidly innovating and respond to customer requests for new features quickly, which really differentiates us in the market,” said Siegelin.
This agility in development and deployment has led to tangible outcomes:
- A 14% improvement in meeting summary accuracy, enhancing the quality of post-meeting documentation
- Rapid integration of new AI models, with features being enhanced within just two weeks of new model releases
- Increased user engagement and satisfaction


Selecting Claude for trusted, high-quality AI integration
Zoom chose to integrate Claude because of its accuracy, quality, and safety features, which align with the company’s commitment to responsible AI. Claude 3.5 Sonnet was deployed within two weeks of its release—demonstrating Zoom’s remarkable agility in embracing cutting-edge AI technology. This rapid adoption not only maintained a secure foundation for AI Companion but also ensured that Zoom’s customers were among the first to benefit from these advanced capabilities.
Anthropic’s focus on safety and human-driven development resonated with Zoom’s approach to responsible AI. Claude’s capabilities enabled Zoom to quickly develop new AI features without compromising quality or security, supporting their mission to deliver innovative, reliable solutions for businesses of all sizes.
Siegelin notes, “Deploying Claude models as part of our federated approach allows us to offer more enterprise-grade AI capabilities while meeting our largest customers’ high standards for intelligence, reliability and security.”
The future of AI-enhanced collaboration
Zoom plans to expand AI Companion features, focusing on cross-cultural communication. Xuedong Huang, Zoom’s Chief Technology Officer, says, “We’re exploring ways to use Claude to break down language barriers in global meetings and automatically generate culturally nuanced communications. Our goal is to make Zoom an AI-first productivity hub that adapts to each user’s unique needs.”
In the era of AI, we’re empowering humans to work happier, collaborate better, and focus on what truly matters. The future of work isn’t about AI replacing us; it’s about AI helping us unlock our full potential.
— Xuedong Huang, CTO
